# Deploy with Enterprise Admin Console
Source: https://claude.com/docs/third-party/claude-desktop/admin-console

Manage your organization's Claude Desktop 3P configuration centrally with the Enterprise Admin Console, hosted by Anthropic

With the Enterprise Admin Console, Anthropic hosts your organization's [Claude Desktop 3P](/docs/third-party/claude-desktop/overview) configuration. You manage it in a browser instead of deploying an [MDM](/docs/third-party/claude-desktop/mdm) profile or running a [bootstrap server](/docs/third-party/claude-desktop/bootstrap).

Users sign in to Claude Desktop with their work account. The app downloads the settings that apply to them and sends every model request to your inference provider.

![Diagram of Claude Desktop on a user's device, with two connections. The user signs in to your organization, and the app downloads its settings from the admin console, which Anthropic hosts. The app sends prompts and files to your inference provider, which returns responses.](https://mintcdn.com/claude-ai/4Bk9bSSQ6ntY5hfz/images/third-party/admin-console-flow.svg?fit=max\&auto=format\&n=4Bk9bSSQ6ntY5hfz\&q=85\&s=d0678638c51582c15b4cf55c1c753e7e)

Prompts, responses, and files go to your provider. Anthropic holds your user list and the settings you save. For more of what Anthropic stores, see [Where your data goes](/docs/third-party/claude-desktop/admin-console-data). For your firewall, see [Required hosts](#required-hosts).

## Set up the admin console

If your devices already have a Claude Desktop configuration, [prepare to migrate them](/docs/third-party/claude-desktop/admin-console-migration#migrate-an-existing-fleet-to-the-admin-console) before anyone signs in. The app can [bring users' earlier work along](/docs/third-party/claude-desktop/admin-console-migration#what-automatic-import-does), and whether it does so by default depends on your inference provider.

**1. Request an organization**

Ask your Anthropic representative for the Enterprise Admin Console, and name a Primary Owner. Anthropic creates a Claude Enterprise organization for your deployment and emails that person an invitation. To continue, you need the Owner or Primary Owner role in the new organization.

If your company already has a Claude organization, or you also want a test organization, first see [Share single sign-on between organizations](#share-single-sign-on-between-organizations).

**2. Connect your identity provider**

[Set up single sign-on](https://support.claude.com/en/articles/13132885-set-up-single-sign-on-sso) before you invite users. Single sign-on is recommended but optional. Without it, invited users sign in with their work email address.

Then add users:

* **For a pilot**: keep the default **Invite only** setting, so only people you invite can join
* **For a wider rollout**: let people join at their first sign-in, or sync them from your directory, with [JIT or SCIM provisioning](https://support.claude.com/en/articles/13133195-set-up-jit-or-scim-provisioning)

Without single sign-on, you can also turn on **Member invites** under **Organization settings > Organization and access**. If you restrict users with [permission policies](#per-group-permission-policies), don't set **New member approval** to **Approve automatically**. Otherwise, a restricted user can leave your Claude organization, join it again in no group, and get the organization-wide settings.

**3. Configure Claude Desktop**

Sign in at [claude.ai](https://claude.ai), switch to the new organization, and go to **Organization settings > Desktop 3P > Connection**. Choose your inference provider and [how users authenticate to it](#choose-how-users-authenticate-to-your-provider), then click **Save changes**. You can [import an existing configuration file](/docs/third-party/claude-desktop/admin-console-migration#start-from-an-existing-configuration-file) instead.

Then review the [other settings pages](#what-you-can-configure), which you can save only after you save a connection.

**4. Prepare devices**

Before the first user signs in, ensure that:

* Devices run the [latest Claude Desktop release](/docs/third-party/claude-desktop/installation) on macOS, Windows, or Linux ([beta](https://code.claude.com/docs/en/desktop-linux))
* Devices can reach the [required hosts](#required-hosts)
* Any Claude Desktop MDM profile sets only [app-behavior keys](/docs/third-party/claude-desktop/mdm#update-keys-and-managed-precedence) and `forceLoginOrgUUID`. Otherwise, see [Devices with a managed profile](/docs/third-party/claude-desktop/admin-console-migration#devices-with-a-managed-profile).
* You have added the [device, network, and provider controls](/docs/third-party/claude-desktop/admin-console-sign-in#limit-claude-desktop-to-your-organization) that you want. The console alone doesn't keep a device on your settings.
* Each user has their own computer login, because members who [share a login](/docs/third-party/claude-desktop/admin-console-data#shared-computers) see each other's conversations

**5. Onboard users**

Try these steps on a test device, then send them to your users:

1. Open Claude Desktop and sign in with your work email address.
2. When the app shows "Your organization's Claude settings have changed. Restart to apply them.", click **Restart**. If you [belong to another Claude organization](/docs/third-party/claude-desktop/admin-console-sign-in#users-in-more-than-one-claude-organization) and see **Switch and restart**, click that instead.
3. If the app asks, sign in to your inference provider or gateway.

**6. Check the result**

The account menu at the bottom of the sidebar shows your organization's name, and **Settings > Privacy** names your inference provider. If not, see [Troubleshoot setup](#troubleshoot-setup).

### Required hosts

In addition to the hosts listed on [Firewall rules](/docs/third-party/claude-desktop/firewall), devices need to reach these hosts:

* **At every launch and while the app runs**: `api.anthropic.com`. [Usage analytics](/docs/third-party/claude-desktop/admin-console-analytics#usage-analytics) reports go to this host too.
* **When a user signs in**: `claude.ai`, `assets-proxy.anthropic.com`, `captcha.claudeusercontent.com`, `hcaptcha.com`, `*.hcaptcha.com`, and `challenges.cloudflare.com`
* **When a user signs in with single sign-on**: also `api.workos.com`, `auth.workos.com`, and `sso.claude.com`

### Share single sign-on between organizations

If no existing organization has verified the Primary Owner's email domain, the new organization starts with its own sign-in settings. Organizations with separate sign-in settings can't verify the same domain. To share single sign-on and verified domains, name the same Primary Owner:

* **An existing Claude organization has verified your domain**: name its Primary Owner for the new organization. The new organization uses the same single sign-on connection, SCIM directory, and verified domains. Your existing organization doesn't change.
* **You want several new organizations**: [verify the Primary Owner's email domain](https://support.claude.com/en/articles/13132885-set-up-single-sign-on-sso) in the first organization before you ask for the next

You still choose, for each organization, how people join it and which identity provider groups it uses.

### Troubleshoot setup

To see where the app read its configuration from, go to **Help > Troubleshooting > Generate Diagnostic Report** in Claude Desktop. Then find what the user sees:

* **Standard Claude Desktop after clicking Restart**: check that you saved the **Connection** page. Then ask the user to quit and reopen the app, and restart when prompted.
* **A message at sign-in that the browser couldn't be verified**: allow `captcha.claudeusercontent.com`, `hcaptcha.com`, and `*.hcaptcha.com`
* **Can’t reach api.anthropic.com**: restore access to that host. The app retries in the background, or immediately if the user quits and reopens it.
* **Couldn’t load your organization’s configuration**: check for a proxy or web filter that answers in place of `api.anthropic.com`, for example with a 403 block page

## Choose how users authenticate to your provider

Users authenticate to your provider separately from their Claude sign-in. Choose how in the **Credential kind** field on the **Connection** page. Use an interactive sign-in wherever your provider offers one, so that you have no shared credential to distribute or rotate.

| Provider | Recommended credential kind | Fields to fill in |
| - | - | - |
| [LLM gateway](/docs/third-party/claude-desktop/gateway-sso), with your identity provider | **Interactive sign-in** | **Gateway SSO IdP (OIDC)**, with your issuer URL and client ID |
| [Gateway that runs its own sign-in](/docs/third-party/claude-desktop/gateway-sso#single-sign-on-configuration-keys), such as a [Claude apps gateway](https://code.claude.com/docs/en/claude-apps-gateway) | **Interactive sign-in** | Leave **Gateway SSO IdP (OIDC)** empty |
| [Amazon Bedrock](/docs/third-party/claude-desktop/bedrock#in-app-aws-sign-in), with IAM Identity Center | **Interactive sign-in** | **AWS SSO start URL**, **AWS SSO region**, **AWS SSO account ID**, and **AWS SSO role name** |
| [Google Cloud's Agent Platform](/docs/third-party/claude-desktop/vertex#in-app-google-sign-in), with Google accounts | **Interactive sign-in** | **Google OAuth client ID** and **Google OAuth client secret**, from your own Desktop-app OAuth client |
| [Google Cloud's Agent Platform](/docs/third-party/claude-desktop/vertex#in-app-workforce-identity-sign-in), with another identity provider | **Workforce Identity** | **Workforce Identity audience** and **Workforce Identity IdP (OIDC)** |
| [Microsoft Foundry](/docs/third-party/claude-desktop/foundry#in-app-entra-id-sign-in) | **Interactive sign-in** | **Entra ID tenant ID**, **Entra ID client ID**, and optionally **Entra ID sign-in flow** |
| [Bedrock Mantle](/docs/third-party/claude-desktop/mantle) | **Helper script** | **Helper script**, with the path of a script that prints the bearer token |
| [Claude Platform on AWS](/docs/third-party/claude-desktop/claude-platform-on-aws#configure-the-provider-in-the-enterprise-admin-console) | **Interactive sign-in** through IAM Identity Center | **AWS SSO start URL**, **AWS SSO region**, **AWS SSO account ID**, and **AWS SSO role name** |
| [Claude Models on Google Cloud (Anthropic managed)](/docs/third-party/claude-desktop/google-cloud-anthropic-managed#configure-the-provider-in-the-enterprise-admin-console), with in-app Google sign-in | **Interactive sign-in**, with Claude Desktop 19.28495.1 or later | **Google OAuth client ID** and **Google OAuth client secret**, from your own Desktop-app OAuth client |
| [Claude Models on Google Cloud (Anthropic managed)](/docs/third-party/claude-desktop/google-cloud-anthropic-managed#configure-the-provider-in-the-enterprise-admin-console), with the gcloud CLI | **Cloud vendor profile** | Leave **GCP credentials file path** empty to use each user's gcloud sign-in |

Claude Desktop stores the tokens from these sign-ins only on the user's device. If you allow [SSH hosts](/docs/third-party/claude-desktop/ssh-remote-sessions#inference-credentials-on-the-remote-host), Claude Desktop can pass the token in use to them. With an LLM gateway and your identity provider, the app sends the user's token to your gateway on every request, and your gateway validates it.

Depending on the provider, you can also choose these credential kinds:

* **Identity provider sign-in (OIDC)**: for example, for [Amazon Bedrock behind an authenticating proxy](/docs/third-party/claude-desktop/bedrock#sign-in-with-your-identity-provider)
* **Cloud vendor profile**: an AWS profile or Google Cloud credentials file that you deploy to each device
* **Helper script**: a [credential helper](/docs/third-party/claude-desktop/credential-helper), for a credential that comes from a tool on the device. The console stores the script's path, not the script. The script runs under the user's operating-system account. [Keep secrets out of the console](#keep-secrets-out-of-the-console) says where to install the script, and how to enter its path for a fleet of macOS and Windows devices.

## What you can configure

The console sets the same [configuration keys](/docs/third-party/claude-desktop/configuration) as MDM and bootstrap delivery, apart from its [limitations](#limitations). Find them under **Organization settings > Desktop 3P**:

| Page | Main settings |
| - | - |
| **Connection** | Inference provider, authentication, request headers, models, cost-estimate rates, and [**Desktop sign-in**](/docs/third-party/claude-desktop/admin-console-sign-in) |
| **Capabilities** | [Unified Claude](#unified-claude-in-the-admin-console) and Code, allowed folders and hosts, permission modes, tool policy, the [built-in browser](/docs/third-party/claude-desktop/browser#manage-the-built-in-browser-from-the-enterprise-admin-console), users' own skills and plugins, [skill scanning](/docs/third-party/claude-desktop/extensions#skill-scanning), [Design and Slides](/docs/third-party/claude-desktop/design-and-slides), organization instructions, and [**Claude.ai data import**](/docs/third-party/claude-desktop/import) |
| **Connectors** | Managed MCP servers, [built-in connectors](/docs/third-party/claude-desktop/built-in-connectors), users' own MCP servers, and desktop extensions |
| **Telemetry & updates** | [Telemetry to Anthropic](/docs/third-party/claude-desktop/admin-console-data#telemetry-defaults) (on by default), [usage analytics](/docs/third-party/claude-desktop/admin-console-analytics#usage-analytics), OpenTelemetry export, update policy, the [relaunch window and re-check interval](#configuration-updates), and [audit log export](/docs/third-party/claude-desktop/admin-console-analytics#export-audit-logs) |
| **Limits** | A per-user token limit and its window, and [automatic deletion of idle sessions](/docs/third-party/claude-desktop/data-storage#automatic-deletion-of-idle-sessions) |
| **Appearance** | Banner, end-user attribution, feature announcements, and deprecation warnings |
| **Plugins** | [Plugin marketplaces](/docs/third-party/claude-desktop/plugin-marketplaces). The app doesn't add Anthropic's or [Salesforce's](/docs/third-party/claude-desktop/connectors-salesforce) on its own, so choose them from the **Add** menu, under **Curated by Anthropic** or **From partners**. |

When you remove the last entry from a saved **Allowed workspace folders** or **Allowed plugin MCP servers** list, the list stays set and empty, so it allows none. To lift the limit instead, select **Not set** in the same row.

A setting takes effect only on Claude Desktop releases that support it, so a device on an earlier release gets a new restriction only after it updates. The [configuration changelog](/docs/third-party/claude-desktop/configuration-changelog) lists the release that added each key.

### Keep secrets out of the console

Don't enter API keys, bearer tokens, or passwords in the console. The console has no field for them. It refuses to save any API key, token, or secret that it recognizes anywhere in the configuration, except the [client secret of a Google Desktop-app OAuth client](/docs/third-party/claude-desktop/admin-console-data#content-and-credentials) in the settings for Google sign-in to your provider or to a managed MCP server.

Use request headers only for routing and tenant values, because the console stores each header value and delivers it to users' apps.

To supply a secret, install a helper script on every device, in a folder that only administrators can change. Enter the script's full path in the matching field:

* **A credential or header for model requests**: the [**Helper script**](/docs/third-party/claude-desktop/credential-helper#what-the-helper-must-do) field, with that credential kind
* **A header for your OpenTelemetry collector**: the [**OTLP headers helper script**](/docs/third-party/claude-desktop/telemetry-export#set-up-the-export) field
* **A header for a managed MCP server**: the **Headers helper script** field
* **An MCP server's confidential OAuth client secret**: the **Client secret helper script** field
* **Environment variables for a local MCP server**: the **Environment helper script** field

On Windows, use a folder under `C:\Program Files`, and enter the full path with its drive letter, for example `C:\Program Files\Corp\cred-helper.cmd`.

For a fleet of macOS and Windows devices, give each operating system its own path:

* **Helper script**: put the macOS path in **Helper script** and the Windows path in **Helper script (Windows)**
* **Headers helper script**, **Environment helper script**, **Command**, and **Arguments**: enter the Windows value in the MCP server entry's own field. Then click **macOS** under **Per operating system** in the same entry, and enter the whole macOS value in the field with the same name. Do the same under **Linux** for Linux devices. [Short-lived credentials with a headers helper](/docs/third-party/claude-desktop/managed-mcp-servers#short-lived-credentials-with-a-headers-helper) says which devices to update first, and where to install a local server's files.
* **Client secret helper script**: an entry holds one path for this script, so add one entry for each operating system, as [Connect to Box](/docs/third-party/claude-desktop/connectors-box) shows.
* **OTLP headers helper script**: the field holds one path. To give Windows users their own path, set the field in a [permission policy](#per-group-permission-policies) for the group of Windows users.

The [`managedMcpServers` schema](/docs/third-party/claude-desktop/configuration#managedmcpservers) describes the output of each MCP script. For an MCP server that supports OAuth, set **OAuth** on the **Connectors** page to **Auto-register (dynamic client registration)** or **Bring your own client**, and each user signs in through the browser. [Set up sign-in for managed MCP servers](/docs/third-party/claude-desktop/mcp-sign-in) explains whether the server also needs a client secret.

### Per-group permission policies

To give one group different settings, go to **Organization settings > People > Permission policies** after you save the **Connection** page. Click **Add permission policy**, pick a group, and set only the settings that should differ. Each group can have one policy, including groups synced from your identity provider.

A policy can change most settings, with these limits:

* **Connection**: a policy can give the group its own connection. In the policy, click **Edit** next to **Inference provider**. The fields start as a copy of the organization-wide connection, but without the values of request headers. Change the fields that should differ, and enter the header values. The group then uses only this policy's connection and model settings, so later changes on the **Connection** page, other than to **Disabled models**, don't reach the group.
* **Model list**: a policy can narrow the organization-wide list but can't add to it. A policy with its own connection has its own model list.
* **Disabled models**: a policy can turn off more models in Claude Desktop, but can't remove an entry from the organization-wide list. That list also applies to a policy with its own connection. For each model in that policy that should be off, check that an entry of the list [matches its model ID](/docs/third-party/claude-desktop/models#turn-off-single-models). Otherwise, the group can still use the model.
* **Managed MCP servers**: a policy can narrow the organization-wide list but can't add to it
* **Plugin marketplaces**: a policy can give the group its own marketplaces, either in addition to the organization-wide list or instead of that list. In the policy, click **Edit** next to **Plugin marketplaces**. The **Also include the organization’s marketplaces** checkbox decides what the group gets:
  * **Selected**: the group gets the marketplaces in the policy and the marketplaces in the organization-wide list. When you add a marketplace to the organization-wide list later, the group gets that marketplace too. When you create a new list in a policy, the list is empty and the checkbox is selected.
  * **Cleared**: the group gets only the marketplaces in the policy. If the policy's list is empty when you clear the checkbox, the console copies the organization-wide marketplaces into the list. Remove the marketplaces that the group shouldn't get.

If you copied the organization-wide marketplaces into a policy, and the group should get all of them, update that policy once. Select the **Also include the organization’s marketplaces** checkbox, remove the copies from the policy's list, and click **Save changes**.

If the same marketplace is in both lists, the group gets that marketplace with the settings from the policy's list. Keep a copy in the policy only if the group needs different settings for that marketplace.

Policies are ranked in the order shown on the page, and you drag them to change the ranking. When a user has several policies, these rules apply:

* **Most settings**: each comes from the highest-ranked policy that sets it, or else from the organization-wide settings
* **Connection**: the user gets the connection of the highest-ranked policy that sets **Inference provider** or another connection setting, such as a request header. For example, the first policy adds one request header, and the second policy has its own connection. A user in both groups gets the organization-wide connection with that header, and none of the second policy's connection or model settings.
* **Model settings, such as the model list**: if the user's connection comes from a policy with its own connection, all model settings come from that policy. Otherwise, each one comes from the highest-ranked policy that sets it, or else from the organization-wide settings. The model list and **Disabled models** count as one setting, so if a policy sets either one, the user can get a model that a lower-ranked policy leaves out or turns off. The organization-wide **Disabled models** list applies in every case.
* **Managed MCP servers**: the user gets every server that any of their policies selects
* **Plugin marketplaces**: the highest-ranked policy that sets **Plugin marketplaces** decides whether the user also gets marketplaces from other policies and from the organization-wide list.
  * If the **Also include the organization’s marketplaces** checkbox is cleared in that policy, the user gets only the marketplaces in that policy.
  * If the checkbox is selected in that policy, the user gets the marketplaces in that policy, then the marketplaces in each lower-ranked policy that also has the checkbox selected, and then the organization-wide marketplaces. If the same marketplace is in several of these lists, even with a different **Ref**, the user gets that marketplace with the settings from the first of them.
  * Give each [marketplace](/docs/third-party/claude-desktop/plugin-marketplaces) a different `name` in its `marketplace.json` file, because Claude Desktop installs only one marketplace of each name.
* **Organization plugin settings**: these tool permissions follow the rule for most settings, unless the user gets marketplaces from several policies. In that case, the permissions in all of the user's policies apply.
  * If several policies set permissions for the same server, only the permissions in the highest-ranked of these policies apply to that server. A block that a lower-ranked policy sets for a tool of that server then has no effect.
  * If one of the policies that the user gets marketplaces from doesn't set **Organization plugin settings**, the organization-wide permissions also apply, but only to servers for which none of the user's policies sets permissions.
* **OpenTelemetry settings, token limit, banner, Auto mode rules, and Claude.ai data import settings**: for each of these, only the highest-ranked policy that sets any part of it applies. The parts that this policy leaves unset keep the organization-wide value.

For example, the first policy turns Code off and selects the wiki server, and the second sets a token limit and selects the tickets server. A user in both groups has Code off, the token limit, and both servers.

If you turn off a feature on the **Capabilities** or **Connectors** page, a group whose policy keeps that feature on still has the feature. To turn the feature off for those groups too, click **Turn off for everyone** under the switch, and then click **Save changes**. The switches under **Allowed surfaces**, such as the one for Code, don't have this button. To turn one of those off for such a group, change the group's policy.

#### Plugin levels for one group

To change how single plugins install for a group without copying their marketplace, use the policy's **Installation by plugin** tables. The tables are under the policy's **Plugin marketplaces** while the **Also include the organization’s marketplaces** checkbox is selected, one for each organization-wide marketplace that the policy doesn't list itself. Enter a plugin's name from `marketplace.json`, and choose its [level](/docs/third-party/claude-desktop/plugin-marketplaces#set-a-level-for-each-plugin), such as **Required**. The other plugins keep their organization-wide level. If the tables of a user's groups set different levels for a plugin, the first of these applies: **Required**, **Added by default**, **Available**, **Not available**. Update every device to Claude Desktop 20.3155.0 or later first, because an earlier version adds no plugins from a marketplace that has such a level.

### Unified Claude in the admin console

[Unified Claude](/docs/third-party/claude-desktop/unified-claude) combines chats and longer tasks into one experience. It is [on by default](/docs/third-party/claude-desktop/unified-claude#enabling-unified-claude) in current versions of Claude Desktop.

To turn it on or off, go to **Organization settings > Desktop 3P > Capabilities**, use the **Unified Claude** switch under **Allowed surfaces**, and click **Save changes**. The switch sets [`desktopHome`](/docs/third-party/claude-desktop/configuration#desktophome) to `standard` or `off`. Turning it off turns off the Claude tab and doesn't affect Code. A group's policy has its own switch.

> [!WARNING]
>
> The **Unified Claude** switch replaces the earlier switches **Chat** and [**Advanced file analysis**](/docs/third-party/claude-desktop/chat#advanced-file-analysis), and the switch that set `coworkTabEnabled`, which the console no longer shows. If you haven't saved the **Unified Claude** switch, your earlier settings decide what members get in current versions of Claude Desktop:
>
> * **Chat or tasks were on**: members get Unified Claude, with tasks, even if you turned off the switch that set `coworkTabEnabled`.
> * **Only Code was on, with chats and tasks turned off**: members keep only Code. The console keeps Unified Claude off for them, with no end date. You don't need to do anything.

### Localhost base URLs

The **Gateway base URL**, **Bedrock base URL**, and **Vertex AI base URL** fields on the **Connection** page take an `https://` URL. They also accept `localhost`, `127.0.0.1`, or `[::1]` over `https://` or `http://`, which requires Claude Desktop 1.52386.0 or later on every device.

Use a localhost address only when you run a proxy or tunnel to your provider on every device, because Claude Desktop sends model requests to whatever program answers at that address.

## Manage your deployment

Follow the guide for your task:

* [Limit Claude Desktop to your organization](/docs/third-party/claude-desktop/admin-console-sign-in#limit-claude-desktop-to-your-organization), or [keep a device on its managed profile](/docs/third-party/claude-desktop/admin-console-sign-in#keep-a-device-on-its-managed-profile)
* Manage [blocked accounts](/docs/third-party/claude-desktop/admin-console-sign-in#block-other-accounts-in-claude-desktop) and [users in more than one organization](/docs/third-party/claude-desktop/admin-console-sign-in#users-in-more-than-one-claude-organization)
* [Migrate an existing fleet](/docs/third-party/claude-desktop/admin-console-migration#migrate-an-existing-fleet-to-the-admin-console), or [import a configuration file](/docs/third-party/claude-desktop/admin-console-migration#start-from-an-existing-configuration-file)
* Use the console on [devices with a managed profile](/docs/third-party/claude-desktop/admin-console-migration#devices-with-a-managed-profile)
* View [usage analytics](/docs/third-party/claude-desktop/admin-console-analytics#usage-analytics) and [audit administrator changes](/docs/third-party/claude-desktop/admin-console-analytics#audit-administrator-changes)
* Review the [telemetry defaults](/docs/third-party/claude-desktop/admin-console-data#telemetry-defaults) and the [configuration kept on devices](/docs/third-party/claude-desktop/admin-console-data#configuration-kept-on-devices)
* [Manage the configuration with the Admin API](/docs/third-party/claude-desktop/admin-console-api)
* Apply some of the same settings to [Claude Code in the terminal](/docs/third-party/claude-desktop/admin-console-claude-code) and [Claude for Microsoft 365](/docs/office-agents/admin-console)

### Configuration updates

The app picks up changes at launch. A running app also checks about every 10 minutes by default, and after the device wakes:

* **Some settings, such as the token limit and the banner**: these apply without a relaunch. In Claude Desktop 20.10192.0 or later, so do turning Auto mode on or off, and turning on artifacts, Design, or Slides. In Claude Desktop 20.12914.0 or later, a change to the model list, turning off Design or Slides, and adding a workspace folder that Claude can write in also apply without a relaunch. Removing a workspace folder or making it read-only starts to apply before the relaunch, and can interrupt running sessions. In Claude Desktop 20.24353.0 or later, [more changes apply without a relaunch](/docs/third-party/claude-desktop/bootstrap#when-configuration-changes-take-effect), such as changes to your organization's instructions, to the allowed SSH hosts, and to many managed MCP servers. Some changes to the allowed and blocked plugin MCP servers start to apply before the relaunch. If another change needs a relaunch, a feature that you turn on, a changed model list, and an added folder wait for that relaunch.
* **Other settings**: the user has 24 hours to relaunch. The app then requires a restart, and restarts itself after 2 minutes of inactivity. In Claude Desktop 20.12914.0 or later, this restart can wait up to six hours longer [for the user's unfinished work](/docs/third-party/claude-desktop/bootstrap#when-configuration-changes-take-effect). Other than the model list, connection and credential settings never change in a running session.

To change the 24 hours, set **Configuration relaunch window** on the **Telemetry & updates** page to a value from 0 to 336 hours. With 0, the app requires the restart as soon as it sees the change.

If a change to a setting affects where users' apps connect or sign in, or what can run on their devices (including when permission policies are added, removed, or reordered), Owners receive an email alert with the identity of the administrator who made the change.

### When the Claude sign-in expires

About once a month, a user's Claude sign-in expires, and the app asks them to sign in again at its next launch.

A running app keeps its current settings, and conversations continue. Until the user signs in again, the app doesn't download configuration changes or report usage analytics. Claude Desktop 2.42304.0 or later shows **Your sign-in has expired** or **Your session has expired**, with a **Sign in again** button.

### Remove users

A user leaves your configuration by choosing **Log out** from the account menu. To move every device off the console, see [Return a fleet to MDM](/docs/third-party/claude-desktop/admin-console-migration#return-a-fleet-to-mdm).

When you remove a user from the organization, Anthropic revokes their Claude Desktop sign-in to that organization. A running app isn't interrupted. At its next launch, the app can't download your configuration. The user returns to standard Claude Desktop with **Return to Claude.ai sign-in**, or with **Restart** on a **Restart required** prompt.

> [!NOTE]
>
> Removing a user doesn't end their access to your inference provider. To stop model requests from an app that is still running, also end their access at your provider or identity provider.

A removed user's device that blocks other accounts keeps the block until it [ends or someone removes it](/docs/third-party/claude-desktop/admin-console-sign-in#unblock-other-accounts-in-claude-desktop).

## Limitations

* The [Claude API](/docs/third-party/claude-desktop/claude-api) is not available as the inference provider with the admin console.
* [Claude Platform on AWS](/docs/third-party/claude-desktop/claude-platform-on-aws#configure-the-provider-in-the-enterprise-admin-console) and [Claude Models on Google Cloud (Anthropic managed)](/docs/third-party/claude-desktop/google-cloud-anthropic-managed#configure-the-provider-in-the-enterprise-admin-console) require Claude Desktop 19.9903.0 or later. Claude Code outside Claude Desktop doesn't use these two connections, and the Claude for Microsoft 365 add-in can't connect through them.
* If a device can't reach `api.anthropic.com` at launch, the app can't connect to your inference provider until it downloads the configuration. An app that is already running keeps working if the connection to Anthropic drops.
* Bootstrap keys and settings that only make sense on the device, such as disabling claude.ai sign-in, are not available in the console.
* The console can't hold [`modelCatalogEnabled`](/docs/third-party/claude-desktop/configuration#modelcatalogenabled), [`modelCatalogUrl`](/docs/third-party/claude-desktop/configuration#modelcatalogurl), [`deploymentDisplaySubtitle`](/docs/third-party/claude-desktop/configuration#deploymentdisplaysubtitle), or [`deploymentLogo`](/docs/third-party/claude-desktop/configuration#deploymentlogo). In Claude Desktop 20.10192.0 or later, an app managed from the console [fetches the model catalog](/docs/third-party/claude-desktop/telemetry#model-catalog) from Anthropic, and you can't turn the fetch off or use a mirror. Before Claude Desktop 20.10192.0, such an app never fetches the catalog.