# Admin console analytics and audit logs
Source: https://claude.com/docs/third-party/claude-desktop/admin-console-analytics

Turn on usage analytics to see each user's Claude Desktop sessions, tokens, and estimated cost, and keep an audit record of administrator changes.

In the [Enterprise Admin Console](/docs/third-party/claude-desktop/admin-console), you can see how much each user uses Claude Desktop and keep an [audit record of administrator changes](#audit-administrator-changes).

## Usage analytics

Usage analytics counts sessions and tokens in the Claude and Code tabs. It is off by default. If your organization is HIPAA-ready or has customer-managed encryption keys, you can't turn it on.

**1. Turn on reporting**

As an Owner or Primary Owner, go to **Organization settings > Desktop 3P > Telemetry & updates** and turn on the **Report desktop usage to this organization** switch. A running app starts reporting at its next configuration check (every 10 minutes by default).

**2. View usage**

Go to **Organization settings > Desktop 3P > Desktop usage**, or click **Analytics** in the user menu on claude.ai. Members with the Primary Owner, Owner, or Admin role can open the page. Members whose role from the **Admin roles** page includes the **Analytics** permission can also open the page.

### Read the Desktop usage page

The **Team** table has a row for each member who reported usage or [downloaded your settings in Claude Code](#claude-code-settings-downloads) in the period that you choose at the top of the page. The row shows their name, email, sessions, tokens, last active day, and last settings download.

* **Tokens**: totals leave out cached tokens, which your provider also bills
* **Cost**: when the period's reports include cost estimates, switch the page from **Tokens** to **Cost** to show estimated cost in US dollars. If you click a member's row to show only that member's usage, the page doesn't show cost.
* **CSV file**: click **Export** to download the input, output, and cached tokens and any estimated cost of each member who matches the table's search
* **Accuracy**: the counts are approximate. For example, an app that stops unexpectedly can lose its last few minutes of counts.
* **Dates**: days are in UTC, except the times of Claude Code settings downloads, which are in your browser's time zone
* **Code tab**: the page labels it **Claude Code**

### What a usage report contains

The app sends the counts to Anthropic every few minutes during use and when it quits. Anthropic stores the counts for your organization and ties each report to the user's Claude account.

Each report contains only the following:

| Data | Example |
| - | - |
| A session count: one for each conversation in the Claude or Code tab | `1` |
| Token counts for each conversation and model: input, output, cache read, and cache write | `1300` input tokens |
| An estimated cost in US dollars for each conversation and model. The app calculates the estimate on the device, at Anthropic list prices or at the rates you set under **Models** on the **Connection** page, and labels which it used (`list` or `managed`). A model ID that the app can't match to a Claude model (such as a gateway alias) has no estimate unless you [set a rate](/docs/third-party/claude-desktop/configuration#inferencemodelpricing) for that exact ID | `0.0133`, `list` |
| The tab the activity happened in | `cowork` |
| The model identifier, exactly as your provider or configuration identifies the model. For Amazon Bedrock, the identifier can be an inference profile ARN, which includes your AWS region and account ID. Claude Desktop 1.52386.0 and later mask the account ID before sending. For Google Cloud, the identifier can be a resource path that includes your project ID | `claude-sonnet-5` |
| The date and time of the counted activity | `2026-08-27T21:00:01Z` |
| A random identifier for the conversation | `local_c34fa9b2-…` |
| A random identifier for the app installation. Crash reports and product analytics carry the same identifier | `49819623-…` |
| The app version, the operating system type and version, the processor architecture, and a fixed product label | `1.49585.0`, `darwin`, `24.6.0`, `arm64`, `claude-desktop` |

The reports never contain prompts, responses, file names or contents, tool names, tool inputs or outputs, folder or project names, connector names, or host names.

### Claude Code settings downloads

Usage analytics also shows, for each member, whether Claude Code outside Claude Desktop has downloaded your organization's settings. Claude Code in a terminal, an IDE, or a script downloads your settings at sign-in, at each start, and every hour while a session is open. While the **Report desktop usage to this organization** switch is on, Anthropic records these downloads for members whom you [allow to sign in from Claude Code](/docs/third-party/claude-desktop/admin-console-claude-code#turn-on-sign-in-from-claude-code).

* **What each record contains**: the member's Claude account ID, your organization's ID and inference provider, the time, the Claude Code version, and fixed labels such as the product name and the plan type. A record doesn't identify the computer.
* **Where the records appear**: members who can open the **Desktop usage** page see the records in the **Claude Code in terminals and IDEs** column of the **Team** table and in the table's CSV file. The session and token counts on the **Desktop usage** page don't include Claude Code outside Claude Desktop.
* **What a download shows**: only that Claude Code received your settings, not that the settings apply on the member's computer or that a hook ran. To check your settings and hooks, see [Check that your settings apply](/docs/third-party/claude-desktop/admin-console-claude-code#check-that-your-settings-apply).
* **How long Anthropic keeps a record**: 365 days
* **How to stop and delete the records**: see [Stop reporting and delete usage data](#stop-reporting-and-delete-usage-data)

### Stop reporting and delete usage data

Go to **Organization settings > Desktop 3P > Telemetry & updates**:

* **To stop reporting**: turn off the **Report desktop usage to this organization** switch. Users' apps stop reporting at their next configuration check and discard any counts they haven't sent, and Anthropic stops recording Claude Code settings downloads. Turning the switch off hides the counts on the **Desktop usage** page, but doesn't delete counts or records that Anthropic has already stored.
* **To delete stored counts and download records**: click **Delete** next to **Stored usage data**, and then click **Delete usage data**. Anthropic keeps a record of the request, with your organization's ID, the administrator's account ID, and the time.

If you remove a user from the organization, the **Desktop usage** page still includes the user's counts in your totals, and shows the counts without a name or email.

## Audit administrator changes

The Compliance API's [Activity Feed](https://platform.claude.com/docs/en/manage-claude/compliance-activity-feed) keeps an audit record of activity such as Claude sign-ins, a member's role change, and saves of the Claude Desktop configuration and permission policies. The **Compliance API** switch starts Compliance API recording in every organization under the same parent organization, so first check [what it captures](https://platform.claude.com/docs/en/manage-claude/compliance-faq#data-coverage-and-retention) in your other organizations.

1. As the Primary Owner, switch to your deployment's organization and go to [**Organization settings > API**](https://claude.ai/admin-settings/api-access).
2. Turn on the **Compliance API** switch.
3. [Create a key](https://platform.claude.com/docs/en/manage-claude/compliance-api-access) with the `read:compliance_activities` scope.

### Export audit logs

A member with the Owner or Primary Owner role can export your organization's audit logs as a zipped CSV file of events, such as invitations, role changes, and group changes. You don't need to turn on the [**Compliance API**](#audit-administrator-changes) switch or create an API key.

1. Go to **Organization settings > Desktop 3P > Telemetry & updates** and click **Export logs** under **Compliance**.
2. Choose dates within the past 180 days, then click **Export**. You receive an email with a download link that expires after 24 hours.

> [!NOTE]
>
> The file leaves out some administrator changes, such as new API keys and saves of the Claude Desktop configuration and permission policies. The [Activity Feed](#audit-administrator-changes) records these changes, starting when the Primary Owner turns on the **Compliance API** switch.