# Manage the configuration with the Admin API
Source: https://claude.com/docs/third-party/claude-desktop/admin-console-api

Read and replace your Enterprise Admin Console configuration as one JSON document, so you can keep it in version control and apply it from a pipeline.

The configuration that you edit in the [Enterprise Admin Console](/docs/third-party/claude-desktop/admin-console) is also available as one JSON document through the Admin API. You can keep it in version control and apply it from a pipeline.

## Create an Admin API key

1. As the Primary Owner, sign in at [claude.ai](https://claude.ai) and switch to your Claude Desktop deployment's organization.
2. Go to **Organization settings > API** and click **Create key**.
3. Name the key. Select the `read:desktop_config` scope to read the configuration and `write:desktop_config` to replace it. If the scopes are missing, check that you are in the right organization.
4. Copy the key, because you can't view it again.

The examples run in your terminal and read the key from the `ANTHROPIC_ADMIN_KEY` environment variable. They use `--fail-with-body`, which needs curl 7.76 or later. With an older curl, use `--fail`, which discards the error message.

## Read the configuration

Save the configuration to `desktop-config.json`:

```bash theme={null}
curl -sS --fail-with-body https://api.anthropic.com/v1/organizations/desktop_config \
  -H "x-api-key: $ANTHROPIC_ADMIN_KEY" \
  -H "anthropic-version: 2023-06-01" \
  -o desktop-config.json.tmp \
  && mv desktop-config.json.tmp desktop-config.json
```

On an error, your saved copy is kept and the message is in `desktop-config.json.tmp`.

The response has these fields:

| Field | Contents |
| - | - |
| `config` | The organization-wide configuration, in the nested [v2 bootstrap format](/docs/third-party/claude-desktop/bootstrap#response-schema). [Header values](#stored-header-values) appear as a placeholder. |
| `status` | `active` or [`disabled`](#disable-the-configuration) |
| `group_settings` | An object whose `entries` list holds the [per-group permission policies](/docs/third-party/claude-desktop/admin-console#per-group-permission-policies) in rank order, highest first, each with a `group_id` and its `config`. A `group_id` that matches no group is accepted and applies to nobody until a group with that ID exists. |
| `adds`, in an entry of `group_settings` | Optional. By default, a `plugins.marketplaces` list in the entry's `config` replaces the organization-wide list for the group. To give the group the marketplaces from both lists, set `adds` to `["plugins.marketplaces"]`. |
| `version` | An integer that increases with every change. |
| `checksum` | A digest of `config` and `group_settings` as returned. It leaves out `status`, so compare `version` to detect changes. |
| `updated_at` | The time of the last change. |

## Replace the configuration

A write replaces the whole document and accepts only these fields:

* **`config`, `status`, and `group_settings`**: send all of them, even the parts you aren't changing
* **`expected_version`**: the `version` you read, or `0` if nothing is saved yet. The write fails with `409` if anyone changed the configuration after you read it. Without this field, the last writer wins.

Sending `version`, `checksum`, or `updated_at` returns `400`, so the `jq` command removes them:

```bash theme={null}
jq -e 'select(.version != null) | {config, status, group_settings, expected_version: .version}' \
  desktop-config.json > update.json
# Edit update.json, then:
curl -sS --fail-with-body -X POST https://api.anthropic.com/v1/organizations/desktop_config \
  -H "x-api-key: $ANTHROPIC_ADMIN_KEY" \
  -H "anthropic-version: 2023-06-01" \
  -H "content-type: application/json" \
  -d @update.json
```

A successful write returns the stored document. Sending `update.json` unedited doesn't create a new version.

A write goes through the same server checks as a save in the admin console, but the console checks more before it saves. A write can therefore store a connection that users' apps can't use. Put every setting your provider requires in `config`, including [how users authenticate](/docs/third-party/claude-desktop/admin-console#choose-how-users-authenticate-to-your-provider).

Users' apps [pick up the change](/docs/third-party/claude-desktop/admin-console#configuration-updates) as they do a change saved in the console. Owners receive an email alert when a write changes where users' apps connect or sign in, what can run on their devices, or the `status`. The alert names the key by its ID (`apikey_…`).

### Stored header values

Header values you save are never returned. In every `headers` or `customHeaders` map, each stored value reads as the placeholder `[stored on server - enter a new value to replace]`. Sending the placeholder back keeps the stored value.

Send the actual value in these cases, or the write fails with `400`:

* Nothing is stored under that header name yet (a first write, or a renamed header or server)
* The same write changes where those headers are sent, for example with a new `baseUrl`

### Disable the configuration

> [!WARNING]
>
> Setting `status` to `disabled` stops serving the configuration to users' apps, as if none had been saved. A running app isn't interrupted. At its next launch it shows a **Restart required** prompt whose **Restart** button returns the device to standard Claude Desktop, signed out. New sign-ins also stay in standard Claude Desktop.

To serve the configuration again, write `status` as `active`, or go to **Organization settings > Desktop 3P > Connection** and click **Turn on** in the banner. Users who clicked **Restart** then [sign in again](/docs/third-party/claude-desktop/admin-console#user-sign-in-steps).

## Admin API errors

| Status | Meaning |
| - | - |
| `400` | The server refused the document. The message names the field and the rule, for example `config.inference.baseUrl: must not embed credentials in the URL`. Nothing is stored. |
| `401` | The key in `x-api-key` is unknown, deleted, disabled, or expired. |
| `403` | The key lacks the scope the request needs, or isn't an organization-level key. For a missing scope, the message lists the scopes the key has and the one required. |
| `404` | The key was created in an organization other than your Claude Desktop deployment's, the `x-api-key` header is missing or its key is malformed, or (on a read) no configuration has been saved yet. |
| `409` | `expected_version` is not the current version. Read the configuration again and reapply your change. |
| `429` | Admin API requests share a per-organization limit of 100 requests per minute, as described under [Rate limits](https://platform.claude.com/docs/en/manage-claude/user-management#rate-limits). Retry after the number of seconds in the `retry-after` header. |