# Manage Claude Code in the terminal from the Enterprise Admin Console
Source: https://claude.com/docs/third-party/claude-desktop/admin-console-claude-code

Stop deploying managed-settings.json. Apply Enterprise Admin Console settings to Claude Code in the terminal and in VS Code when developers sign in.

The [Enterprise Admin Console](/docs/third-party/claude-desktop/admin-console) can administer settings for Claude Code in the terminal and in VS Code. Each developer signs in to your organization from Claude Code, and Claude Code applies your settings as managed settings and sends model requests to the provider on your **Connection** page.

You can use this to stop deploying `managed-settings.json`. You move most of those settings into the console and remove the file from developers' computers. Developers then get your settings when they sign in.

## Setup steps

Check the [requirements](#before-you-start), then follow these steps in order:

1. [Review the settings you already saved](#review-the-settings-you-already-saved).
2. [Prepare your connection](#prepare-your-connection) to your provider or gateway.
3. If developers' computers have Claude Code managed settings, [move them into the console](#move-your-managed-settings-into-the-console).
4. [Turn on sign-in from Claude Code](#turn-on-sign-in-from-claude-code), for a pilot group first if you can. If you can't, choose a few developers as your pilot.
5. If developers' computers have Claude Code managed settings, [remove them](#remove-the-managed-settings-from-the-computers) from the pilot developers' computers. If you need to keep some, [keep managed settings beside the console](/docs/third-party/claude-desktop/admin-console-claude-code-reference#keep-managed-settings-beside-the-console) instead.
6. On the same day, [send the pilot developers the sign-in instructions](#send-developers-the-sign-in-instructions).
7. [Check that your settings apply](#check-that-your-settings-apply). Then turn on sign-in for everyone else, repeat step 5 on their computers, and send them the instructions.
8. If you want to, [require the sign-in with a small managed settings file](#require-the-sign-in-with-managed-settings).

## How console settings reach Claude Code

While a developer is signed in to your organization from Claude Code, Claude Code does the following on the developer's computer:

* It sends its model requests to your connection, which is the provider or gateway on your **Connection** page
* It follows your console settings, and the developer's own settings files can't override them

Signing in is each developer's choice. If a developer doesn't sign in, or signs in with other credentials, your settings aren't applied in the terminal or in VS Code. The console can't require the sign-in. A small managed settings file on the developer's computer can, but that file also stops Claude Desktop from working on that computer. See [Require the sign-in with managed settings](#require-the-sign-in-with-managed-settings).

While a terminal uses your connection, model requests and their content go from the developer's terminal to your provider or gateway, or to your provider's base URL if you set one. If you set an OpenTelemetry collector, the terminal also sends it telemetry, with the content that you selected. Claude Code contacts Anthropic for the sign-in, for your settings, and for a few other things, such as its own telemetry. For details, see [Where data goes](/docs/third-party/claude-desktop/admin-console-claude-code-reference#where-data-goes).

## Which settings take priority

Claude Code can get settings from three places, from lowest to highest priority:

1. **The developer's own settings files.**
2. **Your console settings.** They arrive when the developer signs in to your organization.
3. **The computer's managed settings.** These are Claude Code settings that you deploy to the developer's computer: a `managed-settings.json` file, an MDM profile on macOS, or a registry policy on Windows. The configuration profile that you deploy for Claude Desktop doesn't count. A registry policy under `HKCU` doesn't count either. A sign-in replaces that policy's settings, except its retention period (`cleanupPeriodDays`).

Each developer's computer has either:

* **No Claude Code managed settings**: a developer signs in, and your settings apply
* **Claude Code managed settings**: Claude Code in the terminal and in VS Code ignores your console completely. Even one setting counts, such as a proxy variable.

To make a computer with managed settings follow your console, do one of these:

* **Remove its Claude Code managed settings**: first [move the settings into the console](#move-your-managed-settings-into-the-console), and then [remove all of them](#remove-the-managed-settings-from-the-computers). After that, you deploy no Claude Code settings to the computer.
* **Keep them, and name your organization in them**: do this if you need a setting that the console can't set, or if you want to require the sign-in. See [Keep managed settings beside the console](/docs/third-party/claude-desktop/admin-console-claude-code-reference#keep-managed-settings-beside-the-console), which also covers [computers that need an API key](/docs/third-party/claude-desktop/admin-console-claude-code-reference#name-your-organization-on-computers-that-need-an-api-key).

## Before you start

Ensure that:

* You're an Owner or Primary Owner of the organization
* You saved the **Connection** page under **Organization settings > Desktop 3P**, with a provider other than Claude Platform on AWS or Claude Models on Google Cloud (Anthropic managed)
* Your developers are members of your organization, like your Claude Desktop users
* Your developers have Claude Code 2.1.336 or later, and the same version of the VS Code extension. Earlier versions ignore the console or follow only part of it. In-app Google, Workforce Identity, and Entra ID sign-in need a later version, so [prepare in-app sign-in](#prepare-in-app-sign-in-to-your-cloud-provider) before developers update.
* Developers on Claude Code's [`stable` release channel](https://code.claude.com/docs/en/setup#configure-release-channel) switch to `latest`, unless `stable` has reached the version that you need. `stable` is about a week behind `latest`. Homebrew's `claude-code` cask and the apt, dnf, and apk install commands in Claude Code's docs use `stable`.
* If you use a **Helper script** on the **Connection** page or an **OTLP headers helper script** on the **Telemetry & updates** page, you [installed it for Claude Code in the terminal](/docs/third-party/claude-desktop/credential-helper#install-the-helper-for-claude-code-in-the-terminal). A script that works in Claude Desktop can fail in the terminal.
* The developer's terminal can reach `api.anthropic.com`, `platform.claude.com`, and your OpenTelemetry collector, if you set one
* The developer's browser can reach `claude.com`, `claude.ai`, `assets-proxy.anthropic.com`, `platform.claude.com`, `captcha.claudeusercontent.com`, `hcaptcha.com`, `*.hcaptcha.com`, and `challenges.cloudflare.com`. If your organization uses single sign-on, the browser also needs to reach `api.workos.com`, `auth.workos.com`, and `sso.claude.com`.

## Review the settings you already saved

Claude Code follows some of the fields on the **Desktop 3P** pages. The values that you saved for Claude Desktop also apply in the terminal. Go to **Organization settings > Desktop 3P**, and check that each value also works for developers.

These fields can change what developers can do, or what you collect from them:

* **OTLP endpoint**, on the **Telemetry & updates** page: if you filled this in, terminals also send OpenTelemetry data to your collector. This includes what you selected under **Content capture**, such as prompts and responses. A different collector that the computer's managed settings name [stops getting that data](/docs/third-party/claude-desktop/admin-console-claude-code-reference#managed-settings-beside-the-console). Claude Code doesn't ask developers first, so [tell them](#send-developers-the-sign-in-instructions). To exclude terminals, add `"env": {"CLAUDE_CODE_ENABLE_TELEMETRY": "0"}` to your [JSON on the **Claude Code** page](#add-claude-code-settings-as-json). This also stops export to a collector that the computer's managed settings name.
* **Allowed egress hosts**, on the **Capabilities** page: if you filled this in, Claude's shell commands run in a sandbox on macOS, Linux, and WSL2. A command that needs a host outside your list, such as a package install, fails. A list that has a `*` entry, or only the entries **Package managers** and **Public web pages (web fetch)**, has no effect in the terminal.
* **Built-in tool policy**, on the **Capabilities** page: if you set an entry to `ask`, Claude Code asks the developer before each call that matches it. In a script that runs `claude -p`, nobody can answer, so Claude Code refuses the call.
* **Allowed plugin MCP servers**, on the **Connectors** page: if you filled this in, Claude Code ignores the MCP servers that developers or their projects set up themselves
* **Allow local MCP servers**, on the **Connectors** page: if this is off, Claude Code 2.1.335 or later doesn't start the local (stdio) MCP servers that developers, projects, and plugins add. Those servers disappear from `/mcp` in Claude Code, so tell developers. A hook that checks tool calls through one of those servers stops checking the calls. The switch doesn't cover servers at a URL, including a `localhost` address. To keep a local server running, or to stop local servers on earlier versions, see [Keep a local MCP server running](/docs/third-party/claude-desktop/admin-console-claude-code-reference#keep-a-local-mcp-server-running).
* **Block nonessential telemetry**, on the **Telemetry & updates** page: if this is on, Claude Code turns off its automatic updates
* **Model list**, on the **Connection** page: developers can pick only the models on your list
* **Credential kind**, on the **Connection** page: if Claude Desktop signs users in to Google Cloud or Microsoft Foundry, Claude Code requires the same sign-in in place of the developer's own cloud credentials, depending on the Claude Code version and your sign-in flow. See [Prepare in-app sign-in to your cloud provider](#prepare-in-app-sign-in-to-your-cloud-provider).
* **Bedrock base URL**, or the same field for another cloud provider, on the **Connection** page: if you filled this in, Claude Code sends model requests to that address. Whoever runs that address receives developers' prompts and what signs each request. See [Check the base URL of a cloud provider](#check-the-base-url-of-a-cloud-provider).

For the full list of fields that Claude Code follows, see [Console settings that Claude Code follows](/docs/third-party/claude-desktop/admin-console-claude-code-reference#console-settings-that-claude-code-follows).

### Add Claude Code settings as JSON

The **Claude Code** page takes JSON in the same format as `managed-settings.json`. Use it for restrictions that have no console field, such as deny rules or a list of blocked models.

Go to **Organization settings > Products > Claude Code**, enter the settings as a JSON object, and click **Save changes**. This example denies reads of the `secrets` folder in the current directory, blocks one model, and turns off workflows:

```json theme={null}
{
  "permissions": {
    "deny": ["Read(./secrets/**)"]
  },
  "deniedModels": ["claude-opus-4-6"],
  "disableWorkflows": true
}
```

Unlike `managed-settings.json`, the JSON takes only [a fixed list of settings](/docs/third-party/claude-desktop/admin-console-claude-code-reference#settings-that-claude-code-applies), and Claude Code ignores the rest. Apart from [`hooks` and `statusLine`](/docs/third-party/claude-desktop/admin-console-claude-code-hooks#add-hooks-and-a-status-line-as-json), no setting in the JSON can run a command or grant a permission. Allow rules and the default permission mode in the JSON don't apply. No setting in the JSON can sign in, choose a provider, or choose a model.

A warning under the editor names the settings that Claude Code ignores. To see what a developer's version of Claude Code ignored, [check that your settings apply](#check-that-your-settings-apply).

The hooks and restrictions in the JSON also apply in Code sessions in Claude Desktop, whether or not developers sign in from Claude Code. This requires Claude Desktop 19.56994.0 or later. Before developers update, check these points:

* **Hooks that you already saved**: they start to run in Code sessions. If `onFailure` is `block`, install the hook's program on every computer that runs Claude Desktop, or Claude Code blocks each tool call that the hook matches.
* **`allowManagedHooksOnly` and `disableAllHooks`**: in Code sessions, these settings also turn off the hooks of the plugins that you deliver through Claude Desktop. To keep such a hook with `allowManagedHooksOnly`, add it to the JSON.
* **`disableSideloadFlags`**: if this is `true` in the JSON, Code sessions start without the plugins that you deliver through Claude Desktop, so the plugins' hooks stop too
* **Computers with Claude Code managed settings**: add `"parentSettingsBehavior": "merge"` to those settings. Otherwise, Claude Code [ignores most of the JSON in Code sessions](/docs/third-party/claude-desktop/code#merge-the-two-policies). If those settings also set `allowManagedHooksOnly` to `true`, add your hooks to them too, because the JSON's hooks don't run in Code sessions there.
* **SSH and WSL sessions**: they follow only the fields on the **Desktop 3P** pages and, in Claude Desktop 20.24353.0 or later, some variables in `env`
* **Telemetry and Web Fetch variables in `env`**: in Claude Desktop 20.24353.0 or later, Code sessions follow `DISABLE_TELEMETRY`, `DO_NOT_TRACK`, `DISABLE_ERROR_REPORTING`, `CLAUDE_CODE_DISABLE_NONESSENTIAL_TRAFFIC`, and `CLAUDE_CODE_DISABLE_WEB_FETCH`. These variables also apply in SSH and WSL sessions, unless a launcher on the host drops them, and beside managed settings that don't set `"merge"`. If you haven't set `otlpEndpoint`, Code sessions outside SSH and WSL also follow `CLAUDE_CODE_ENABLE_TELEMETRY` and the `OTEL_LOG_` variables that you set to `0`, unless the computer's managed settings set the same variable.
* **Feature switches and limits in `env`**: in Claude Desktop 20.24353.0 or later, Code sessions outside SSH and WSL follow the variables that turn off a feature, such as `CLAUDE_CODE_DISABLE_BACKGROUND_TASKS`, and the timeouts and size limits, such as `BASH_MAX_TIMEOUT_MS`
* **Tasks and chats in the Claude tab**: they follow only the fields on the **Desktop 3P** pages and, in Claude Desktop 20.24353.0 or later, some variables in `env` that reduce telemetry to Anthropic. For example, if you use the Claude API and set `DISABLE_TELEMETRY` to `1`, your Claude Code metrics in Claude Console leave out new tasks and chats. To stop product analytics, turn on the **Block nonessential telemetry** switch on the **Telemetry & updates** page.

In Claude Desktop 20.24353.0 or later, these settings in the JSON also apply in Claude Desktop, including values that you saved earlier:

* **`strictKnownMarketplaces` and `blockedMarketplaces`**: when a user adds a plugin marketplace in the app, Claude Desktop refuses a marketplace that these lists don't allow. A marketplace that the user added earlier stays. Its plugins keep working in the Claude tab, but Code sessions on the computer don't load them. In the Code tab, a computer's own managed settings can [replace these lists](/docs/third-party/claude-desktop/code#merge-the-two-policies).
* **`autoMemoryEnabled`**: if this is `false`, Claude Code's own memory is off in Code sessions on the computer
* **`claudeMd`**: Claude follows this text as instructions in Code sessions on the computer
* **`companyAnnouncements`**: the Code tab shows the announcement, except in SSH sessions
* **`disableMobileSimulatorTools`**: if this is `true`, Claude doesn't get its [iOS Simulator](/docs/third-party/claude-desktop/code#ios-simulator) tools

> [!WARNING]
>
> You can also [add hooks and a status line](/docs/third-party/claude-desktop/admin-console-claude-code-hooks#add-hooks-and-a-status-line-as-json). Both settings run commands on the developer's computer, and Claude Code doesn't ask the developer first. Values that you already saved for these two settings apply as soon as a developer has Claude Code 2.1.336 or later. Check the JSON on the **Claude Code** page and in each group's policy.

## Prepare your connection

Ensure that your developers have access to your provider. The sign-in to your organization tells Claude Code where to send requests, but it doesn't give the developer access. What each developer needs depends on your connection:

* **A gateway, or an [Amazon Bedrock proxy that uses Identity provider sign-in (OIDC)](/docs/third-party/claude-desktop/bedrock#sign-in-with-your-identity-provider)**: each developer must be able to sign in to the gateway or proxy. [Prepare your gateway](#prepare-your-gateway).
* **In-app Google, Workforce Identity, or Entra ID sign-in**: [prepare in-app sign-in to your cloud provider](#prepare-in-app-sign-in-to-your-cloud-provider)
* **Any other cloud provider connection**: each developer needs cloud credentials

If you set a base URL for a cloud provider, or you use AWS GovCloud, also make the matching check:

> [accordion] Check the base URL of a cloud provider
>
> If you filled in **Bedrock base URL**, or the same field for another cloud provider, Claude Code sends model requests to that address, as Claude Desktop does. Versions before 2.1.336 use the provider set on the computer, and don't start if the computer sets none.
>
> Check these points:
>
> * **Who runs the address**: whoever runs it receives developers' prompts and what signs each request. That's a token from your **Helper script** or identity provider, a Google Cloud or Azure token, or an AWS signature and session token. It can come from a developer's own cloud sign-in.
> * **Redirects**: enter the final address, because Claude Code doesn't follow a redirect of a model request to another server
> * **The approval prompt**: each developer [approves the address](#what-developers-see-at-sign-in) before an interactive terminal session uses it. Tell developers to expect the prompt.
> * **Sign-in through your identity provider**: if developers sign in to the address this way, [prepare your gateway](#prepare-your-gateway) first
> * **Managed settings on developers' computers**: a cloud credential or custom request headers in the managed settings can stop Claude Code from using your connection. See [Managed settings that conflict with the console](/docs/third-party/claude-desktop/admin-console-claude-code-reference#managed-settings-that-conflict-with-the-console).

> [accordion] Check the hosts for AWS GovCloud
>
> If you use Amazon Bedrock in AWS GovCloud with no **Bedrock base URL**, ensure that the developer's terminal can reach the FIPS endpoints, `bedrock-runtime-fips.<region>.amazonaws.com` and `bedrock-fips.<region>.amazonaws.com`. Claude Desktop uses the same endpoints. Versions before 2.1.336 use `bedrock-runtime.<region>.amazonaws.com` and `bedrock.<region>.amazonaws.com`, so allow both sets of hosts while developers update.

### Prepare your gateway

Follow these steps if your **Connection** page uses a gateway, or an Amazon Bedrock proxy with **Identity provider sign-in (OIDC)** as the **Credential kind**. An Amazon Bedrock proxy is a server that you enter as the **Bedrock base URL**, other than Amazon Bedrock's own endpoints. With **Identity provider sign-in (OIDC)**, developers sign in to the proxy with `/login` in Claude Code, and they need no AWS credentials.

1. If developers sign in through your identity provider, [register the redirect URI for the terminal](#register-the-redirect-uri-for-the-terminal).
2. If your sign-in flow is `broker`, Claude Code in the terminal can't use your gateway or Amazon Bedrock proxy until you [allow browser sign-in](/docs/third-party/claude-desktop/entra-broker#allow-browser-sign-in-where-your-gateway-uses-the-entra-broker). Follow those steps now, but leave the last one, **Turn on both switches**, until you [turn on sign-in from Claude Code](#turn-on-sign-in-from-claude-code).

### Prepare in-app sign-in to your cloud provider

Follow this section if Claude Desktop signs your users in to your cloud provider with [in-app Google sign-in](/docs/third-party/claude-desktop/vertex#in-app-google-sign-in), [in-app Workforce Identity sign-in](/docs/third-party/claude-desktop/vertex#in-app-workforce-identity-sign-in), or [in-app Entra ID sign-in](/docs/third-party/claude-desktop/foundry#in-app-entra-id-sign-in). Claude Code uses the same fields on your **Connection** page as Claude Desktop, and signs developers in from these versions:

* **In-app Google sign-in**: 2.1.340 and later
* **In-app Workforce Identity or Entra ID sign-in**: 2.1.345 and later, unless the sign-in flow is `broker` and you haven't allowed browser sign-in

Where Claude Code signs developers in, it refuses each prompt until the developer signs in with `/login`, and the developer's own cloud credentials don't sign model requests. With in-app Workforce Identity or Entra ID sign-in, Claude Code then also sends the developer's access token to your OpenTelemetry collector if **Collector authentication** is **Reuse the inference credential**. Before developers get this change, [tell them what changes](/docs/third-party/claude-desktop/admin-console-claude-code-reference#what-in-app-sign-in-changes-for-developers).

Set up your sign-in before developers update to the Claude Code version that has it:

> [accordion] In-app Google sign-in
>
> On the **Connection** page, this sign-in is **Vertex AI** with **Interactive sign-in**.
>
> * **Version**: Claude Code 2.1.340 or later. On earlier versions, each developer needs their own Google Cloud credentials instead.
> * **Account**: each developer signs in with a Google account that has access to your project
> * **Network**: the developer's terminal must reach `oauth2.googleapis.com`, and the developer's browser must reach `accounts.google.com`
> * **Registration**: nothing more to register. Claude Code uses the OAuth client that you created for Claude Desktop.

> [accordion] In-app Workforce Identity sign-in
>
> On the **Connection** page, this sign-in is **Vertex AI** with **Workforce Identity**.
>
> * **Version**: Claude Code 2.1.345 or later. On earlier versions, each developer needs their own Google Cloud credentials instead.
> * **Account**: each developer signs in through your identity provider, with an account that your workforce pool gives access to your project
> * **Network**: the developer's terminal must reach your identity provider and `sts.googleapis.com`, and the developer's browser must reach your identity provider
> * **Registration**: if **Workforce Identity sign-in flow** is `browser` or empty, [register the redirect URI for the terminal](#register-the-redirect-uri-for-the-terminal). For `broker`, see [In-app sign-in with the broker flow](#in-app-sign-in-with-the-broker-flow).
>
> Once [sign-in from Claude Code](#turn-on-sign-in-from-claude-code) is on, confirm the registration. Ask one developer who has Claude Code 2.1.345 or later to run `/login` in Claude Code and sign in at your identity provider. The **Google Cloud sign-in** row of `/status` in Claude Code then shows `signed in`.

> [accordion] In-app Entra ID sign-in
>
> On the **Connection** page, this sign-in is **Foundry** with **Interactive sign-in**.
>
> * **Version**: Claude Code 2.1.345 or later. On earlier versions, each developer needs their own Azure credentials instead, or a Microsoft Foundry key if **Azure AI Foundry base URL** is empty.
> * **Account**: each developer signs in with a Microsoft Entra ID account that has access to your Microsoft Foundry resource
> * **Network**: the developer's terminal and browser must reach `login.microsoftonline.com`. If **Entra ID sign-in flow** is `device-code` or empty, the developer's browser must also reach `microsoft.com`.
> * **Registration**: follow the case for your **Entra ID sign-in flow**
>   * **`device-code`, or empty**: nothing more to register. Claude Code needs **Allow public client flows** on the app registration, as Claude Desktop does.
>   * **`browser`**: nothing more to register. Claude Code uses the redirect URI `http://127.0.0.1/callback`, which you registered for Claude Desktop.
>   * **`broker`**: see [In-app sign-in with the broker flow](#in-app-sign-in-with-the-broker-flow)

> [accordion] In-app sign-in with the broker flow
>
> If **Workforce Identity sign-in flow** or **Entra ID sign-in flow** is `broker`, Claude Code 2.1.345 and later signs developers in only after you allow browser sign-in in place of the broker. Browser sign-in is optional, and needs a redirect URI that ends in `/gateway-sign-in/callback`. Until you allow it, each developer needs their own Google Cloud or Azure credentials, as on earlier versions.
>
> If you allow browser sign-in in place of the broker, follow the steps in [Allow browser sign-in where your gateway uses the Entra broker](/docs/third-party/claude-desktop/entra-broker#allow-browser-sign-in-where-your-gateway-uses-the-entra-broker) now, but leave the last step, **Turn on both switches**, until you [turn on sign-in from Claude Code](#turn-on-sign-in-from-claude-code). If sign-in from Claude Code is already on, take the last step after you tell developers.

### Register the redirect URI for the terminal

Register this URI if developers sign in through your identity provider to a gateway or an Amazon Bedrock proxy, or with in-app Workforce Identity sign-in.

At your identity provider, add the terminal's redirect URI to the application that you registered for the same sign-in in Claude Desktop. The URI that you registered for Claude Desktop doesn't work for the terminal. Keep both.

* **Microsoft Entra ID**: under **Mobile and desktop applications**, add `http://127.0.0.1/gateway-sign-in/callback`. If the portal refuses the address, add it in the app manifest as a redirect URI for a public client (mobile and desktop).
* **A provider that also matches the port, such as Okta**: add `http://127.0.0.1:53180/gateway-sign-in/callback`, with your **Redirect port** in place of `53180`
* **A Redirect host of `localhost`**: use `localhost` in place of `127.0.0.1`

> [!WARNING]
>
> If the sign-in flow isn't `broker`, register the URI before developers use these Claude Code versions:
>
> * **2.1.336 or later, with sign-in to an Amazon Bedrock proxy through your identity provider**: until you register the URI, developers who are signed in to your organization can't sign in to the proxy. Claude Code then refuses each prompt with a message that begins `You are not signed in to your organization's gateway`. After you register the URI, developers run `/login` in Claude Code.
> * **2.1.345 or later, with in-app Workforce Identity sign-in**: until you register the URI, `/login` ends on your identity provider's error page, so developers who are signed in to your organization can't send prompts.

## Move your managed settings into the console

Skip this section if developers' computers have no Claude Code managed settings.

Move the settings into the console now. You remove them from the computers later, after you turn on sign-in.

### Where each setting goes

Go through your `managed-settings.json`, MDM profile, or registry policy, and put each setting where the console keeps it:

* **Provider, region, project or resource, base URL, and custom request headers**: check that the **Connection** page has them
* **`availableModels`**: use the **Model list** on the **Connection** page. Put your default `model` first.
* **The sandbox and the hosts it allows**: use **Allowed egress hosts** on the **Capabilities** page. The sandbox settings in the JSON can't turn the sandbox on, so list hosts in this field, with no `*` entry.
* **Restrictions**: copy them into the [JSON on the **Claude Code** page](#add-claude-code-settings-as-json). Examples are `permissions.deny`, `permissions.ask`, `deniedModels`, `deniedMcpServers`, and `sandbox.filesystem.denyRead`. For the rest, see [Settings that Claude Code applies](/docs/third-party/claude-desktop/admin-console-claude-code-reference#settings-that-claude-code-applies). The JSON applies to every developer. For settings that differ by team, use a group's policy.
* **Hooks and `statusLine`**: copy them into the JSON too. See [Add hooks and a status line as JSON](/docs/third-party/claude-desktop/admin-console-claude-code-hooks#add-hooks-and-a-status-line-as-json).
* **`apiKeyHelper`**: use the **Helper script** on the **Connection** page. It takes the path to a program, not a shell command. You still need to [install that program on each computer](/docs/third-party/claude-desktop/credential-helper#install-the-helper-for-claude-code-in-the-terminal).
* **OpenTelemetry export (`CLAUDE_CODE_ENABLE_TELEMETRY` and the `OTEL_` variables)**: use **OTLP endpoint** and the other OTLP fields on the **Telemetry & updates** page. If you [keep managed settings beside the console](/docs/third-party/claude-desktop/admin-console-claude-code-reference#keep-managed-settings-beside-the-console), leave these variables in them until each computer has Claude Code 2.1.331, or 2.1.336 if the computer uses `allowedAdminConsoleOrgUUIDs`. Earlier versions export only where these variables say. If your collector requires a token and some sessions don't use your connection, set an **OTLP headers helper script** before you remove these variables. See [Where data goes](/docs/third-party/claude-desktop/admin-console-claude-code-reference#where-data-goes).

The fields on the **Desktop 3P** pages also apply to Claude Desktop, so check that each value also works in Claude Desktop.

If an entry under `sandbox` or in `disabledMcpjsonServers` starts with `//`, remove one slash, because Claude Code ignores such an entry. Leave `//` in deny and ask rules.

### Settings that the console can't set

Check your managed settings for these before you remove them.

Developers set these themselves from now on:

* **Proxy and certificate variables**: ask developers to set `HTTPS_PROXY` or `NODE_EXTRA_CA_CERTS` in their shell or in their own settings file
* **Cloud credentials in `env`**: each developer needs their own, unless they sign in to an Amazon Bedrock proxy through your identity provider, or Claude Code signs them in with in-app Google, Workforce Identity, or Entra ID sign-in. The **Connection** page can name an AWS profile, a credentials file, or a helper script, but these must already be on the computer.
* **Added directories and `claudeMdExcludes`**: the developer's own settings decide these, even if you keep managed settings

These need managed settings on the computer. If you can't do without one, [keep managed settings beside the console](/docs/third-party/claude-desktop/admin-console-claude-code-reference#keep-managed-settings-beside-the-console):

* **Requiring the sign-in**: a managed settings file applies to every session on the computer. Console settings apply only while the developer is signed in, and a sign-in lasts up to about a month. Without a file, a developer can sign in to another organization, or not sign in at all. See [Require the sign-in with managed settings](#require-the-sign-in-with-managed-settings).
* **The plugins and MCP servers that you install for developers**: the console can't install them in the terminal
* **Allow rules (`permissions.allow`), the default permission mode, `agent`, and `skillOverrides`**: the console can't set these. The computer's values stay in force after the sign-in. This requires Claude Code 2.1.337 or later.
* **`requiredMinimumVersion`, `cleanupPeriodDays`, and `allowedProviders`**: the console has no place for these. Claude Code also ignores anything else that isn't on [the JSON's list](/docs/third-party/claude-desktop/admin-console-claude-code-reference#settings-that-claude-code-applies).
* **`allowManagedPermissionRulesOnly`, `sandbox.filesystem.allowManagedReadPathsOnly`, and Auto mode's deny rules (`autoMode`)**: Claude Code ignores these in the JSON. The **Auto mode rules** field, on the **Capabilities** page, applies to [tasks](/docs/third-party/claude-desktop/unified-claude#what-users-see-with-unified-claude) and Code sessions in Claude Desktop, not to Claude Code in the terminal or in VS Code.

After you remove the managed settings from a computer, their rules also stop applying in Code sessions in Claude Desktop, unless a field on the **Desktop 3P** pages sets them. On Claude Desktop 19.56994.0 or later, restrictions in your JSON also keep applying in Code sessions.

## Turn on sign-in from Claude Code

Turn on the **Allow sign-in from Claude Code in terminals and IDEs** switch, for a pilot group first if you can:

* **For a pilot group, if your organization has a parent organization**: go to **Organization settings > People > Permission policies**, and open the group's policy. In the **Claude Code** section, turn on the switch, and click **Save changes**.
* **For everyone**: go to **Organization settings > Products > Claude Code**, turn on the switch, and click **Save changes**
* **If the sign-in flow of your gateway or Amazon Bedrock proxy is `broker`**: take the last step of [Allow browser sign-in where your gateway uses the Entra broker](/docs/third-party/claude-desktop/entra-broker#allow-browser-sign-in-where-your-gateway-uses-the-entra-broker) instead. It turns on both switches, for a group or for everyone.
* **If the sign-in flow of in-app Workforce Identity or Entra ID sign-in is `broker`, and you want Claude Code to sign developers in with the browser**: take the last step of [Allow browser sign-in where your gateway uses the Entra broker](/docs/third-party/claude-desktop/entra-broker#allow-browser-sign-in-where-your-gateway-uses-the-entra-broker) instead, after the first two steps there. If you turn on only the first switch, the developers' own Google Cloud or Azure credentials sign model requests.

The switch is off by default, and it doesn't affect Claude Desktop. While it's off, a developer who tries to sign in sees a message: `You chose an organization that is managed in Anthropic's Enterprise Admin Console`, and Claude Code doesn't save the sign-in.

If you turn the switch off later, Claude Code won't start for signed-in developers, and it shows why. A session that's already open can keep using your connection and the settings that it already has until the developer exits the session. To stop that session's model requests sooner, [remove the developer's access to your provider or gateway](#remove-a-developer).

## Remove the managed settings from the computers

Skip this section if developers' computers have no Claude Code managed settings.

Remove the `managed-settings.json` file and any drop-in files, the MDM profile, or the registry policy for Claude Code from the pilot developers' computers. Leave the Claude Desktop configuration profile in place.

* **Remove all of it**: if one setting stays behind, the computer still ignores your console. A developer who signs in there sees a message: `Signed in to the organization` and `The organization's settings won't apply on this computer, because the computer's own managed settings take priority.` Their own Claude login or API key can also stop working, until you finish the removal or they run `claude auth logout`.
* **Send the sign-in instructions straight away**: until a developer signs in, neither the old file nor your console settings apply on that computer

## Send developers the sign-in instructions

Send each developer a message with these items.

* The name of the organization to select in the browser
* How to get credentials for your provider, or how to sign in to your gateway, Amazon Bedrock proxy, Google Cloud, or Microsoft Foundry
* How to set a proxy or a certificate, if your managed settings used to set one
* What your OpenTelemetry collector gets from their sessions, if you set one
* What your administrators can see when Claude Code downloads your settings, if [usage analytics](/docs/third-party/claude-desktop/admin-console-analytics#claude-code-settings-downloads) is on
* The sign-in steps, and what the sign-in changes

You can start from this text:

```text wrap theme={null}
We now manage Claude Code from our admin console. Please sign in on each computer you use.

1. Install or update the claude command to 2.1.336 or later. <If we use in-app Google sign-in:> You need 2.1.340 or later. <If we use in-app Workforce Identity or Entra ID sign-in:> You need 2.1.345 or later. If the update stops at an earlier version, switch to the latest release channel (https://code.claude.com/docs/en/setup#configure-release-channel). If you use the VS Code extension, update it too.
2. <How to get credentials for our provider. How to set our proxy or certificate, if you need one.>
3. In your terminal, run: claude auth login
4. The browser may ask you to sign in with your email. Select <organization name> and click Authorize. If the browser shows a code, paste it into the terminal.
5. Check that the terminal prints "Signed in to the organization". If it also says that the settings won't apply on this computer, send us that message. If it prints "Login successful." instead, you picked another account, so run the command again.
6. Close any open Claude Code sessions. Then run: claude <If we use a gateway or set a base URL:> Claude Code asks you to approve our address. Select: Yes, I trust these settings
7. <If our gateway or Amazon Bedrock proxy has its own sign-in, or Claude Code signs us in with in-app Google, Workforce Identity, or Entra ID sign-in:> In Claude Code, run /login and follow the steps.
   <If that sign-in goes through our identity provider, Google, or Microsoft Entra ID:> If you use VS Code, run this in a terminal instead: claude auth login --organization-gateway
   <If our Entra ID sign-in flow is device-code or empty:> Enter the code from Claude Code on Microsoft's page in your browser. Claude Code then asks you to confirm the sign-in. Select "Yes, continue" only if Claude Code shows your own account, or, if Claude Code shows no account, only if you entered the code yourself. Otherwise, select "No, cancel". In claude auth login --organization-gateway, type y and press Enter in place of "Yes, continue", and press Enter alone in place of "No, cancel".

While you're signed in, every Claude Code session on this computer uses our provider and settings, in any project, in the terminal and in VS Code. Remote Control, cloud sessions, voice mode, and connectors from your claude.ai account aren't available.

<If we set an OpenTelemetry collector:> Claude Code also sends telemetry about your sessions to us. It includes your computer user name and usage figures such as token counts. <If End-user attribution is on:> It also includes your sign-in name or email. <If we collect computer names:> It also includes your computer's name and ID. <If we capture content:> It also includes your prompts, Claude's responses, and tool inputs and outputs. We choose what it includes. To see where it goes and what it includes, run /status in Claude Code and read the Telemetry row.

<If usage analytics is on:> Claude Code downloads our settings when you sign in, at each start, and every hour while a session is open. Anthropic records these downloads. A record includes your Claude account ID, the time, and your Claude Code version. Our administrators can see these records next to your name and email.

The sign-in lasts up to about a month. When Claude Code says that your organization sign-in has ended, run claude auth login again. <If step 7 applies to us:> Then do step 7 again.
```

### What developers see at sign-in

Developers may also see these, or ask you about them:

* **`The organization's settings won't apply on this computer`**: the computer has Claude Code managed settings, so the computer ignores your console. For the ways to fix this, see [Which settings take priority](#which-settings-take-priority).
* **Managed settings require approval**: in an interactive terminal session, Claude Code asks the developer to approve some of your settings before it uses them, such as your gateway's address or your provider's base URL. To approve, the developer selects **Yes, I trust these settings**. If they decline, Claude Code exits and asks again at the next start. `claude -p` and the VS Code extension don't ask, and they use the settings immediately.
* **Select login method**: the developer selects **Your organization** if it's listed, and otherwise **Claude account with subscription**. Then they select your organization in the browser again.
* **`Could not load AWS credentials`, or the same for Google Cloud or Azure**: the developer has no working credentials for your cloud provider
* **A gateway or Amazon Bedrock proxy that has its own sign-in**: the developer signs in a second time, with `/login` in Claude Code. Until they do, Claude Code refuses each prompt and tells them what to do. If the sign-in goes through your identity provider, developers who use VS Code run `claude auth login --organization-gateway` in a terminal instead. With an Amazon Bedrock proxy, developers who use VS Code then start the conversation again.
* **`ask your administrator to add the address ending in /gateway-sign-in/callback`**: with a gateway, an Amazon Bedrock proxy, in-app Workforce Identity sign-in, or browser sign-in in place of the `broker` flow, Claude Code shows this hint while the developer signs in with the browser. If the sign-in page says that the redirect address isn't registered, [register the redirect URI for the terminal](#register-the-redirect-uri-for-the-terminal). If the sign-in flow is `broker`, [add the redirect URI for browser sign-in](/docs/third-party/claude-desktop/entra-broker#allow-browser-sign-in-where-your-gateway-uses-the-entra-broker).
* **The VS Code panel stays on its sign-in screen, with a gateway**: the developer updates the VS Code extension to 2.1.336 or later
* **`Your organization blocks MCP servers that run on this computer`, or `limited by your admin` in `/mcp`**: **Allow local MCP servers** is off. `claude mcp add` also refuses a local server, with the message `not allowed by enterprise policy`. To allow a server, see [Keep a local MCP server running](/docs/third-party/claude-desktop/admin-console-claude-code-reference#keep-a-local-mcp-server-running).
* **How to get their own account back**: the developer runs `claude auth login` and selects their own account. To sign out of everything, they run `claude auth logout`. Developers who use VS Code run these commands in a terminal.

For messages from in-app Google, Workforce Identity, or Entra ID sign-in, see [In-app sign-in messages](/docs/third-party/claude-desktop/admin-console-claude-code-reference#in-app-sign-in-messages).

## Check that your settings apply

Ask one developer to start `claude` and run `/status` in Claude Code. Check these rows:

* **Setting sources**: the row includes `Enterprise managed settings (remote)`. That's Claude Code's name for your console settings.
* **API provider**, if you use a cloud provider: the row names your provider and ends with `(chosen by your organization)`
* **Bedrock base URL**, or the same row for another cloud provider, if you set a base URL: the row shows your address
* **Anthropic base URL**, if you use a gateway: the row shows your gateway's address, and no row says that your connection `isn't used`
* **Gateway sign-in**, if developers sign in through your identity provider: the row shows the developer's sign-in name and your identity provider's host
* **Google Cloud sign-in** or **Microsoft Foundry sign-in**, if Claude Code signs developers in to your cloud provider: the row shows `signed in`. For details, or if the row is missing, see [Status rows for in-app sign-in](/docs/third-party/claude-desktop/admin-console-claude-code-reference#status-rows-for-in-app-sign-in).
* **Telemetry**, if you filled in **OTLP endpoint**: the row shows your collector's host with `(set by your organization)` and the content that Claude Code sends
* **Managed settings (remote)**: this row appears only if Claude Code has something to tell you. It gives the cause of any problem, and it names the settings in your JSON that Claude Code ignored. It also names which [settings that run commands](/docs/third-party/claude-desktop/admin-console-claude-code-reference#settings-that-run-commands) Claude Code took from your JSON. The row also tells you when **Allow local MCP servers** is off. If it says that your connection `isn't used`, it names the cause. See [A gateway or base URL that Claude Code can't use](/docs/third-party/claude-desktop/admin-console-claude-code-reference#credentials-and-gateways), [Managed settings that conflict with the console](/docs/third-party/claude-desktop/admin-console-claude-code-reference#managed-settings-that-conflict-with-the-console), or, if it names `hooks`, [Settings that run commands](/docs/third-party/claude-desktop/admin-console-claude-code-reference#settings-that-run-commands).

You can also [see which developers downloaded your settings](/docs/third-party/claude-desktop/admin-console-claude-code-reference#see-which-developers-downloaded-your-settings) and [check your hooks on every computer](/docs/third-party/claude-desktop/admin-console-claude-code-hooks#check-your-hooks-on-every-computer).

## Require the sign-in with managed settings

The console alone can't require the sign-in. The console settings that Claude Code applies at sign-in are a client-side control, not a security boundary. If a developer signs out or never signs in, they can keep using Claude Code with their own provider, Claude login, or API key in the terminal and in VS Code, and none of your settings apply there.

> [!WARNING]
>
> Don't set `enforceAnthropicSignIn` or `requiredMinimumVersion` on a computer that also runs Claude Desktop on your provider.
>
> * **`enforceAnthropicSignIn`**: Claude Code also refuses the sessions that Claude Desktop starts, even when the developer is signed in. This stops sessions in the Claude and Code tabs, and scheduled tasks.
> * **`requiredMinimumVersion`**: Claude Desktop runs its own copy of Claude Code, which updates only with Claude Desktop. While that copy is older than the minimum, none of Claude Desktop's sessions start.
>
> On those computers, deploy `forceLoginOrgUUID` without those keys, and put `"parentSettingsBehavior": "merge"` next to it. The computer then refuses other organizations, but it doesn't require the sign-in. Without `parentSettingsBehavior`, Claude Code ignores the settings that Claude Desktop passes to its sessions, including the sandbox for Code sessions.

To require the sign-in, first turn on sign-in from Claude Code. If you removed your managed settings, you then deploy one small file, the only one that you still deploy. If you kept them, you add the keys to them. These are the keys:

```json theme={null}
{
  "forceLoginOrgUUID": "xxxxxxxx-xxxx-xxxx-xxxx-xxxxxxxxxxxx",
  "enforceAnthropicSignIn": true,
  "requiredMinimumVersion": "2.1.336"
}
```

* **`forceLoginOrgUUID`**: makes the computer follow your console and refuse other organizations, as described in [Keep managed settings beside the console](/docs/third-party/claude-desktop/admin-console-claude-code-reference#keep-managed-settings-beside-the-console). By itself, it doesn't require the sign-in. A developer who never signed in, or who signed out with `claude auth logout`, can still start a session on a cloud provider. Ask developers to remove their Anthropic API keys first, because Claude Code doesn't start a session that has one. On a computer that uses `allowedAdminConsoleOrgUUIDs`, keep that setting in place of `forceLoginOrgUUID`.
* **`enforceAnthropicSignIn`**: a session on a cloud provider or a gateway starts only if the developer is signed in to your organization. Write `true` without quotation marks, or Claude Code doesn't start.
* **`requiredMinimumVersion`**: blocks earlier versions, including the ones that ignore `enforceAnthropicSignIn`. Developers on Claude Code's [`stable` release channel](https://code.claude.com/docs/en/setup#configure-release-channel) can't start Claude Code until that channel reaches this version. Move them to `latest` before you deploy this key.

If you set a retention period under `HKCU` on Windows, add it to this file as `cleanupPeriodDays`. Claude Code ignores `HKCU` once the computer has managed settings.

To test the requirement, ask a developer who has never signed in, or who has run `claude auth logout`, to run `claude`. Claude Code prints a message, `This computer's managed settings require a sign-in to Anthropic`, and exits. If Claude Code starts instead, check that its version is 2.1.336 or later, and that developers' accounts can read the file.

For other ways around your settings, see [Security considerations](/docs/third-party/claude-desktop/admin-console-claude-code-reference#security-considerations).

## When setting changes take effect

Claude Code downloads your current settings every time it starts. An open session checks again every hour and applies most changes without a restart. A change to your connection, your **Model list**, or your OpenTelemetry export applies the next time the developer starts Claude Code.

While a developer is signed in, Claude Code doesn't start if it can't reach Anthropic to download your settings.

## When a sign-in ends

A sign-in lasts up to about a month. After the sign-in ends, Claude Code doesn't start. It prints a message that begins `Claude Code didn't start because your organization sign-in has ended`, and exits. The same thing happens at each later start until the developer takes one of these steps:

* **Sign in to your organization again**: the developer runs `claude auth login` in their terminal and selects your organization. In VS Code, the developer clicks **Sign in again** in the chat tab and selects your organization. If VS Code doesn't show **Sign in again**, the developer uses the terminal. When the sign-in ends, Claude Code also removes the developer's sign-in to your gateway or Amazon Bedrock proxy, or their in-app Google, Workforce Identity, or Entra ID sign-in. To sign in there again, the developer runs `/login` in Claude Code. If that sign-in goes through your identity provider, Google, or Microsoft Entra ID, developers who use VS Code run `claude auth login --organization-gateway` in a terminal instead.
* **Use their own account**: the developer runs `claude auth login` in their terminal and selects their own account, if the computer's managed settings allow that account
* **Sign out**: the developer runs `claude auth logout` in their terminal. This command signs the developer out of all accounts and removes the developer's saved MCP server logins and plugin secrets.

After the developer uses their own account or signs out, your console settings don't apply to Claude Code on that computer. On a computer whose managed settings set `enforceAnthropicSignIn`, the message names only the first step.

Plan for these cases:

* **Computers with another provider**: after the sign-in ends, Claude Code doesn't switch to the developer's own cloud provider account, or to a provider or key in managed settings that name your organization. Claude Code doesn't start on these computers either.
* **Scheduled jobs and CI jobs**: a job that runs under a developer's sign-in can't start Claude Code after the sign-in ends. See [Keep scheduled jobs and CI jobs running](/docs/third-party/claude-desktop/admin-console-claude-code-reference#keep-scheduled-jobs-and-ci-jobs-running).

Versions before 2.1.336 refuse at most one start, and can then start without your connection. In Claude Code 2.1.336, the message begins `Claude Code did not start because your sign-in to your organization has ended`.

### Warnings before a sign-in ends

In the last 7 days before the end date of a sign-in to your organization, Claude Code 2.1.347 and later warns the developer about that date:

* **Interactive terminal sessions**: the start screen shows a warning such as `Your organization sign-in expires in 3 days`. The VS Code chat tab doesn't show the warning.
* **`claude -p` with text output**: Claude Code prints a line to stderr that begins `Warning: your organization sign-in expires`

To sign in again before the end date, the developer runs `claude auth login` in their terminal and selects your organization.

To check the end date, the developer runs `claude auth status --text` in their terminal. For jobs that use the Agent SDK or JSON output, read the date from `credential_expires_at` in any result message.

## Remove a developer

When a developer leaves, do these steps in order:

**1. Remove their access to your provider or gateway**

Removing them from the organization doesn't change that access. Also take the step for the way they sign in:

* **A gateway or an Amazon Bedrock proxy, through an identity provider**: revoke their sessions at the identity provider
* **In-app Google sign-in**: remove their Google account's access to your project
* **In-app Workforce Identity sign-in**: revoke their sessions at your identity provider
* **In-app Entra ID sign-in**: revoke their sessions in Microsoft Entra ID

With a gateway, an Amazon Bedrock proxy, or in-app Workforce Identity or Entra ID sign-in, Claude Code can keep using a token that it already holds until that token expires.

**2. Ask them to sign out**

The developer runs `claude auth logout` in their terminal. The command signs the developer out and deletes the stored copy of your settings. If they can't run the command, go on to the next step.

**3. Remove them from the organization**

Anthropic then revokes the developer's sign-in, and later sessions don't use your connection. If the developer didn't sign out, Claude Code then doesn't start on their computer until they run `claude auth logout` or sign in to their own account. A session that's already open can keep using your connection until the developer exits it.