# Add Claude Code hooks and a status line from the Enterprise Admin Console
Source: https://claude.com/docs/third-party/claude-desktop/admin-console-claude-code-hooks

Deliver hooks and a status line to Claude Code in the terminal from the Enterprise Admin Console, and check that the hooks run on each computer.

If you [manage Claude Code in the terminal from the Enterprise Admin Console](/docs/third-party/claude-desktop/admin-console-claude-code), the JSON on the **Claude Code** page can set [`hooks`](https://code.claude.com/docs/en/hooks) and `statusLine`. Both settings run commands on the developer's computer. Claude Code applies them as managed settings and doesn't ask the developer first.

The two settings require Claude Code 2.1.336 or later. Earlier versions ignore them and still use your connection.

## Add hooks and a status line as JSON

Before you start, check [when your hooks don't apply](#when-claude-code-runs-without-your-hooks). On some computers, setting `hooks` stops Claude Code from using your connection.

**1. Install the program on each computer**

The console delivers the setting but doesn't install the program. If the program is missing and `onFailure` is `block`, Claude Code blocks each tool call that the hook matches.

**2. Write the hook**

Write each hook with `args` and a full path. Claude Code then starts the program directly, without a shell.

A hook in the organization-wide JSON applies on macOS, Linux, and Windows alike. If the program's path differs by operating system, and your organization has a parent organization, set the hook in the policy of a group whose developers all use that system.

This example runs a program before Claude uses its Write, Edit, or NotebookEdit tool, and blocks the change if the program fails:

```json theme={null}
{
  "hooks": {
    "PreToolUse": [
      {
        "matcher": "Write|Edit|NotebookEdit",
        "hooks": [
          {
            "type": "command",
            "command": "/opt/corp/bin/license-scan",
            "args": ["--stdin"],
            "onFailure": "block"
          }
        ]
      }
    ]
  }
}
```

A hook can also approve a tool call. If your hook answers `allow`, Claude Code runs the call without asking the developer, unless a deny or ask rule matches the call. A Bash command that your hook approves runs outside the sandbox by default. See [the limits of the sandbox](#how-hooks-and-the-status-line-combine-with-other-settings).

**3. Save the JSON**

If your organization has a parent organization, try your hooks in one group's policy first. If a `PreToolUse` hook has a value that Claude Code can't read, Claude Code loads none of your hooks. Claude Code shows the developer a settings error at each start, and the developer can continue without your hooks.

Add the settings to the JSON, and click **Save changes**:

* **For a group**: go to **Organization settings > People > Permission policies**, and open the group's policy. The policy's JSON is in its **Claude Code** section.
* **For everyone**: go to **Organization settings > Products > Claude Code**

**4. Test the hook**

After a developer starts Claude Code again, the **Managed settings (remote)** row of `/status` in Claude Code names which of `hooks` and `statusLine` Claude Code took from your JSON. It names `hooks` even if Claude Code couldn't read them, and the settings error at the start says so.

A misspelled name inside a hook, such as `onfailure`, or a misspelled matcher gives no warning, so test a change that your hook must block.

## When Claude Code runs without your hooks

Check for these cases, among others:

* **A developer uses Claude Desktop**: on Claude Desktop 19.56994.0 or later, your hooks run in [Code sessions on the developer's computer](/docs/third-party/claude-desktop/admin-console-claude-code#add-claude-code-settings-as-json), but not in SSH or WSL sessions, tasks, or chats. On a computer with Claude Code managed settings, your hooks run in Code sessions only if those settings have `"parentSettingsBehavior": "merge"` and don't set `allowManagedHooksOnly` to `true`.
* **A computer has Claude Code managed settings that don't name your organization**: Claude Code in the terminal and in VS Code [ignores your console completely](/docs/third-party/claude-desktop/admin-console-claude-code#which-settings-take-priority)
* **A computer doesn't accept your organization's commands**: a computer applies `hooks` and `statusLine` only if it [accepts your organization's commands](/docs/third-party/claude-desktop/admin-console-claude-code-reference#settings-that-run-commands). A computer with no managed settings accepts them, unless another organization's commands ran in the developer's user account in the last 30 days. If your JSON sets `hooks`, Claude Code doesn't use your connection on a computer that doesn't accept them, and doesn't start there unless the developer or the computer sets a provider.
* **The gateway's own settings apply**: if [**Gateway-managed Claude Code**](/docs/third-party/claude-desktop/admin-console-claude-code-reference#credentials-and-gateways) is on with **Interactive sign-in** and no identity provider, the gateway's own settings apply after a developer runs `/login` in Claude Code. Neither `hooks` nor `statusLine` then applies, on any computer.
* **A developer signs out or uses `--bare`**: a developer who signs out, or who starts `claude` with `--bare`, uses Claude Code in the terminal without your hooks. To stop both, [require the sign-in with managed settings](/docs/third-party/claude-desktop/admin-console-claude-code#require-the-sign-in-with-managed-settings). Claude Code then refuses `claude --bare`, and refuses a session on a cloud provider or a gateway for a developer who isn't signed in. For other ways around your settings, see [Security considerations](/docs/third-party/claude-desktop/admin-console-claude-code-reference#security-considerations).
* **A developer has a version before 2.1.336**: to stop Claude Code versions that ignore your hooks from starting, set `requiredMinimumVersion` in the computer's managed settings. For the steps, see [Require the sign-in with managed settings](/docs/third-party/claude-desktop/admin-console-claude-code#require-the-sign-in-with-managed-settings).

## How hooks and the status line combine with other settings

`hooks` and `statusLine` combine with other settings this way:

* **The computer's managed settings**: in the terminal and in VS Code, the computer's hooks and your hooks both run. Your status line replaces the computer's status line. If you set none, the computer's status line shows. Before Claude Code 2.1.337, the computer's status line doesn't show, even if you set none.
* **The developer's own settings**: the developer's hooks also run, unless you set `allowManagedHooksOnly`. The developer's `disableAllHooks` doesn't stop your hooks. Your status line shows in place of the developer's status line. The VS Code panel has no status line.
* **The sandbox**: a hook can approve a tool call. Claude Code then runs the call without asking the developer, unless a deny or ask rule matches the call. A Bash command that your hook approves runs outside the sandbox if nothing turns the sandbox on.
  * To turn the sandbox on, list hosts in **Allowed egress hosts**, with no `*` entry, or use the computer's managed settings. `sandbox.enabled` in your JSON doesn't turn the sandbox on.
  * Whichever setting turns the sandbox on, the command still runs outside it on native Windows, or where the sandbox can't start. A command that the developer excludes from the sandbox also runs outside it.
* **A group's policy**: hooks in a policy add to the organization-wide ones. `disableAllHooks` set to `true` in a policy turns off your hooks and status line for that group. It also turns off the developers' own hooks and status lines. The computer's hooks and status line still run.

## Check your hooks on every computer

`/status` in Claude Code shows one computer. To see every computer that sends telemetry, use your own OpenTelemetry collector. Fill in **OTLP endpoint** on the **Telemetry & updates** page. Then add this `env` entry to your JSON on the **Claude Code** page, beside your `hooks`, so that the data includes the computer's name. Claude Code doesn't send the name to Anthropic.

```json theme={null}
{
  "env": {
    "OTEL_RESOURCE_INCLUDE_HOST": "1"
  }
}
```

Each session then sends these log events to your collector. A record's body is the event's name, such as `claude_code.hook_registered`. Its `event.name` attribute is the same name without `claude_code.`.

| Event | What it shows | Attributes to use |
| :- | :- | :- |
| `claude_code.managed_settings_resolved` | Claude Code received your console settings | `managed_settings.trigger` is `startup`, and `managed_settings.sources` includes `remote` |
| `claude_code.hook_registered`, one for each hook | Claude Code loaded a managed hook | `hook_source` is `policySettings`, with `hook_event` and `hook_type` |
| `claude_code.hook_execution_complete` | Claude Code ran the hooks for an event | `hook_event`, `hook_name`, `num_success`, `num_blocking`, `num_non_blocking_error` |

`hook_name` holds the event and the tool, such as `PreToolUse:Write`. Each record also has `session.id`, `process.owner`, and, unless **End-user attribution** is off, `enduser.id`. The resource of each record has `host.name`, and the Claude Code version as `service.version`. For the full list of attributes, see [Monitoring](https://code.claude.com/docs/en/monitoring-usage) in the Claude Code docs.

Use the events to answer these questions for the period that you check:

* **Which computers have the hook**: list the `host.name` values of the `hook_registered` events whose `hook_source` is `policySettings` and whose `hook_event` is your hook's event
* **Which sessions started without the hook**: find each `session.id` that has a `managed_settings_resolved` event whose `managed_settings.trigger` is `startup`, but no `hook_registered` event for your hook. Group these sessions by `service.version`, because Claude Code versions before 2.1.336 ignore your hooks. These versions also leave out `host.name`, so use `enduser.id` or `process.owner` for them. On 2.1.336 or later, one cause is a computer that doesn't [accept your organization's commands](/docs/third-party/claude-desktop/admin-console-claude-code-reference#settings-that-run-commands).
* **Whether the hook ran and blocked**: for each `host.name`, total each of `num_success`, `num_blocking`, and `num_non_blocking_error` of the `hook_execution_complete` events whose `hook_event` is your hook's event. The counts arrive as text, so convert them to numbers first.

The events have these limits:

* **A session that sends nothing doesn't appear**: this covers a developer who is signed out, and the sessions under **Which sessions send** in [Where data goes](/docs/third-party/claude-desktop/admin-console-claude-code-reference#where-data-goes). A signed-out developer's sessions run without your hooks, even on a computer that's on your list. Compare the computers in your collector with your organization's own list of computers.
* **The events don't tell your hook from the computer's own**: `hook_registered` gives only the hook's event and type, not its program. A hook from the computer's managed settings also shows `policySettings`.
* **`hook_execution_complete` counts every hook for the event together**: this includes the developer's own hooks, unless you set `allowManagedHooksOnly`
* **`num_blocking` also counts a hook that didn't run**: with `onFailure` set to `block`, a missing program or a timeout blocks the tool call