# How Claude Code in the terminal applies your console settings
Source: https://claude.com/docs/third-party/claude-desktop/admin-console-claude-code-reference

Look up which Enterprise Admin Console settings Claude Code in the terminal applies, how it uses your connection, and where data goes.

Look up which [Enterprise Admin Console](/docs/third-party/claude-desktop/admin-console) settings Claude Code applies in the terminal and in VS Code, how it handles credentials and gateways, how to keep managed settings beside the console, where data goes, and what the settings can't prevent.

> [!NOTE]
>
> To set up Claude Code in the terminal, see [Manage Claude Code in the terminal from the Enterprise Admin Console](/docs/third-party/claude-desktop/admin-console-claude-code).

## Console settings that Claude Code follows

This table shows the fields under **Organization settings > Desktop 3P** that Claude Code follows:

| Page | Field | Effect in the terminal |
| - | - | - |
| **Connection** | **Inference provider**, and the fields for that provider | Sends model requests to that provider or gateway, unless the provider is [Claude Platform on AWS or Claude Models on Google Cloud (Anthropic managed)](/docs/third-party/claude-desktop/admin-console#limitations) |
| **Connection** | **Model list** | `/model` in Claude Code lists your models. Developers can pick only the models on your list. |
| **Connection** | **Tier alias** and **Max effort**, on an entry in the **Model list** | Uses that model for the tier, as with `--model haiku`. Developers can't raise that model's effort above the level that you set. |
| **Capabilities** | **Disabled built-in tools** | Claude can't use the [tools](https://code.claude.com/docs/en/tools-reference) you list. Claude Code 2.1.358 and earlier don't remove a web tool that you set to [**Code only**](/docs/third-party/claude-desktop/web-tools#disabling-web-tools). |
| **Capabilities** | **Built-in tool policy** | Asks the developer before a call that matches an `ask` entry, and refuses it where nobody can answer, as in `claude -p`. `allow` entries have no effect. Requires Claude Code 2.1.339 or later. |
| **Capabilities** | **Disable bypass permissions mode** | Refuses bypass permissions mode |
| **Capabilities** | **Allow Auto mode** | When it's off, developers can't use Auto mode |
| **Capabilities** | **Allowed egress hosts** | On macOS, Linux, and WSL2, Bash commands run in the [sandbox](https://code.claude.com/docs/en/sandboxing). They can reach the hosts you list, your OpenTelemetry endpoint, and `api.anthropic.com` unless **Block nonessential telemetry** is on. A developer can exclude a command from the sandbox in their own settings. On native Windows, or where the sandbox can't start, the list doesn't limit Bash commands. A list that has a `*` entry has no effect in the terminal. **Package managers**, **Public web pages (web fetch)**, and other entries that are [objects](/docs/third-party/claude-desktop/web-tools#open-public-pages-or-package-sites) have no effect in the terminal either. If the list holds nothing else, it doesn't turn the sandbox on, so Bash commands can reach every host. |
| **Capabilities** | **Block reads outside working directories** | Claude's file tools can't read files outside the session's working directories. Claude Code asks before a Bash command that names such a path. |
| **Capabilities** | **Enable tool search** | At a gateway, Claude Code uses [MCP tool search](/docs/third-party/claude-desktop/gateway-requirements#mcp-tool-search) unless this is off. Requires Claude Code 2.1.359 or later. |
| **Capabilities** | **Skip WebFetch domain check** | Skips the [domain safety check](https://code.claude.com/docs/en/data-usage#webfetch-domain-safety-check) |
| **Capabilities** | **Disable bundled skills and workflows** | Turns off the bundled skills and workflows |
| **Connectors** | **Allowed plugin MCP servers** | Connects only to remote MCP servers whose URL matches an entry, apart from built-in servers and the computer's managed servers. Ignores the servers in developers' and projects' settings. |
| **Connectors** | **Blocked plugin MCP servers** | Doesn't connect to remote MCP servers whose URL matches an entry, including ones that developers add themselves |
| **Connectors** | **MCP tool call timeout** | Sets the default time limit for an MCP tool call |
| **Connectors** | **Managed MCP servers** | Not added in the terminal. Each entry's **Tool policy** applies to a plugin's MCP server with the same name or URL. |
| **Connectors** | **Allow local MCP servers** | When it's off, Claude Code doesn't start the local (stdio) MCP servers that developers, projects, and plugins add, including plugins from your **Plugin marketplaces**. In sessions that use the developer's sign-in to your organization, Claude Code also follows the switch in VS Code, in `claude -p` scripts, and in Agent SDK apps. The switch doesn't cover servers that Claude Code reaches at a URL, including a `localhost` address. Requires Claude Code 2.1.335 or later. For exceptions and earlier versions, see [Keep a local MCP server running](#keep-a-local-mcp-server-running). |
| **Plugins** | **Plugin marketplaces** | `/plugin` in Claude Code lists your marketplaces as `offered by your organization`. It skips some, such as ones that need a helper script or that set [a level for each plugin](/docs/third-party/claude-desktop/plugin-marketplaces#set-a-level-for-each-plugin). Developers can't use the plugin directory (`/plugin directory`), and plugins installed from it don't load. |
| **Plugins** | **Organization plugin settings** | On a plugin's MCP server with that **Server name**, Claude can't use a tool set to **Blocked**. Claude Code asks before it uses a tool set to **Ask each time**. If **Managed MCP servers** has an entry with the same name, Claude Code uses only that entry's **Tool policy**, even if the entry has none. Set **Blocked** and **Ask each time** there. |
| **Telemetry & updates** | **Block essential telemetry** | Sends no [error reports](https://code.claude.com/docs/en/data-usage#telemetry-services) |
| **Telemetry & updates** | **Block nonessential telemetry** | Turns off automatic updates and `/feedback` |
| **Telemetry & updates** | **OTLP endpoint** and the other OTLP fields | Sends OpenTelemetry data to [your collector](#where-data-goes). **Desktop telemetry export level** has no effect in the terminal. In Claude Code 2.1.339 and later, **Telemetry attribute length limit** sets the [content length limit](/docs/third-party/claude-desktop/telemetry-export#content-length-limit). This value replaces a limit that the developer or the computer sets. While this field is set, prompts, `tool_parameters`, and tool errors have no length limit, even if the computer sets one. Earlier versions ignore this field. |
| **Appearance** | **End-user attribution** | When it's off, the data sent to your collector leaves out `enduser.id` |

If you block an MCP server that the developer added and that's already running, the server keeps answering in that session. If you turn off **Allow local MCP servers** while a local server from the developer's or the project's settings is running, the server keeps running until the session ends.

### Keep a local MCP server running

To keep a local server running while **Allow local MCP servers** is off, add the server to an `allowedMcpServers` list in the [JSON](#claude-code-settings-as-json) on the **Claude Code** page. Before you edit the JSON, check whether any of these cases applies to you:

* **A list in the computer's managed settings**: the list in your JSON replaces the computer's `allowedMcpServers` list. Copy the computer's entries into your JSON, and don't add a `serverUrl` entry of `*`, which allows every remote server. Write each local server as a `serverCommand` entry. Once the list in your JSON has a `serverCommand` entry, a `serverName` entry doesn't match a local server.
* **Allowed plugin MCP servers**: if you filled in this field on the **Connectors** page, Claude Code ignores the list in your JSON, and the local server doesn't start
* **Mods**: a developer's [mod](https://code.claude.com/docs/en/plugins/mods/overview) can't add tools while your JSON has `allowedMcpServers`
* **A hook's check on tool calls**: a [hook](https://code.claude.com/docs/en/hooks#block-the-action-when-a-hook-fails) can check tool calls through a local MCP server. While that server isn't running, the check doesn't run. If the hook sets `onFailure` to `block`, Claude Code then refuses every call that the hook matches. Otherwise, calls run without a prompt if the permission rules or the permission mode allows them. Interactive terminal sessions [start in Auto mode by default](https://code.claude.com/docs/en/permission-modes#which-mode-a-session-starts-in), unless **Allow Auto mode** is off. To keep the check, add the server's command to the list in your JSON.

Add the server's [exact command and arguments](https://code.claude.com/docs/en/managed-mcp#how-servercommand-entries-match) to the JSON, as in this example:

```json theme={null}
{
  "allowManagedMcpServersOnly": true,
  "allowedMcpServers": [
    { "serverCommand": ["node", "/opt/example/mcp-server.js"] },
    { "serverUrl": "*" }
  ]
}
```

After a developer who has that server starts a new session, the server appears in `/mcp` in Claude Code. Adjust the example for these cases:

* **Remote servers**: the `serverUrl` entry allows every remote server that you haven't blocked. To allow only some remote servers, replace `*` with their URLs, one entry for each. Without the `*` entry, the remote servers that developers, projects, and plugins add connect only if they're on the list.
* **A plugin's server**: write the command with the full path to the [plugin's folder](https://code.claude.com/docs/en/plugins/loading#find-plugins-on-disk), which is in each developer's home folder by default. On macOS and Linux, begin the path with `${HOME}`. On Windows, use forward slashes, and begin the path with `C:/Users/${USERNAME}` if that's the exact name of the home folder. An entry that uses `${CLAUDE_PLUGIN_ROOT}` doesn't match. The path includes the plugin's version, so update the entry when the plugin updates.
* **Versions 2.1.331 to 2.1.334**: Claude Code ignores **Allow local MCP servers**, but it follows your JSON. The example stops the other local servers that developers, projects, and plugins add. To also stop the server on your list, keep only `serverUrl` entries in the list.

If you turn **Allow local MCP servers** back on, your JSON still applies, and local servers that aren't on your list stay stopped.

## Claude Code settings as JSON

The JSON on the **Claude Code** page has the same format as `managed-settings.json`, but Claude Code applies only a fixed list of its settings. For what the JSON can't do, and how to enter it, see [Add Claude Code settings as JSON](/docs/third-party/claude-desktop/admin-console-claude-code#add-claude-code-settings-as-json).

### Settings that Claude Code applies

This table shows the main settings that Claude Code applies. For what each one does, see the [settings reference](https://code.claude.com/docs/en/settings-reference).

| Settings | Applied when the value is |
| - | - |
| `permissions.deny`, `permissions.ask` | A list of rules |
| `hooks`, `statusLine` | Any value that `managed-settings.json` takes, on a [computer that accepts your organization's commands](#settings-that-run-commands) |
| `permissions.disableBypassPermissionsMode`, `permissions.disableAutoMode` | `"disable"` |
| `permissions.blockReadsOutsideWorkingDirectories` | `true` |
| `deniedModels`, `maxEffortLevel` | A list of models, or an effort level |
| `deniedMcpServers`, `disabledMcpjsonServers`, `allowedMcpServers`, `allowManagedMcpServersOnly` | A list, or `true` for `allowManagedMcpServersOnly`, which applies only with an `allowedMcpServers` list |
| `blockedMarketplaces` | A list of marketplace sources. An entry that gives only a name blocks nothing. |
| `strictKnownMarketplaces`, `autoMemoryEnabled`, `claudeMd` | A list of marketplace sources, `false`, or text, in that order. Requires Claude Code 2.1.359 or later. |
| `allowManagedHooksOnly`, `disableAllHooks` | `true` |
| Switches such as `disableWorkflows`, `disableBundledSkills`, `disableSkillShellExecution`, and `disableClaudeAiConnectors` | `true` |
| `sandbox.filesystem.denyRead`, `sandbox.filesystem.denyWrite`, `sandbox.network.deniedDomains`, `sandbox.allowUnsandboxedCommands`, `sandbox.autoAllowBashIfSandboxed` | A list, or `false` for the last two |
| Variables in `env` that turn off a feature or telemetry to Anthropic, such as `DISABLE_TELEMETRY` and `CLAUDE_CODE_DISABLE_BACKGROUND_TASKS` | `1` or `true` |
| `CLAUDE_CODE_ENABLE_TELEMETRY` and the `OTEL_LOG_` variables in `env`, which can only turn OpenTelemetry or some of its logging off | `0` or `false` |
| `OTEL_RESOURCE_INCLUDE_HOST` in `env`, which adds [the computer's name](#where-data-goes) to OpenTelemetry data | `1` or `true`, `0` or `false` |
| Timeouts and size limits in `env`, such as `BASH_MAX_TIMEOUT_MS` | A whole number |
| `companyAnnouncements` | A list of text |

Claude Code ignores every setting that isn't on its list, such as `permissions.allow`, `permissions.defaultMode`, `model`, `forceLoginOrgUUID`, `requiredMinimumVersion`, and `cleanupPeriodDays`. It also ignores a switch that loosens a limit, such as `disableWorkflows: false`.

Some settings have conditions:

* **Sandbox settings**: these apply when the sandbox is on. Your JSON can't turn it on, but **Allowed egress hosts**, the computer's managed settings, or a developer's own settings can.
* **OpenTelemetry export**: your JSON can't turn the export on. To turn it on, fill in **OTLP endpoint** on the **Telemetry & updates** page. See [Where data goes](#where-data-goes).
* **`permissions.ask`**: if a developer sets `sandbox.autoAllowBashIfSandboxed` to `true`, a `Bash` rule with no pattern, such as `Bash` or `Bash(*)`, stops asking for sandboxed commands. To keep the rule asking, set that key to `false` in your JSON.
* **A switch or a group with a value that Claude Code can't read**, such as `"disableBypassPermissionsMode": "allow"` in `permissions`: for most of these, Claude Code applies the strictest value. In this example, bypass permissions mode stays blocked for every developer until you correct the value.
* **A deny setting that isn't a list**, such as `"deniedModels": 5`: it denies nothing
* **A setting that a group's policy also sets**: in the JSON, lists such as `permissions.deny` add together, so a policy can't remove an organization-wide deny rule. A single value, or the whole `allowedMcpServers` list, comes from the highest-ranked policy that sets it. For most console fields, the value in a policy replaces the organization-wide value. For **Plugin marketplaces**, a policy can instead [add marketplaces to the organization-wide list](/docs/third-party/claude-desktop/admin-console#per-group-permission-policies) for its group.

### Settings that run commands

`hooks` and `statusLine` run commands on the developer's computer. Claude Code applies the two settings as managed settings and doesn't ask the developer first. To enter them, see [Add hooks and a status line as JSON](/docs/third-party/claude-desktop/admin-console-claude-code-hooks#add-hooks-and-a-status-line-as-json).

The two settings require Claude Code 2.1.336 or later. Earlier versions ignore them and still use your connection.

A computer applies the two settings only if it accepts your organization's commands:

* **A computer with no managed settings, or whose managed settings don't name your organization in `forceLoginOrgUUID`**: the computer accepts your organization's commands in a user account if no other organization's commands ran in that account in the last 30 days. `allowedAdminConsoleOrgUUIDs` doesn't change this.
* **A computer whose managed settings name your organization in `forceLoginOrgUUID`**: the computer accepts your organization's commands
* **A computer that doesn't accept your organization's commands**: neither setting applies. `/status` in Claude Code says that Claude Code `runs commands only from the organization whose commands ran here first`. If your JSON sets `hooks`, Claude Code also doesn't use your connection at the next start. In that case, Claude Code doesn't start unless the developer or the computer sets a provider, and its message gives the same cause.

A computer also applies the **Helper script**, **AWS profile name**, **AWS config directory**, **GCP credentials file path**, and **OTLP headers helper script** fields only if it accepts your organization's commands.

If your company moves developers to a new organization, their computers can keep accepting the earlier organization's commands for up to 30 days. To make a computer accept the new organization sooner, do one of these. The change applies the next time Claude Code starts.

* **Name the new organization in `forceLoginOrgUUID`**: add it to the computer's managed settings, as described in [Keep managed settings beside the console](#keep-managed-settings-beside-the-console). On a computer that also runs Claude Desktop on your provider, put `"parentSettingsBehavior": "merge"` next to it.
* **Delete the file `~/.claude/state/hybrid-organization-lock.json`**: delete it in the developer's user account on the computer

For precedence and the limits of the sandbox, see [How hooks and the status line combine with other settings](/docs/third-party/claude-desktop/admin-console-claude-code-hooks#how-hooks-and-the-status-line-combine-with-other-settings).

## Credentials and gateways

While a terminal uses your connection, the developer's own Claude login or API key doesn't go to the gateway. Check these settings before developers sign in:

* **Helper scripts**: Claude Code checks the **Helper script** on your **Connection** page and the **OTLP headers helper script** on your **Telemetry & updates** page before it runs them. To install them, see [Install the helper for Claude Code in the terminal](/docs/third-party/claude-desktop/credential-helper#install-the-helper-for-claude-code-in-the-terminal).
* **A gateway or base URL that Claude Code can't use**: Claude Code in the terminal doesn't use your connection if, for example, the **Helper script** is missing from the computer, or the sign-in flow of your gateway or Amazon Bedrock proxy is `broker` and you haven't [allowed browser sign-in](/docs/third-party/claude-desktop/entra-broker#allow-browser-sign-in-where-your-gateway-uses-the-entra-broker). `/status` in Claude Code names the setting.
  * The session then uses the provider and the credentials that are set on the computer. These can be the developer's own Claude login or API key, even when `ANTHROPIC_BASE_URL` on the computer is your gateway's address.
  * If nothing on the computer sets a provider, Claude Code doesn't start. In that case, it doesn't send prompts to the Anthropic API with the developer's own login or key.
* **In-app Workforce Identity or Entra ID sign-in with the `broker` flow**: Claude Code in the terminal can't use the OS identity broker. Until you [allow browser sign-in](/docs/third-party/claude-desktop/entra-broker#allow-browser-sign-in-where-your-gateway-uses-the-entra-broker), Claude Code uses your connection, and the developer's own Google Cloud or Azure credentials sign model requests. To confirm this case, check the [`/status` rows](#status-rows-for-in-app-sign-in). After you allow browser sign-in, Claude Code 2.1.345 and later signs developers in with the browser, as described in [Prepare in-app sign-in to your cloud provider](/docs/third-party/claude-desktop/admin-console-claude-code#prepare-in-app-sign-in-to-your-cloud-provider).
* **Gateway-managed Claude Code**: if the console doesn't show this switch, it's off. With an identity provider, the switch changes nothing in a terminal. If the switch is on with **Interactive sign-in** and no identity provider, a provider that the developer or the computer set stays in use until the developer runs `/login` in Claude Code. After that, the session follows the gateway's own settings, and none of your console settings apply. In that setup, on a computer whose `forceLoginOrgUUID` lists your organization, Claude Code doesn't sign in to the gateway. It refuses prompts there unless the developer or the computer set a provider or `ANTHROPIC_BASE_URL`.

## In-app sign-in to your cloud provider

Claude Code can sign developers in with in-app Google, Workforce Identity, or Entra ID sign-in. For the versions and the setup, see [Prepare in-app sign-in to your cloud provider](/docs/third-party/claude-desktop/admin-console-claude-code#prepare-in-app-sign-in-to-your-cloud-provider).

### What in-app sign-in changes for developers

A developer who is signed in to your organization gets these changes with the first Claude Code version that has your in-app sign-in. If the sign-in flow is `broker`, the developer gets these changes once you allow browser sign-in in place of the broker and the developer has Claude Code 2.1.345 or later. Tell developers before either change. If developers already sign in to your organization, send them steps 1 and 7 of the text in [Send developers the sign-in instructions](/docs/third-party/claude-desktop/admin-console-claude-code#send-developers-the-sign-in-instructions).

* **Claude Code refuses each prompt until the developer signs in with your in-app sign-in**: the developer runs `/login` in Claude Code. Developers who use VS Code run `claude auth login --organization-gateway` in a terminal instead. See [In-app sign-in messages](#in-app-sign-in-messages).
* **The developer's own cloud credentials don't sign model requests**: for Google Cloud, these are credentials such as a `gcloud` login or a key file. For Microsoft Foundry, these are credentials such as an `az login`, or a Microsoft Foundry key or a service principal in the developer's shell. Earlier Claude Code versions use these credentials to sign model requests.
* **Commands, hooks, and MCP servers don't use the in-app sign-in**: for Google Cloud, they use the developer's own Google Cloud credentials, if there are any
* **The browser sign-in switch**: on Claude Code versions that have your in-app sign-in, the developer's own credentials sign model requests if the sign-in flow is `broker` and the **Allow Claude Code to sign in with the browser instead of the Entra broker** switch is off. While **Credential kind** keeps its value, no other console setting lets those credentials sign model requests.
* **Your OpenTelemetry collector**: with in-app Workforce Identity or Entra ID sign-in, Claude Code 2.1.345 and later changes what it sends to your collector
  * **`enduser.id`**: unless **End-user attribution** is off, `enduser.id` holds the name from the in-app sign-in if its token names the developer, and otherwise the email address of the developer's Claude account. Claude Code sets `enduser.id` when it starts, so after a developer's first `/login`, the name appears from the next start. While developers use their own credentials, `enduser.id` holds the email address of the developer's Claude account. See [The developer's identity](#where-data-goes).
  * **A token, if Collector authentication is Reuse the inference credential**: Claude Code sends the developer's Google Cloud or Azure access token to your collector. While developers use their own credentials, your collector gets no token. See [A token, if you choose to send one](#where-data-goes).
* **A computer that must keep its own credentials, such as a CI runner**: set the credential in managed settings that also name your organization. Without your organization's ID, the computer ignores your console completely. See [Keep managed settings beside the console](#keep-managed-settings-beside-the-console) and [A cloud credential beside an in-app sign-in](#managed-settings-that-conflict-with-the-console).

### In-app sign-in messages

Developers can see these messages with in-app sign-in. For other messages, see [What developers see at sign-in](/docs/third-party/claude-desktop/admin-console-claude-code#what-developers-see-at-sign-in).

* **`You are not signed in to Google Cloud` or `You are not signed in to Microsoft Foundry`**: the developer signs in a second time, with `/login` in Claude Code. Developers who use VS Code run `claude auth login --organization-gateway` in a terminal instead. Until the developer signs in, Claude Code refuses each prompt with this message, also in `claude -p`. The step is the same if the message begins with one of these:
  * `Your sign-in to Google Cloud has ended`
  * `Your sign-in to Microsoft Foundry has ended`
  * `The request to renew your sign-in to Google Cloud was refused`
  * `The request to renew your sign-in to Microsoft Foundry was refused`
* **`Enter this code on the page`, and then `Continue as` with an account**: if **Entra ID sign-in flow** is `device-code` or empty, Claude Code shows a code, and the developer enters the code on Microsoft's page in the browser. Claude Code then shows the account that signed in and asks the developer to confirm it. If Microsoft's token doesn't name the account, Claude Code asks `Did your browser just confirm that you approved this sign-in?` instead.

  The developer selects **Yes, continue** only if the account is the developer's own, or, where Claude Code shows no account, only if the developer entered the code themselves. Otherwise, the developer selects **No, cancel**. **No, cancel** is preselected, so Enter alone cancels the sign-in. In `claude auth login --organization-gateway`, the developer types `y` and presses Enter in place of **Yes, continue**, and presses Enter alone in place of **No, cancel**. Claude Code saves nothing before the developer confirms.
* **`one of these is missing, too long, or can't be used`**: after the colon, the message names the settings to check. Correct the matching fields on the **Connection** page. Until you correct the fields, Claude Code refuses each prompt. Claude Code accepts a client ID of up to 512 characters, and scopes of up to 512 characters each. Versions before 2.1.345 accept a client ID of up to 128 characters and scopes of up to 512 characters in total.
  * **`clientId, clientSecret, scopes`**: fill in **Google OAuth client ID** and **Google OAuth client secret**, and check **Google OAuth scopes**
  * **`audience, userProject, authFlow, oidc`**: fill in **Workforce Identity audience**, in the form `//iam.googleapis.com/locations/global/workforcePools/POOL/providers/PROVIDER`. In **Workforce Identity IdP (OIDC)**, fill in **Client ID**, and either **Issuer URL** or both **Authorization URL** and **Token URL**. Each address starts with `https://`. If you filled in **Workforce Identity billing project**, check that it's a Google Cloud project ID or project number.
  * **`tenantId, clientId, authFlow`**: fill in **Entra ID tenant ID** and **Entra ID client ID**. The tenant ID is the **Directory (tenant) ID** of your app registration.
* **`Google Cloud refused this sign-in. Ask your admin to check the Workforce Identity settings.`**: the developer signed in at your identity provider, but Google Cloud refused to exchange the identity provider's ID token for a Google Cloud token. Check **Workforce Identity audience** and **Workforce Identity billing project** on the **Connection** page against your workforce pool and its provider in Google Cloud. Also check that the provider in Google Cloud has the same client ID as **Client ID** in **Workforce Identity IdP (OIDC)**.
* **`Microsoft Entra ID refused the sign-in (AADSTS7000218)`**: Claude Code shows this message with the `device-code` flow, which requires **Allow public client flows**. In your Entra app registration, under **Authentication**, set **Allow public client flows** to **Yes**.

### Status rows for in-app sign-in

To confirm an in-app sign-in, ask a developer to run `/status` in Claude Code, and check these rows:

* **Google Cloud sign-in**, if you use in-app Google sign-in: the row shows `signed in`, `accounts.google.com`, and the developer's Google account. If you filled in **Google OAuth scopes**, the row shows the account if your scopes include `openid` and `email`.
* **Google Cloud sign-in**, if Claude Code signs developers in with in-app Workforce Identity sign-in: the row shows `signed in` and your identity provider's host. The row also shows the developer's sign-in name, if the ID token from your identity provider has an `email`, `preferred_username`, `upn`, or `unique_name` claim.
* **Microsoft Foundry sign-in**, if Claude Code signs developers in with in-app Entra ID sign-in: the row shows `signed in` and `login.microsoftonline.com`. The row also shows the developer's Microsoft Entra ID account, if Microsoft's access token names the account.
* **No Google Cloud sign-in or Microsoft Foundry sign-in row**, if the sign-in flow of in-app Workforce Identity or Entra ID sign-in is `broker` and you haven't allowed browser sign-in in place of the broker: the developer's own credentials sign model requests, and the **Managed settings (remote)** row says `your admin can allow browser sign-in on the admin console's Claude Code page`

## Keep scheduled jobs and CI jobs running

A job that runs under a developer's sign-in can't start Claude Code after [the sign-in ends](/docs/third-party/claude-desktop/admin-console-claude-code#when-a-sign-in-ends). The job gets the same message as a developer, and exit code 1. With Claude Code 2.1.347 and later, the job's output [shows the sign-in's end date in advance](/docs/third-party/claude-desktop/admin-console-claude-code#warnings-before-a-sign-in-ends).

To keep such a job running, run `claude auth login` again in the job's account about every three weeks. Or run `claude auth logout` in that account, and run the job without the sign-in, with a provider and managed settings on its computer.

* **Where Claude Code signs developers in with in-app Google, Workforce Identity, or Entra ID sign-in**: the job's account also needs that in-app sign-in, so run `/login` in Claude Code in the job's account. If `claude auth login` signs in the same Claude account to your organization again before the sign-in to your organization ends, the in-app sign-in stays. After the sign-in to your organization has ended, run `/login` again.
* **If your identity provider returns no refresh token**: Claude Code renews in-app Workforce Identity or Entra ID sign-in with a refresh token. Without one, for example because **Omit offline_access** is on, the in-app sign-in ends when its token expires. Give the job's computer its own credential instead, as **A computer that must keep its own credentials** describes under [What in-app sign-in changes for developers](#what-in-app-sign-in-changes-for-developers).

## See which developers downloaded your settings

To see which developers have downloaded your settings, turn on the **Report desktop usage to this organization** switch on the **Telemetry & updates** page under **Desktop 3P** in **Organization settings**. The switch also makes users' Claude Desktop apps report session, token, and estimated-cost counts to Anthropic, as described under [Usage analytics](/docs/third-party/claude-desktop/admin-console-analytics#usage-analytics). While the switch is on, the console shows [Claude Code settings downloads](/docs/third-party/claude-desktop/admin-console-analytics#claude-code-settings-downloads) in these places:

* **The Claude Code page**: how many members have downloaded your settings since the last saved change to your console settings, including a change to any group's policy
* **The Team table on the Desktop usage page**: the Claude Code version and time of each member's last download in the period that you choose on the page. While your saved JSON or any group's JSON has hooks, a **Hooks ignored** badge marks a download by a version before 2.1.336. The table shows a member's latest such download if it's the member's last download, or if it came in the 24 hours before the last download.

A download [shows only that Claude Code received your settings](/docs/third-party/claude-desktop/admin-console-analytics#claude-code-settings-downloads). To confirm that your hooks run, see [Check your hooks on every computer](/docs/third-party/claude-desktop/admin-console-claude-code-hooks#check-your-hooks-on-every-computer).

## Keep managed settings beside the console

Keep the computer's managed settings only if you need something that the console can't set. Add your organization's ID to them as `forceLoginOrgUUID`. The computer then follows your console too, and refuses other organizations. If developers need an Anthropic API key, [name your organization on computers that need an API key](#name-your-organization-on-computers-that-need-an-api-key) instead.

**1. Check what changes**

While a developer is signed in, your connection replaces the computer's connection, and some managed settings stop applying. The computer's restrictions and allow rules apply together with your console settings, and the computer's default permission mode stays in effect. Read [Managed settings beside the console](#managed-settings-beside-the-console). Fix the conflicts that it lists, and move the settings that stop applying [into the console](/docs/third-party/claude-desktop/admin-console-claude-code#where-each-setting-goes).

**2. Ask developers to remove their Anthropic API keys**

Claude Code doesn't start a session that has `ANTHROPIC_API_KEY`, `ANTHROPIC_AUTH_TOKEN`, or `apiKeyHelper` on a computer that sets `forceLoginOrgUUID`. If your managed settings set `apiKeyHelper`, remove it from them too. A gateway on your **Connection** page doesn't need those keys. If developers still need one of them, skip the next step, and [name your organization on computers that need an API key](#name-your-organization-on-computers-that-need-an-api-key) instead.

**3. Add forceLoginOrgUUID**

After you [turn on sign-in from Claude Code](/docs/third-party/claude-desktop/admin-console-claude-code#turn-on-sign-in-from-claude-code), go to **Organization settings > Organization and access**, and copy the **Organization ID**, not the **Parent organization ID**. Add it to the managed settings, and deploy them to the [pilot developers'](/docs/third-party/claude-desktop/admin-console-claude-code#setup-steps) computers first:

```json theme={null}
{
  "forceLoginOrgUUID": "xxxxxxxx-xxxx-xxxx-xxxx-xxxxxxxxxxxx"
}
```

If `forceLoginOrgUUID` already holds another organization's ID, list both: `"forceLoginOrgUUID": ["other-id", "your-id"]`.

### Name your organization on computers that need an API key

With `forceLoginOrgUUID`, Claude Code doesn't start a session that has `ANTHROPIC_API_KEY`, `ANTHROPIC_AUTH_TOKEN`, or `apiKeyHelper`. If developers need one of these, name your organization in `allowedAdminConsoleOrgUUIDs` instead. `allowedAdminConsoleOrgUUIDs` requires Claude Code 2.1.336 or later. Earlier versions ignore it, so the computer ignores your console.

After you [turn on sign-in from Claude Code](/docs/third-party/claude-desktop/admin-console-claude-code#turn-on-sign-in-from-claude-code), go to **Organization settings > Organization and access**, and copy the **Organization ID**, not the **Parent organization ID**. Add it to the managed settings:

```json theme={null}
{
  "allowedAdminConsoleOrgUUIDs": ["xxxxxxxx-xxxx-xxxx-xxxx-xxxxxxxxxxxx"]
}
```

Claude Code 2.1.337 and later limit the [server-managed settings](https://code.claude.com/docs/en/server-managed-settings) of an organization that isn't in the list. Standard Claude Desktop 19.9903.0 and later do the same for the sessions that the app starts. Those sessions get the restrictions in that organization's settings, but not the environment variables, OpenTelemetry collector, plugins, or model. If your company also has a claude.ai or Claude Console organization with server-managed settings, add that organization's ID to the list before developers update to either version.

Then change these settings beside it:

* **`forceLoginOrgUUID`**: remove it. While it's set, Claude Code ignores `allowedAdminConsoleOrgUUIDs`.
* **`forceLoginMethod`**: remove it, whatever its value. While it's set, Claude Code doesn't start a session that has an Anthropic API key.
* **`parentSettingsBehavior`**: on a computer that also runs Claude Desktop on your provider, set it to `"merge"`. Without it, Claude Code ignores the settings that Claude Desktop passes to its sessions, including the sandbox for Code sessions.

Claude Code then handles API keys and sign-ins this way:

* **While a developer has never signed in, or has run `claude auth logout`**: Claude Code uses `ANTHROPIC_API_KEY`, `ANTHROPIC_AUTH_TOKEN`, or `apiKeyHelper`, unless the managed settings also set `enforceAnthropicSignIn`
* **After a sign-in ends**: Claude Code doesn't start, even with a key, until the developer takes one of the steps in [When a sign-in ends](/docs/third-party/claude-desktop/admin-console-claude-code#when-a-sign-in-ends)
* **While a developer is signed in**: the computer follows your console. While Claude Code uses your connection, requests go there, and Claude Code doesn't use the key. If Claude Code doesn't use your connection, a key for the Anthropic API stays unused, but a key beside an address that's set on the computer still works. Your hooks and MCP servers still get `ANTHROPIC_API_KEY` and `ANTHROPIC_AUTH_TOKEN`.
* **Other organizations**: Claude Code refuses a sign-in to another organization that's managed in the console. `allowedAdminConsoleOrgUUIDs` doesn't refuse claude.ai or Claude Console logins, or API keys. While a developer isn't signed in to your organization, a login to a Team or Enterprise organization, or a login or API key of a Claude Console organization, can get that organization's [server-managed settings](https://code.claude.com/docs/en/server-managed-settings). If that organization isn't in `allowedAdminConsoleOrgUUIDs`, Claude Code limits those settings:
  * **In `claude -p`, the Agent SDK, and the VS Code extension**: Claude Code applies only the restrictions in those settings. Their hooks, environment variables, helpers, plugins, and allow rules don't apply.
  * **In an interactive terminal session**: those settings apply in place of the computer's managed settings, for example its hooks and deny rules. Claude Code asks the developer first only if those settings hold something that needs approval, such as hooks or environment variables, that the developer hasn't accepted before.
  * **MCP servers**: no session loads the MCP servers that those settings define
  * **Earlier versions**: in Claude Code versions before 2.1.337, those settings apply without these limits

The computer's managed settings and your console settings combine as described in [Managed settings beside the console](#managed-settings-beside-the-console). To confirm the setup, ask a developer on one of these computers to sign in and run `/status` in Claude Code. The **Setting sources** row includes `Enterprise managed settings (remote)`.

## Managed settings beside the console

If you [keep managed settings beside the console](#keep-managed-settings-beside-the-console), this is how the two sets of settings combine while a developer is signed in:

* **Many settings persist**: these include cloud credentials, proxy variables in `env`, model names, hooks, required versions, managed MCP servers, plugins, the default permission mode, `agent`, and `skillOverrides`. The default permission mode can be `bypassPermissions`, unless you turn on **Disable bypass permissions mode**.
* **Your connection replaces these `env` values**: the cloud provider, region, project, resource, provider base URL, and custom request headers. If you have a **Model list**, it replaces `availableModels`.
* **Addresses for your hooks, MCP servers, and credential helpers**: these programs don't get your gateway's address. They also don't get a base URL that isn't your cloud provider's own service address. They get the address that the managed settings or the developer set, or no address. Versions before 2.1.336 give these programs your gateway's address.
  * **If a program needs your address**: set the address in the managed `env`, for example as `ANTHROPIC_BASE_URL` for a gateway
  * **If a program starts `claude` with `--bare` or with another configuration directory**: that `claude` sends its requests to the address that the managed settings, the project's settings, or the developer set, or else to the Anthropic API or the cloud provider's default address. With `enforceAnthropicSignIn`, Claude Code refuses that `claude`.
* **Your collector replaces the computer's**: if you filled in **OTLP endpoint**, OpenTelemetry data goes only to your collector. Your OTLP fields replace the computer's OpenTelemetry address, protocol, resource attributes, and content settings. `CLAUDE_CODE_ENABLE_TELEMETRY` set to `0` on the computer doesn't turn off the export. To turn it off, use the [JSON](#claude-code-settings-as-json). `OTEL_LOG_ASSISTANT_RESPONSES` set to `0` on the computer still applies, with the limits under [Redact model responses](/docs/third-party/claude-desktop/telemetry-export#redact-model-responses).
* **Certificates for your collector**: exports to your collector don't use `OTEL_EXPORTER_OTLP_CERTIFICATE`, `OTEL_EXPORTER_OTLP_CLIENT_CERTIFICATE`, or `OTEL_EXPORTER_OTLP_CLIENT_KEY`, even over gRPC. Use `NODE_EXTRA_CA_CERTS` for a private CA, and `CLAUDE_CODE_CLIENT_CERT` and `CLAUDE_CODE_CLIENT_KEY` for a [client certificate](https://code.claude.com/docs/en/network-config#mtls-authentication).
* **These apply unless you set them in the console**: [`statusLine`](#settings-that-run-commands), `claudeMd`, and `allowedMcpServers`. If you set your own `allowedMcpServers`, in the JSON or with **Allowed plugin MCP servers**, the computer's allow rules for MCP tools, resources, and skills also stop applying.
* **These stop applying, and you can enter them in the console**: `companyAnnouncements`, and `autoMemoryEnabled` if its value is `false`
* **These stop applying, and the console can't set them**: added directories, `claudeMdExcludes`, and display preferences. The developer's own settings decide these.
* **Your proxy for sandboxed commands stops applying**: Claude Code ignores `sandbox.network.httpProxyPort` and `sandbox.network.socksProxyPort` in the computer's managed settings. The console can't set them. Sandboxed commands no longer go through your proxy. To limit the hosts that sandboxed commands reach, use **Allowed egress hosts**. Sandboxed commands can also reach the hosts in the computer's `sandbox.network.allowedDomains` and in its `WebFetch(domain:…)` allow rules. To block one of these hosts, add it to `sandbox.network.deniedDomains` in your JSON.
* **These apply together with your console settings**: `permissions.allow`, `permissions.deny`, `permissions.ask`, `deniedModels`, `deniedMcpServers`, `disabledMcpjsonServers`, `sandbox.network.deniedDomains`, `sandbox.filesystem.denyRead`, `sandbox.filesystem.denyWrite`, blocked marketplaces, and Auto mode's deny rules. Claude Code applies a `permissions.deny` or `permissions.ask` rule before an allow rule, whichever of the two sets of settings each rule comes from. The console can't remove the computer's allow rules. To limit an allow rule on the computer, add a deny or ask rule to your JSON.
* **Auto mode and the computer's broad allow rules**: in Auto mode and in plan mode, Auto mode's check ignores a broad allow rule, such as `Bash`, and checks each command itself. If you turn off **Allow Auto mode** or set `permissions.disableAutoMode` in your JSON, this check stops. Then the computer's broad allow rule lets Claude Code run commands without asking. To make Claude Code ask again, add an ask rule to your JSON.
* **`sandbox.filesystem.allowRead` persists**: sandboxed commands can read the paths in that list, even if your console settings deny them. On Linux, sandboxed commands can also read the folder of an `Edit` allow rule on the computer if your `sandbox.filesystem.denyRead` names that folder or a folder that contains it.
* **The stricter value applies**: switches that only restrict, such as `permissions.disableBypassPermissionsMode`, `allowManagedHooksOnly`, and `sandbox.enabled`
* **While Allow local MCP servers is off**: the local servers on the computer's `allowedMcpServers` list keep running, with or without `allowManagedMcpServersOnly`, unless your JSON has an `allowedMcpServers` list or you filled in **Allowed plugin MCP servers**. To start, a local server from a plugin that the managed settings turn on needs a `serverCommand` entry in the computer's list, or in your JSON's list if you have one. A server in `managed-mcp.json` that has `${VAR}` in its command or arguments needs an entry in the same list.

Before Claude Code 2.1.337, these settings from the computer's managed settings also stop applying when a developer signs in: `permissions.allow`, the default permission mode, `agent`, `skillOverrides`, `statusLine`, and, unless the computer also sets `allowManagedMcpServersOnly`, `allowedMcpServers`.

### Managed settings that conflict with the console

Check the computer's managed settings for these:

* **A private endpoint**: the managed settings can give Claude Code a private address for your provider, such as `ANTHROPIC_BEDROCK_BASE_URL` for a VPC endpoint. Your connection overrides that address, so if the provider's base URL field on the **Connection** page is empty, requests go to the provider's default address. To keep the private address, enter it in that field, such as **Bedrock base URL**. Claude Desktop and Claude Code then use that address.
* **The same base URL in the managed settings**: if the managed settings set the same address as your base URL, remove `ANTHROPIC_CUSTOM_HEADERS` and `CLAUDE_CODE_SKIP_BEDROCK_AUTH`, or the same variable for your provider, from them. Otherwise, Claude Code doesn't use your connection.
* **A cloud credential in the managed settings**: Claude Code doesn't use your connection if your base URL isn't your cloud provider's own service address and the managed settings set a cloud credential, such as `AWS_ACCESS_KEY_ID` or `GOOGLE_APPLICATION_CREDENTIALS`. A VPC endpoint counts as the provider's own service address. On Microsoft Foundry, no base URL counts as the provider's own service address. `/status` in Claude Code names the credential. To fix the problem, do one of these, and then ask developers to start Claude Code again:
  * **Remove the credential from the managed settings**: sessions, background jobs, and programs that already have the credential can keep using it, also at your base URL. If the credential must stop working on developers' computers, also revoke it at your cloud provider.
  * **Set your base URL in the managed settings too**: this option works only if the **Credential kind** isn't **Identity provider sign-in (OIDC)**, and if neither the managed settings nor the **Connection** page sets custom request headers. Enter the same address, for example as `ANTHROPIC_BEDROCK_BASE_URL`. On Microsoft Foundry, set `ANTHROPIC_FOUNDRY_BASE_URL` in place of `ANTHROPIC_FOUNDRY_RESOURCE`.
* **A cloud credential beside an in-app sign-in**: if the managed settings set one of these variables, Claude Code doesn't use or offer in-app Google, Workforce Identity, or Entra ID sign-in on that computer. Claude Code signs model requests with the credentials on the computer, for example with the file that `GOOGLE_APPLICATION_CREDENTIALS` names. The **Managed settings (remote)** row of `/status` in Claude Code names the variable and says `your organization's sign-in to its cloud provider is not used`.
  * **Google Cloud's Agent Platform**: `GOOGLE_APPLICATION_CREDENTIALS`, `GCE_METADATA_HOST`, `GCE_METADATA_IP`, or `METADATA_SERVER_DETECTION` set to `assume-present`, if **Vertex AI base URL** is empty or Google's own service address. With any other base URL, `METADATA_SERVER_DETECTION` doesn't stop the in-app sign-in. For the other three variables, see **A cloud credential in the managed settings**.
  * **Microsoft Foundry**: `ANTHROPIC_FOUNDRY_API_KEY`, `ANTHROPIC_FOUNDRY_AUTH_TOKEN`, `AZURE_CLIENT_SECRET`, `AZURE_CLIENT_CERTIFICATE_PATH`, `AZURE_FEDERATED_TOKEN_FILE`, `AZURE_PASSWORD`, `AZURE_CONFIG_DIR`, `AZD_CONFIG_DIR`, `IDENTITY_ENDPOINT`, `MSI_ENDPOINT`, `AZURE_POD_IDENTITY_AUTHORITY_HOST`, `AZURE_CLIENT_ID`, `AZURE_AUTHORITY_HOST`, or `AZURE_TOKEN_CREDENTIALS`, if **Azure AI Foundry base URL** is empty. With a base URL, `AZURE_CLIENT_ID`, `AZURE_AUTHORITY_HOST`, and `AZURE_TOKEN_CREDENTIALS` don't stop in-app Entra ID sign-in. For the other variables, see **A cloud credential in the managed settings**. For a Microsoft Foundry key, also see **A Microsoft Foundry key**.
* **A Microsoft Foundry key**: if the managed settings set `ANTHROPIC_FOUNDRY_API_KEY` or `ANTHROPIC_FOUNDRY_AUTH_TOKEN`, check which of these applies, and make the change in the managed settings. Don't set both `ANTHROPIC_FOUNDRY_RESOURCE` and `ANTHROPIC_FOUNDRY_BASE_URL`, because Foundry requests then fail.
  * **If the managed settings set `ANTHROPIC_FOUNDRY_RESOURCE`, or set neither that variable nor `ANTHROPIC_FOUNDRY_BASE_URL`**: make sure that `ANTHROPIC_FOUNDRY_RESOURCE` is set beside the Foundry key. Otherwise, outside Claude Desktop's sessions, Claude Code refuses each request to a Foundry resource once the computer has `forceLoginOrgUUID` or `allowedAdminConsoleOrgUUIDs`, even before a sign-in. If your provider is Microsoft Foundry, use the resource on your **Connection** page. With any other resource, Claude Code refuses each Foundry request after a sign-in.
  * **If the managed settings set `ANTHROPIC_FOUNDRY_BASE_URL` and your provider is Microsoft Foundry**: a sign-in overrides that base URL, and Claude Code then refuses each Foundry request. Replace it with `ANTHROPIC_FOUNDRY_RESOURCE`, set to the resource on your **Connection** page. To keep the address instead, leave it in the managed settings, and enter the same address in **Azure AI Foundry base URL** on the **Connection** page. Don't set custom request headers in either place.
* **`forceLoginMethod` and `forceLoginGatewayUrl`**: remove `forceLoginGatewayUrl`, and don't set `forceLoginMethod` to `console` or `gateway`. Otherwise, Claude Code refuses the sign-in to your organization.
* **`allowedProviders`**: add your provider to the list. For a gateway, add `customEndpoint`, and set `ANTHROPIC_BASE_URL` in the managed `env` to your **Gateway base URL**, with a lower-case host and no trailing slash. If a cloud provider's base URL isn't the provider's own service address, also add `customEndpoint`, and set that exact address in the managed `env`, for example as `ANTHROPIC_BEDROCK_BASE_URL`.
* **Model names**: `model`, `fallbackModel`, and `modelOverrides` persist. If those model names are for a different provider than your connection, remove them.
* **A [policy helper](https://code.claude.com/docs/en/settings-reference#policyhelper)**: the computer ignores your console, even with `forceLoginOrgUUID` or `allowedAdminConsoleOrgUUIDs`

### Remove your organization from the managed settings

To undo [Keep managed settings beside the console](#keep-managed-settings-beside-the-console):

1. In the managed settings, remove your organization's ID from `forceLoginOrgUUID` or `allowedAdminConsoleOrgUUIDs`. If your organization's ID is the only one, remove the setting.
2. Remove `enforceAnthropicSignIn` if you set it.
3. If any other managed setting remains on a computer, SSH host, or WSL distribution where Claude Desktop runs sessions on your provider, leave `parentSettingsBehavior` as it is. Without `"merge"`, Claude Code by default [ignores the policy that Claude Desktop passes to its sessions](/docs/third-party/claude-desktop/code#merge-the-two-policies), including the sandbox for Code sessions. Elsewhere, remove `parentSettingsBehavior` if you set it for the console.
4. Ask developers to run `claude auth logout` in their terminal, which removes the leftover sign-in and their other Claude Code logins.

## Where data goes

While a terminal uses your connection, model requests and their content go from the developer's terminal to your provider or gateway, or to your provider's base URL if you set one. For the sign-in and your settings, the terminal exchanges the following with Anthropic:

* **At sign-in**: after the developer approves in their browser, Claude Code receives a token that can read the developer's profile and the Claude Desktop configuration that applies to them, including your **Connection** settings. The token can't run a model.
* **At each download**: Claude Code sends that token to `api.anthropic.com` and receives the settings for that developer. While [usage analytics](/docs/third-party/claude-desktop/admin-console-analytics#claude-code-settings-downloads) is on, Anthropic records these downloads. A record includes the developer's Claude account ID, the time, and the Claude Code version.
* **To complete, renew, or end the sign-in**: Claude Code sends the sign-in's own tokens to `platform.claude.com`

With in-app Google sign-in, Claude Code also sends the authorization code and tokens of that Google sign-in, and your **Google OAuth client secret**, to Google at `oauth2.googleapis.com`.

In Claude Code 2.1.345 and later, in-app Workforce Identity sign-in and in-app Entra ID sign-in send the following:

* **In-app Workforce Identity sign-in**: Claude Code sends the authorization code and the refresh token of in-app Workforce Identity sign-in to your identity provider. Claude Code sends the ID token that your identity provider returns, your **Workforce Identity audience**, and your **Workforce Identity billing project** (or your **GCP project ID** if that field is empty) to Google at `sts.googleapis.com`, and receives a Google Cloud access token.
* **In-app Entra ID sign-in**: Claude Code sends your **Entra ID tenant ID** and **Entra ID client ID**, and the authorization code or device code, and the refresh token, of in-app Entra ID sign-in, to Microsoft at `login.microsoftonline.com`, and receives an access token for Azure AI services
* **The access token from either in-app sign-in**: the access token signs model requests, so Claude Code sends the access token to your cloud provider, or to your provider's base URL if you set one. If **Collector authentication** is **Reuse the inference credential**, Claude Code also sends the access token to your collector.

Claude Code's own telemetry includes the following:

* **Usage metrics**: the sign-in itself sends some [usage metrics](https://code.claude.com/docs/en/data-usage#telemetry-services) to `api.anthropic.com` and to Datadog (`http-intake.logs.us5.datadoghq.com`), even with **Block nonessential telemetry** on, because Claude Code downloads that setting after the sign-in
* **Error reports**: a session under your settings sends none
* **WebFetch domain check**: a session sends each page's host name to `api.anthropic.com`, unless you turn on **Skip WebFetch domain check**

If you filled in **OTLP endpoint**, Claude Code also sends OpenTelemetry data directly from the developer's computer to your collector, not through Anthropic.

* **Metrics and logs**: Claude Code sends these, and traces if **Export traces** is on
* **Content**: prompts, responses, tool details, tool content, and raw API bodies go only if you select them under **Content capture**. If you select prompts, responses go too. Raw API bodies hold full requests and responses, so they include prompts, responses, and tool content even if you didn't select those.
* **The developer's identity**: each record includes the computer's user name as `process.owner`. Unless **End-user attribution** is off, it also includes `enduser.id`. This is the name from the developer's sign-in to your gateway, your identity provider, or Microsoft Entra ID, or else their account's email address.
* **The computer's name**: if your JSON sets `OTEL_RESOURCE_INCLUDE_HOST` to `1` in `env`, each record also includes the computer's name and ID as `host.name` and `host.id`. This requires Claude Code 2.1.336 or later. Your value replaces the value in the developer's settings and in the computer's managed settings. If you set no **OTLP endpoint**, the name goes to the collector that the developer's or the computer's settings name.
* **A token, if you choose to send one**: if **Collector authentication** is **Reuse the inference credential**, Claude Code sends the collector the bearer token, if there is one, from your **Helper script**, your gateway's sign-in, or your identity provider. That token can also make model requests as the developer, so use this option only for a collector that you operate. After the token expires, Claude Code sends data without a valid token until the next model request. If your collector refuses that data, it's lost.
  * **With in-app Google sign-in**: Claude Code doesn't reuse the Google token, so it sends the collector no token. To send a credential, set an **OTLP headers helper script**, as **Sessions that don't use your connection** describes.
  * **With in-app Workforce Identity or Entra ID sign-in**: Claude Code 2.1.345 and later sends the collector the developer's access token. That token isn't limited to Claude. The Google Cloud token gives access to everything that the developer can reach in Google Cloud, and the Microsoft token gives access to the Azure AI services that the developer can reach. The sign-in screen in Claude Code shows the developer the collector's host, in the row `Telemetry collector that also gets your token`.
* **Sessions that don't use your connection**: these sessions have no token to reuse. Some of them still send to your collector, as **Which sessions send** lists. If your collector requires a token, it refuses their data. The **Telemetry** row in `/status` still shows `configured to send to`. Check at your collector that the data arrives. To send a credential with these sessions' data too, set an **OTLP headers helper script**, and [install it on each computer](/docs/third-party/claude-desktop/credential-helper#install-the-helper-for-claude-code-in-the-terminal). The script's headers go with the data from every session. If they include an `Authorization` header, that header replaces the reused token. The script runs only on a computer that [accepts your organization's commands](#settings-that-run-commands).
* **Which sessions send**: to check whether one session sends to your collector, ask the developer to run `/status` in Claude Code and read the **Telemetry** row. These sessions send nothing to your collector:
  * **On any computer**: a `claude ssh` session
  * **On a computer with no managed settings**: a session that uses a claude.ai login, an Anthropic API key, or a base URL of the developer's own
  * **On a computer whose managed settings name your organization**: a session that doesn't use your connection and can use a claude.ai login or `CLAUDE_CODE_OAUTH_TOKEN` for its model requests. A collector that the computer's managed settings name gets nothing from this session either. A session that uses a cloud provider that the developer set up, or a saved Claude Console key, sends to your collector. If the computer's managed settings name your organization in `allowedAdminConsoleOrgUUIDs`, a session that uses `ANTHROPIC_API_KEY`, `ANTHROPIC_AUTH_TOKEN`, or `apiKeyHelper` also sends to your collector. If the computer uses `forceLoginOrgUUID`, that session doesn't start. In Claude Code 2.1.331 to 2.1.333, a session that could use that login or token also sent to your collector.

Claude Code keeps these on the developer's computer, among other files:

* **The sign-in, and the sign-in to your gateway or [Amazon Bedrock proxy](/docs/third-party/claude-desktop/admin-console-claude-code#prepare-your-gateway)**: in Claude Code's credential store. This is the Keychain on macOS, and the file `.credentials.json` in Claude Code's configuration directory on Linux, or on macOS if the Keychain refuses the write. On Windows, it's that file or Windows Credential Manager.
* **In-app Google, Workforce Identity, and Entra ID sign-in**: in the same store. On macOS, the tokens are in an encrypted file in the `.credentials.json.sealed` folder in Claude Code's configuration directory. The store holds only the key for that file. Claude Code deletes that file after 30 days without use.
  * **What Claude Code stores for in-app Workforce Identity sign-in**: the Google Cloud access token and your identity provider's refresh token, if your identity provider returns one. Claude Code doesn't store your identity provider's ID token.
  * **`claude auth logout`**: the command deletes the in-app sign-in from the computer. The command also revokes in-app Google sign-in at Google. The command revokes nothing at your identity provider or at Microsoft, so to stop a stored refresh token from working, revoke the developer's sessions at your identity provider or in Microsoft Entra ID.
  * **When the sign-in to your organization ends or changes**: Claude Code deletes the in-app sign-in without revoking it when the sign-in to your organization ends, and when `claude auth login` signs in another Claude account or another organization. If the same Claude account signs in to the same organization again, the in-app sign-in stays.
* **The stored copy of your settings**: in Claude Code's configuration directory, `~/.claude` by default. It doesn't hold your connection or your collector's address and headers.
* **A record of where your connection sent requests**: in `~/.claude.json`. The record holds your organization's ID and no credentials. For a cloud provider, it also holds the provider with its region, project, resource, base URL host, AWS profile, and Amazon Bedrock inference profiles, which can include an AWS account ID. For a gateway, it holds the gateway's host. If developers sign in to your gateway or Amazon Bedrock proxy through your identity provider, it also holds your identity provider's address. With in-app Workforce Identity sign-in, it holds your identity provider's address, and with in-app Entra ID sign-in, Microsoft's sign-in address with your tenant ID.

## Security considerations

A developer doesn't need administrator access to bypass your settings. These are some of the ways a developer can work without them, and what limits each one:

* **Signs in to another organization that's set up this way, on a computer with no managed settings**: the other organization's settings, including its OpenTelemetry collector, apply instead of your organization's settings. `forceLoginOrgUUID` or `allowedAdminConsoleOrgUUIDs` in the computer's managed settings limits this.
* **Signs in to your organization while still signed in to a Claude apps gateway, on a computer with no managed settings**: sessions stay on that gateway, and your settings don't apply. The sign-in then prints `Claude Code still uses the gateway at`. To fix it, the developer runs `claude auth logout` in their terminal and signs in to your organization again. If their own settings set `forceLoginMethod` to `gateway`, they first remove it and `forceLoginGatewayUrl`. `forceLoginOrgUUID` limits this. `/status` in Claude Code shows a session that follows a gateway's own settings as `Cloud gateway`, and the **Allow sign-in from Claude Code in terminals and IDEs** switch doesn't stop it.
* **Signs in with their own Claude account**: Claude Code ends the organization sign-in and removes the stored copy of your settings. `forceLoginOrgUUID` limits this, and `allowedAdminConsoleOrgUUIDs` doesn't. On a computer that requires the sign-in, a claude.ai login still starts sessions on the Anthropic API, without your settings.
* **Changes how Claude Code starts on their own computer**: the sign-in keys are checked on the developer's computer. Sessions can run on the Anthropic API under another login, without your settings. `allowedProviders` without `"anthropic"` in the computer's managed settings limits this, if developers don't need direct access to the Anthropic API. Otherwise, only controls outside Claude Code limit this.
* **Sends Claude Code's traffic through their own proxy and certificate authority**: the proxy can answer in place of Anthropic, so Claude Code can accept settings that Anthropic didn't send. Only controls outside Claude Code limit this.
* **Runs `claude mcp serve`, which gives another program access to Claude Code's tools**: calls from that program skip your permission rules. The sandbox from **Allowed egress hosts** still applies. Only controls outside Claude Code limit this.
* **Sets `sandbox.filesystem.allowRead` in their own settings**: sandboxed commands can then read those paths, even if you deny them with `sandbox.filesystem.denyRead`, `Read` deny rules, or **Block reads outside working directories**. Claude's file tools still follow your `Read` deny rules and **Block reads outside working directories**. `sandbox.filesystem.allowManagedReadPathsOnly` set to `true` in the computer's managed settings stops this for `sandbox.filesystem.denyRead` and `Read` deny rules. The console can't set this key. Don't set it if you use **Block reads outside working directories**, because that setting then [doesn't reach sandboxed commands](https://code.claude.com/docs/en/settings-reference#sandboxed-commands-under-the-block).
* **Installs a plugin that contains a [mod](https://code.claude.com/docs/en/plugins/mods/overview), loads one with `--plugin-dir`, or has Claude write one**: the mod runs code as the developer. Your deny rules, **Disabled built-in tools**, and **Built-in tool policy** don't apply to actions of the mod itself. `allowManagedHooksOnly` set to `true` in your JSON limits this. It also stops developers' own hooks, and hooks and mods in plugins that developers add, including plugins from your **Plugin marketplaces**.
* **Runs an old version that doesn't have the organization sign-in**: it ignores your settings and `enforceAnthropicSignIn`. `requiredMinimumVersion` in the computer's managed settings limits this. Don't set it on a computer that also runs Claude Desktop on your provider.

The sign-in keys and your own settings have limits too:

* **`forceLoginOrgUUID`**: the check runs on the developer's computer and isn't a security boundary. It doesn't check the organization of a saved Claude Console key or an [Anthropic profile](https://code.claude.com/docs/en/authentication#anthropic-profiles-and-federation-credentials). Unless you also [require the sign-in](/docs/third-party/claude-desktop/admin-console-claude-code#require-the-sign-in-with-managed-settings), both still work on the Anthropic API, and a saved Claude Console key also works at an `ANTHROPIC_BASE_URL` that the developer sets.
* **`enforceAnthropicSignIn`**: it applies only when Claude Code can read the managed settings that set it. If you set neither `forceLoginOrgUUID` nor `allowedAdminConsoleOrgUUIDs`, no session starts on a cloud provider or a custom base URL.
* **OpenTelemetry export**: a developer can still stop it on their own computer, for example with a very short export timeout. They can also change the identity that it sends.
* **`claude mcp` commands**: commands such as `claude mcp list` can use an out-of-date stored copy of your settings. On a computer whose managed settings name your organization, these commands can ignore the `allowedMcpServers` list in your JSON. While **Allow local MCP servers** is off, `claude mcp add` can then refuse a local server on that list. `enforceAnthropicSignIn` in the computer's managed settings makes `claude mcp` commands download your settings first. Don't set it on a computer that also runs Claude Desktop on your provider.
* **Settings that run commands**: these settings can run a command on the developer's computer, in some cases without asking the developer. They are **AWS profile name**, **AWS config directory**, **GCP credentials file path**, and **Helper script** on your **Connection** page, **OTLP headers helper script** on your **Telemetry & updates** page, and `hooks` and `statusLine` in your JSON. Give the Owner role, and any other access to the **Desktop 3P** pages, the **Claude Code** page, or groups' policies, only to people you trust to run programs on developers' computers.

To enforce budgets and rate limits and to log each model request, use an LLM gateway.