# Where your data goes with the admin console
Source: https://claude.com/docs/third-party/claude-desktop/admin-console-data

Review the main kinds of data in an Enterprise Admin Console deployment, whether Anthropic stores each one, and what stays on users' devices.

With the [Enterprise Admin Console](/docs/third-party/claude-desktop/admin-console), prompts, responses, and files go to your inference provider, as they do with MDM or a bootstrap server. Anthropic holds your user list and the settings you save. If you turn on usage analytics, Anthropic also holds token and session counts from your users' apps.

Users are provisioned a Claude account only to sign in and receive their settings. The app never sends Claude account credentials or tokens to your provider. Anthropic doesn't hold the tokens from your users' sign-ins to your provider.

## What Anthropic stores

These are the main kinds of data in an Enterprise Admin Console deployment, and whether Anthropic stores each one.

### Content and credentials

| Data | Does Anthropic store it? |
| - | - |
| Prompts, model responses, and tool inputs and outputs | **Depends on the provider.** They go to your inference provider, and tool calls go to the connectors you configure. If you configure the [remote Microsoft 365 connector](/docs/third-party/claude-desktop/connectors-m365#remote-connector), which Anthropic hosts, the connector's tool inputs and outputs pass through Anthropic's infrastructure. For Microsoft Foundry, Anthropic operates the Claude models and handles conversation data as an independent processor for Microsoft. For Claude Platform on AWS and Claude Models on Google Cloud (Anthropic managed), conversations are sent to Anthropic. See [Data handling by provider](/docs/third-party/claude-desktop/overview#data-handling-by-provider) for each provider's data path. |
| Conversation history, projects, memory, and uploaded files | **No.** They stay on the device. To take them to another device, see [Move a user to a new device](/docs/third-party/claude-desktop/move-to-new-device). What Claude reads becomes part of the conversation, which goes to your inference provider. See [Data handling by provider](/docs/third-party/claude-desktop/overview#data-handling-by-provider). |
| Credentials for your inference provider and MCP servers, such as API keys, bearer tokens, and secrets | **No**, except the client secret of a Google Desktop-app OAuth client, which Google doesn't treat as confidential. You can enter one for [Google sign-in to your provider](/docs/third-party/claude-desktop/admin-console#choose-how-users-authenticate-to-your-provider) or for a [managed MCP server that signs in with Google](/docs/third-party/claude-desktop/mcp-sign-in#where-the-client-secret-goes). Keep every other credential on users' devices. The console refuses to save any other credential that it recognizes. |
| Plugin and skill content | **No.** It stays in your own repositories or on devices. The console stores marketplace locations and installation settings, not content. What Claude reads becomes part of the conversation, which goes to your inference provider. See [Data handling by provider](/docs/third-party/claude-desktop/overview#data-handling-by-provider). |
| OpenTelemetry export, if you configure a collector | **No.** It goes to your collector only. |

### Accounts and settings

| Data | Does Anthropic store it? |
| - | - |
| User accounts (name and work email), group membership, and administrator roles | **Yes.** Anthropic also stores each request to join your organization and each invitation, including the invited person's email address and role. |
| Sign-in records: browser sessions, sign-in attempts, and the tokens that Anthropic issues to users' apps at sign-in | **Yes.** Anthropic stores a hash of each session's secret and of each token, not the value itself. A record can include details such as the person's email address, IP address, user agent, location down to the city, sign-in method, and the time. |
| **Organization settings** other than the Claude Desktop configuration | **Yes.** Anthropic stores settings such as your organization's name and logo, allowed email domains, how people can join, your IP allowlist, session length, your help contact's name and email address, and single sign-on and SCIM connections. |
| The configuration your administrators save, organization-wide and per group | **Yes.** Anthropic delivers it to users' apps. The configuration has no field meant for a credential other than a Google Desktop-app OAuth client secret. The configuration also includes each request header value that you save, so [keep secrets out of request headers](/docs/third-party/claude-desktop/admin-console#keep-secrets-out-of-the-console). |
| API keys for your Claude organization, which you create under [**Organization settings > API**](https://claude.ai/admin-settings/api-access) | **Yes**, as a hash, not the key itself. Anthropic also stores each key's name and scopes, a hint made of the key's first and last few characters, and who created, disabled, or deleted the key and when. |

### Logs, telemetry, and analytics

| Data | Does Anthropic store it? |
| - | - |
| Your Claude organization's audit logs: events such as Claude sign-ins and sign-outs, invitations, role changes, and group changes | **Yes**, whether or not the [**Compliance API**](/docs/third-party/claude-desktop/admin-console-analytics#audit-administrator-changes) switch is on. An event can include details such as the names and email addresses of the people involved, and the IP address, device ID, and user agent of the person who acted. To export the logs, see [Export audit logs](/docs/third-party/claude-desktop/admin-console-analytics#export-audit-logs). |
| The Compliance API's Activity Feed: events such as Claude sign-ins, role changes, and saves of the Claude Desktop configuration and permission policies | **Yes**, for events that happen while the [**Compliance API**](/docs/third-party/claude-desktop/admin-console-analytics#audit-administrator-changes) switch is on. Turning the switch off doesn't delete events that Anthropic has already recorded. An event can include details such as the email addresses of the people involved, and the IP address and user agent of the person who acted. |
| Essential telemetry (crash and error reports) and non-essential telemetry (product analytics) from Claude Desktop | **Yes**, unless you turn them off on the **Telemetry & updates** page. In Claude Desktop 20.3155.0 or later, the app also sends no crash or error reports if your organization has [certain data terms](/docs/third-party/claude-desktop/telemetry#essential-telemetry), such as zero data retention. Neither kind of telemetry contains prompt or response content. [Telemetry categories](/docs/third-party/claude-desktop/telemetry#telemetry-categories) describes what each category contains. |
| Service logs for the console, Claude sign-in, and the requests that users' apps send to Anthropic | **Yes.** A log entry can include details such as organization and account IDs, IP address, user agent, the time, and the API route called and its result. Anthropic also keeps analytics of the console and Claude sign-in, such as pages that a person views and actions that they take. The telemetry switches on the **Telemetry & updates** page don't affect these logs or analytics. |
| Usage analytics: session, token, and estimated-cost counts per user, conversation, and model | **Yes**, if you turn on the **Report desktop usage to this organization** switch on the **Telemetry & updates** page. The switch is off by default. Users' apps report new counts only while the switch is on, and turning the switch off doesn't delete counts that Anthropic has already received. If an administrator [deletes the stored counts](/docs/third-party/claude-desktop/admin-console-analytics#stop-reporting-and-delete-usage-data), Anthropic keeps a record of the request. The counts contain no prompt, response, or file content. [Usage analytics](/docs/third-party/claude-desktop/admin-console-analytics#usage-analytics) lists exactly what each report contains. |
| Settings downloads by Claude Code outside Claude Desktop: the user's Claude account ID, the time, and the Claude Code version | **Yes**, while the **Report desktop usage to this organization** switch is on, for users whom you [allow to sign in from Claude Code](/docs/third-party/claude-desktop/admin-console-claude-code#turn-on-sign-in-from-claude-code). The sign-in and the switch are off by default. Anthropic keeps each record for 365 days. [Claude Code settings downloads](/docs/third-party/claude-desktop/admin-console-analytics#claude-code-settings-downloads) lists what each record contains and how to delete the records. |
| Logs of [site safety check](/docs/third-party/claude-desktop/browser#site-safety-check) requests from Claude in Chrome and the built-in browser | **Yes.** The logs contain the user's account ID, IP address, the timestamp of the request, and the user's OS/Chrome version. When a checked site is on Anthropic's site safety list, Anthropic also keeps a separate record that includes the site's host name, with no account ID, organization ID, or IP address. |

### Support data

| Data | Does Anthropic store it? |
| - | - |
| Messages that your administrators or users send to Anthropic support from claude.ai | **Yes.** Anthropic and its support vendor store each conversation. A conversation can include the sender's name, email address, account ID, and role, and details of your organization such as its name and plan. |
| Details that Anthropic's support vendor receives whether or not anyone contacts support | **Yes.** Anthropic sends the vendor a record with details such as your organization's ID, name, plan, creation time, and a count of members and pending invitations. Anthropic sends the record when your organization is created and again at some later events, such as when a person accepts an invitation. When a person opens the user menu on claude.ai, the page loads the vendor's chat script. Through the script, the vendor receives details such as the person's name, email address, account ID, and role, and the organizations that the person belongs to. |

## What the app sends to Anthropic

The app contacts `api.anthropic.com` at every launch to check the user's sign-in and download the configuration. While the app runs, it contacts `api.anthropic.com` again every 10 minutes by default to check for configuration changes. The app contacts `claude.ai` when the user signs in, and the sign-in pages load scripts and browser checks from other [required hosts](/docs/third-party/claude-desktop/admin-console#required-hosts).

### Telemetry defaults

The [telemetry categories and keys](/docs/third-party/claude-desktop/telemetry#telemetry-categories) and the [egress hosts](/docs/third-party/claude-desktop/firewall) apply unchanged. Essential and non-essential telemetry are on until you turn them off on the **Telemetry & updates** page. In Claude Desktop 20.3155.0 or later, your organization's [data terms](/docs/third-party/claude-desktop/telemetry#essential-telemetry) can also turn off essential telemetry. The app attributes crash reports and product analytics to your organization automatically, and also attributes product analytics to the signed-in user's Claude account. An OpenTelemetry collector that you configure on the same page must use an `https://` endpoint.

## Configuration kept on devices

From Claude Desktop 2.7032.0, each device keeps a copy of part of the last configuration it downloaded from the admin console. The app applies the copy at the next launch, before it has downloaded the current configuration. The copy holds the following:

* Your organization's ID and name
* The **Block essential telemetry** and **Block nonessential telemetry** switches
* The **Microsoft 365 native sign-in broker** and **Default Quick Entry shortcut** settings
* Some restrictions, such as **Block nonessential services** turned on or **Allow local MCP servers** turned off. From Claude Desktop 7.37095.0, those restrictions include **Block auto-updates** turned on.

The copy can also hold the **Skip WebFetch domain check** switch turned on and the **Disabled built-in tools** list. The copy doesn't hold other lists, such as the folders and network hosts the app may use, or whether the Claude and Code tabs are available. Signing out of Claude Desktop deletes the copy.

### Keep less on devices

To keep less on devices, open **Organization settings**, go to the **Telemetry & updates** page under **Desktop 3P**, and turn on the **Keep only your organization ID and restrictions on disk** switch. The copy then holds only your organization ID and restrictions. Releases before 2.7032.0 keep the whole configuration except secrets, and ignore the switch.

When you turn on the switch, a running app trims its copy at its next configuration check (every 10 minutes by default), without a relaunch. An app that isn't running trims its copy at the next launch that downloads the configuration. Turning on the switch has two effects for users:

* From the first launch after a device trims its copy, the app sends no crash reports to Anthropic, even while the **Block essential telemetry** switch is off. Error stack traces and performance timings still leave the device while the **Block essential telemetry** switch is off. An app that is already running keeps sending crash reports until it relaunches. For support, you then collect logs from affected devices yourself, as described under [Essential telemetry](/docs/third-party/claude-desktop/telemetry#essential-telemetry).
* The sign-in screen can't show your organization's name until the app has downloaded the configuration.

## Shared computers

Give each user their own computer login. Claude Desktop keeps conversation history for each computer login and organization, not for each Claude account, and **Log out** doesn't delete it. Members of your organization who share a computer login see each other's conversations. If people must share a login, ask each person to choose **Log out** from the account menu when they finish, so that the next person signs in with their own Claude account.