# Migrate to the admin console or use it with MDM
Source: https://claude.com/docs/third-party/claude-desktop/admin-console-migration

Move a Claude Desktop fleet and its users' work to the Enterprise Admin Console, see which settings a managed profile still controls, or return to MDM.

You can move a fleet from [MDM](/docs/third-party/claude-desktop/mdm), a [bootstrap server](/docs/third-party/claude-desktop/bootstrap), or [in-app configuration](/docs/third-party/claude-desktop/in-app-configuration) to the [Enterprise Admin Console](/docs/third-party/claude-desktop/admin-console) and keep your inference provider, unless that provider is the [Claude API](/docs/third-party/claude-desktop/admin-console#limitations). Users' earlier work stays on each device. With automatic import on, the app copies that work on the same device so it appears under your organization.

## Migrate an existing fleet to the admin console

First [request an organization and connect your identity provider](/docs/third-party/claude-desktop/admin-console#set-up-the-admin-console). Then try these steps on a test device.

> [!WARNING]
>
> With automatic import on, the app migrates users' work once on each device, the next time it starts after the user signs in to your organization. Finish the configuration before users sign in.
>
> A device that already migrated into another admin console organization, such as a test organization, doesn't migrate again. You can [let its user import earlier sessions](#what-is-not-migrated) instead.

**1. Import your configuration**

[Import your current configuration file](#start-from-an-existing-configuration-file), and put settings that differ between groups in [permission policies](/docs/third-party/claude-desktop/admin-console#per-group-permission-policies). Set every setting you rely on, because the console's configuration replaces the profile's.

**2. Check the settings that affect migration**

Check these under **Organization settings > Desktop 3P**:

* **Users' work**: on the **Capabilities** page, under **Claude.ai data import**, turn the **Automatically import earlier third-party sessions** switch on to migrate users' work, or off to skip the migration. The default [depends on your inference provider](#what-automatic-import-does).
* **Plugins, skills, and scheduled tasks**: the app skips uploaded plugins, saved skills, or scheduled tasks if you turned off that feature. It also skips optional plugins that you don't offer yet, so add your marketplaces on the **Plugins** page. Changing those settings later doesn't migrate the skipped items.
* **Designs and slide decks**: if users have any, [turn on Design and Slides](/docs/third-party/claude-desktop/design-and-slides#turn-on-design-and-slides)
* **Telemetry**: essential and non-essential telemetry are off by default with a bootstrap server, and on with the console. To keep them off, turn on the **Block essential telemetry** and **Block nonessential telemetry** switches on the **Telemetry & updates** page.

> [!WARNING]
>
> A migrated scheduled task that was turned on and [arrives on **Auto**](#scheduled-tasks-after-migration) starts in that mode at its next scheduled time, and the user isn't asked first. To prevent this, turn off **Allow Auto mode** ([`autoModeEnabled`](/docs/third-party/claude-desktop/configuration#automodeenabled)) on the **Capabilities** page, and in any [permission policy](/docs/third-party/claude-desktop/admin-console#per-group-permission-policies) that turns it on, before users sign in. This turns Auto mode off for every session and task.

**3. Update Claude Desktop**

Update devices to Claude Desktop 5.11492.0 or later. [Earlier releases migrate fewer items](#devices-that-migrated-on-an-earlier-release), and a later update brings back few or none of them.

**4. Remove the managed profile**

Remove the Claude Desktop configuration profile or registry policy, including one that carries only bootstrap keys. Delete the keys (in the Windows registry, the values) and don't leave them empty. For example, if only an empty `bootstrapUrl` is left, the app ignores the admin console and opens standard Claude Desktop. On Windows, check both `HKLM\SOFTWARE\Policies\Claude` and `HKCU\SOFTWARE\Policies\Claude`.

You can keep a profile that sets only [app-behavior keys](/docs/third-party/claude-desktop/mdm#update-keys-and-managed-precedence) and [`forceLoginOrgUUID`](/docs/third-party/claude-desktop/admin-console-sign-in#allow-only-your-organization-with-mdm).

* **Devices that need a network proxy**: [keep the network proxy keys](#devices-that-need-a-network-proxy)
* **Devices that keep a profile with any other key**: see [Devices with a managed profile](#devices-with-a-managed-profile)
* **Devices configured in the app**: the user signs out and chooses the Anthropic sign-in option, as described under [Single-machine setup](/docs/third-party/claude-desktop/installation#single-machine-setup)

**5. Have users sign in**

Have users [sign in to Claude with their work email address and restart the app](/docs/third-party/claude-desktop/admin-console#user-sign-in-steps). If automatic import is on, tell them what to expect by sending them [Automatic import of earlier third-party sessions](/docs/third-party/claude-desktop/import#automatic-import-of-earlier-third-party-sessions).

### Start from an existing configuration file

The console reads JSON, `.reg` files, `.mobileconfig` profiles, and XML `.plist` files. Get the file from the place where your configuration is today:

> [tab] macOS
>
> Use the `.mobileconfig` profile or XML `.plist` file that your MDM deploys. For a signed profile or a binary `.plist` file, the console shows the command that converts it.

> [tab] Windows
>
> Use the `.reg` file that you deploy. With Group Policy or Intune, use a device that has the policy. Open Command Prompt in a folder that doesn't sync to a cloud drive, then run this command:
>
> ```bat Command Prompt theme={null}
> reg export HKLM\SOFTWARE\Policies\Claude claude-policy.reg /y
> ```
>
> The command writes `claude-policy.reg` to that folder. If the command doesn't write a file, or the console reads no settings from the file, replace `HKLM` with `HKCU`. `claude-policy.reg` holds every value in plain text, including any credential that the policy sets, so delete it after the upload.

> [tab] Linux
>
> Use `/etc/claude-desktop/managed-settings.json`.

> [tab] Bootstrap or JSON
>
> Use the JSON that your bootstrap server returns. If you write the JSON yourself, put the keys at the top level, named exactly as in the [configuration reference](/docs/third-party/claude-desktop/configuration).

> [tab] Claude Desktop
>
> Open the [in-app configuration window](/docs/third-party/claude-desktop/in-app-configuration#open-the-configuration-window):
>
> * **On the workstation where you built the configuration**: go to **Export > JSON config**
> * **On a device that an MDM profile or registry policy configures**: go to **Export > JSON config (redacted)**, which requires Claude Desktop 4.23118.0 or later. The file masks the values of API key, token, and header settings. Before you upload or share the file, check its URLs, arguments, and text fields for other secrets.

Then import the file:

1. Go to **Organization settings > Desktop 3P > Connection** and click **Import configuration…**.
2. Choose the file or paste its text.
3. Review the changes and the list of values that the console can't store, such as API keys and bootstrap keys. If the file's connection can't be stored, the console keeps your saved connection.
4. Make sure that the file's [request headers hold no secret](/docs/third-party/claude-desktop/admin-console#keep-secrets-out-of-the-console), then click **Replace configuration**.

A configuration file can turn automatic import on or off. After you click **Replace configuration**, and before users sign in, check the **Automatically import earlier third-party sessions** switch on the **Capabilities** page.

### What automatic import does

With automatic import on, the app copies [users' work](#what-is-migrated) on the same device, without asking users, so the work appears under your organization. The default depends on the inference provider that the console gives the user:

* **Claude Platform on AWS, Claude Models on Google Cloud (Anthropic managed), or Microsoft Foundry**: off. Users start with an empty history, and the app doesn't copy their earlier work until you turn automatic import on.
* **Any other provider**: on

To turn automatic import on or off, go to **Organization settings > Desktop 3P > Capabilities**. Under **Claude.ai data import**, click the **Automatically import earlier third-party sessions** switch, and then click **Save changes**.

The app sends migrated work to the inference provider that the console gives the user, even if the user did that work with a different provider:

* **Scheduled tasks** that arrive turned on run on the console's provider at their next scheduled time
* **Memory and instructions** go to the console's provider in new conversations
* **Chats, tasks, and Code sessions** go to the console's provider when the user continues them. Chats and tasks also go to that provider when Claude [reads them from another conversation](/docs/third-party/claude-desktop/data-storage#access-between-chats-and-tasks).

To see who handles that data, read [Data handling by provider](/docs/third-party/claude-desktop/overview#data-handling-by-provider).

Set the switch before users sign in. If you turn it on later, each device migrates the next time the app starts. Scheduled tasks that a user made again in the meantime then appear twice. The earlier copy can arrive turned off, or both copies can run, so ask users to check their scheduled tasks. If you turn the switch off later, devices that already migrated keep their items.

### What is migrated

With automatic import on, Claude Desktop 5.11492.0 or later migrates these items in the background. The originals stay in place, so migrated sessions use disk space a second time.

* Sessions in the Claude and Code tabs, in their custom groups in the sidebar. Tasks keep their connected folders. Sessions in the Claude tab keep their attached files, apart from those under [What is not migrated](#what-is-not-migrated).
* Projects, with their descriptions, folders, and sidebar pins
* Live artifacts (interactive pages), with their earlier versions
* [Designs and slide decks](/docs/third-party/claude-desktop/design-and-slides), with Claude Desktop 7.37095.0 or later
* Memory, unless the user paused it
* Users' global instructions and **Instructions for Claude**, unless they already set them in your organization
* [Scheduled tasks](#scheduled-tasks-after-migration) and their history, except one-time tasks whose time has passed
* Plugins that users uploaded, unless [`userPluginUploadsEnabled`](/docs/third-party/claude-desktop/configuration#userpluginuploadsenabled) is `false`
* Skills that users saved, unless [`skillCreationEnabled`](/docs/third-party/claude-desktop/configuration#skillcreationenabled) is `false`
* Optional organization plugins that users turned on, if you offer them from your plugins directory, from a marketplace that your inference gateway serves, or from a marketplace at the same repository or URL as before
* Users' choices to turn off or remove plugins that your organization installs automatically, with Claude Desktop 20.10192.0 or later. On earlier versions, these plugins are installed and turned on again.
* Users' choices to turn off tools and connectors, or to have Claude ask before it uses a tool, with Claude Desktop 20.12914.0 or later. These choices don't carry over to a connector that has a different name in your organization. On some earlier versions, these tools are on again after the move.
* Sessions that users imported from a [Claude Desktop export](/docs/third-party/claude-desktop/move-to-new-device#move-data-with-an-export) or a folder, and the projects and scheduled tasks of an export that they imported with **Import as my own**

### What is not migrated

Users set up these items again:

* Links on each [project's page](/docs/third-party/claude-desktop/import#open-the-page-of-a-project), and [access to a project's folder in Chat](/docs/third-party/claude-desktop/import#make-an-imported-project-folder-readable-in-chat)
* [Design systems that they added on the computer](/docs/third-party/claude-desktop/design-and-slides#add-a-design-system-on-one-computer)
* Sidebar pins of sessions and scheduled tasks
* Marketplaces that they added, the plugins from those marketplaces, and optional organization plugins that the migration skipped
* App preferences for the model and notifications, and per-tool permissions other than those under [What is migrated](#what-is-migrated)
* "Always allow" choices in tasks in the Claude tab and in scheduled tasks
* Files attached to Code sessions, and some files attached in the Claude tab. These include configuration files such as `CLAUDE.md`, `.mcp.json`, and `.env`, and files that a nearly full disk had no room for.
* The sign-in to any connector that asks them to click **Connect**. If users sign in with your identity provider (OIDC), every connector they had signed in to asks again. A server that accepts a token in a header can use a [**Headers helper script**](/docs/third-party/claude-desktop/admin-console#keep-secrets-out-of-the-console) instead.

To let users import their claude.ai conversations, and any local sessions that the migration left out, with the [import wizard](/docs/third-party/claude-desktop/import#open-the-import-wizard), turn on the **Enable import** switch (off by default) under **Claude.ai data import** on the **Capabilities** page.

### Scheduled tasks after migration

Each scheduled task arrives with **Default model**, and stays on or off as it was. If the user had already made a scheduled task in your organization, the user's earlier tasks in the same tab (Claude or Code) can arrive turned off instead. A task's permission mode can change:

* **A task that ran on Auto or in bypass permissions mode**: it arrives on **Auto** if its tab offers that mode when the device migrates. The Claude tab offers it only if [`autoModeEnabled`](/docs/third-party/claude-desktop/configuration#automodeenabled) is `true`. The Code tab offers it unless `autoModeEnabled` is `false` or a managed Claude Code setting turns Auto mode off.
* **Any other task, or one whose tab doesn't offer Auto**: it arrives without its permission mode. Until the user sets the mode again, a run that needs an approval waits for them.

### Devices that migrated on an earlier release

If a device migrated before Claude Desktop 5.11492.0, send its user [the list of items to check](/docs/third-party/claude-desktop/import#if-the-automatic-copy-ran-on-an-earlier-version). An update can bring some of the missing items only while [automatic import is on](#what-automatic-import-does). Turning on automatic import also migrates the devices that haven't migrated yet.

> [accordion] What an update brings over
>
> A device that migrated before one of these releases gets the items the first time it starts that release or a later one, if the **Automatically import earlier third-party sessions** switch is on:
>
> * **7.37095.0**: designs and slide decks. Until then, they stay on the device but aren't listed.
> * **5.1231.0**: the work of a user who had projects, scheduled tasks, or instructions but no sessions. Projects and scheduled tasks that the user made again appear twice, and a migrated task that was turned on runs as well as the new task. The migrated task can arrive on **Auto** unless `autoModeEnabled` is `false` when the device updates.
> * **2.42304.0**: optional organization plugins from a marketplace at the same repository or URL as before

## Devices with a managed profile

A managed profile is a macOS configuration profile, a Windows registry policy, or the Linux `/etc/claude-desktop/managed-settings.json` file. If the profile sets any key other than [app-behavior keys](/docs/third-party/claude-desktop/mdm#update-keys-and-managed-precedence), the device uses the profile's configuration until its user moves the device to the admin console. You can [prevent the move or allow it only for your organization](/docs/third-party/claude-desktop/admin-console-sign-in#keep-a-device-on-its-managed-profile).

To move a device, which requires Claude Desktop 2.37337.0 or later:

1. If the profile sets an inference provider or bootstrap keys, choose **Log out** from the account menu, then **Or sign in with Claude.ai**. If that option is missing, remove [`deploymentMode`](/docs/third-party/claude-desktop/configuration#deploymentmode) from the profile, and [`disableDeploymentModeChooser`](/docs/third-party/claude-desktop/configuration#disabledeploymentmodechooser) from the profile and your bootstrap server's response.
2. Sign in to your organization.
3. If the app asks **Which organization do you want to work in?**, choose your organization. Otherwise, restart the app when it asks.

The device then stays on the console's configuration at later launches. Deploying the profile again doesn't move the device back, except as described under [Return a fleet to MDM](#return-a-fleet-to-mdm).

After the move, remove the profile's inference provider and bootstrap keys. The device keeps opening the console's configuration until its user signs out or switches away. While those keys stay, users can go back to the profile's configuration from the account menu or the sign-in screen. [**Require this organization in Claude Desktop**](/docs/third-party/claude-desktop/admin-console-sign-in#require-users-to-switch-to-your-organization) doesn't remove the profile from the **Which organization do you want to work in?** question.

### Which settings apply on a device with a managed profile

On a device whose profile sets only [app-behavior keys](/docs/third-party/claude-desktop/mdm#update-keys-and-managed-precedence), the console's settings apply, except for the keys that Claude Desktop takes from the profile alone.

If the profile sets any other key, including `forceLoginOrgUUID`, a device on the console's configuration still takes these from the profile:

* The [network proxy keys](/docs/third-party/claude-desktop/network-proxy#pin-a-proxy-from-managed-configuration).
* [`disableWslSessions`](/docs/third-party/claude-desktop/configuration#disablewslsessions).
* The keys described under [Keep a device on its managed profile](/docs/third-party/claude-desktop/admin-console-sign-in#keep-a-device-on-its-managed-profile).
* [`isLocalDevMcpEnabled`](/docs/third-party/claude-desktop/configuration#islocaldevmcpenabled) set to `false`, for local (stdio) servers in the console's managed MCP servers only. The app starts such a server only if the profile's own [`managedMcpServers`](/docs/third-party/claude-desktop/configuration#managedmcpservers) lists a local (stdio) server of the same name, and it uses the profile's command, arguments, and environment. The profile's value doesn't block local MCP servers that users add. To keep blocking them, turn off **Allow local MCP servers** on the console's **Connectors** page.

Other settings come from the console, including the inference provider, restrictions, telemetry, and the update, relaunch window, and re-check keys. The profile's values, and its bootstrap server's, don't apply even where the console leaves a setting unset. The app doesn't fall back to the profile's provider or server when it can't reach `api.anthropic.com`.

> [accordion] Before the app downloads the configuration at launch
>
> The app applies [what it kept of the last download](/docs/third-party/claude-desktop/admin-console-data#configuration-kept-on-devices), not the profile's values.
>
> From Claude Desktop 7.37095.0, what the device keeps of the last download includes the console's **Block auto-updates** switch if it was turned on. Updates then stay blocked at each launch until the app, at a launch, downloads a configuration with the switch turned off. The block ends at that launch or at the next one. Signing out also ends it. If the switch was off, nothing from the console blocks updates before the app downloads the configuration.

### Devices that need a network proxy

Keep the [network proxy keys](/docs/third-party/claude-desktop/network-proxy#pin-a-proxy-from-managed-configuration) in a managed profile, because the console can't set them. With only these keys in its profile, the device [ignores the console's `relaunchEnforcementHours`](/docs/third-party/claude-desktop/mdm#update-keys-and-managed-precedence) and uses the default of 24 hours.

To use another value, set both `relaunchEnforcementHours` and `configRecheckIntervalMinutes` in the profile. To keep both keys in the console instead, add [`forceLoginOrgUUID`](/docs/third-party/claude-desktop/admin-console-sign-in#allow-only-your-organization-with-mdm) to the profile, which also limits sign-in on the device to your organization.

## Return a fleet to MDM

To move devices off the admin console, deploy one of these profiles:

* **MDM or bootstrap delivery**: your earlier profile, with [`deploymentMode`](/docs/third-party/claude-desktop/mdm#restrict-a-device-to-one-deployment-mode) set to `3p` and [`disableDeploymentModeChooser`](/docs/third-party/claude-desktop/configuration#disabledeploymentmodechooser) set to `true`. Devices return to the profile's configuration at the app's next launch.
* **Standard Claude Desktop**: a profile of standard Claude Desktop keys that sets [`forceLoginOrgUUID`](/docs/cowork/hipaa-setup#what-each-claude-desktop-key-does) to the ID of the organization that your users move to

> [!WARNING]
>
> Keep a key that [restricts the deployment mode](/docs/third-party/claude-desktop/mdm#restrict-a-device-to-one-deployment-mode) (or, for standard Claude Desktop, `forceLoginOrgUUID`) in the profile. On Claude Desktop 2.37337.0 or later, without the key the device goes back to the admin console's configuration at its next launch, without asking the user. If the user's sign-in to your organization has expired or you removed the user, the app shows your organization's sign-in screen or a **Restart required** prompt instead.
>
> A device that left the admin console's configuration on an earlier release goes back too, so add `disableDeploymentModeChooser` to the profile before devices update. A key that you add later takes effect at the device's next launch.

Conversations created under the console's configuration stay on the device but don't appear in the app's history under the profile. To let users [import them](/docs/third-party/claude-desktop/import#open-the-import-wizard), set [`claudeAiImport`](/docs/third-party/claude-desktop/configuration#claudeaiimport) with `enabled` set to `true` in the profile.