# Restrict Claude Desktop sign-in to your organization
Source: https://claude.com/docs/third-party/claude-desktop/admin-console-sign-in

Keep devices on your Enterprise Admin Console settings, keep personal accounts out of Claude Desktop, and manage users in several organizations.

The [Enterprise Admin Console](/docs/third-party/claude-desktop/admin-console) alone doesn't keep a device on your organization's settings. The app applies the settings on the device and stores the sign-in in the user's own [application data directory](/docs/third-party/claude-desktop/data-storage#where-data-lives). A user can stop using your settings, for example by signing out, deleting the app data, or setting up their own inference provider in the app.

## Limit Claude Desktop to your organization

These controls still apply when a user stops using your settings:

* **Device management**: [deploy `forceLoginOrgUUID`](#allow-only-your-organization-with-mdm) in a machine-level managed profile. The app then ignores an inference provider that a user sets up in the app and limits standard Claude Desktop sign-in to your organization. You continue to manage settings in the console.
* **Network**: at your firewall or secure web gateway, block inference endpoints other than your provider's. The app needs `api.anthropic.com` and `claude.ai`, so limit those hosts to your Claude organizations, including your admin console organization, with [tenant restrictions](https://support.claude.com/en/articles/13198485-enforce-network-level-access-control-with-tenant-restrictions).
* **Inference provider**: in your provider's access policies, set who can send model requests to your provider, whichever app or configuration the requests come from.

### Allow only your organization with MDM

Set [`forceLoginOrgUUID`](/docs/cowork/hipaa-setup#what-each-claude-desktop-key-does) to your Claude organization's ID. If the device's profile sets only [app-behavior keys](/docs/third-party/claude-desktop/mdm#update-keys-and-managed-precedence), adding this key changes [which settings apply](/docs/third-party/claude-desktop/admin-console-migration#which-settings-apply-on-a-device-with-a-managed-profile).

**1. Update devices**

Update to Claude Desktop 2.37337.0 or later. Earlier versions ignore the admin console when this key is set.

**2. Copy the key and value**

Go to **Organization settings > Desktop 3P > Connection**. Under **Desktop sign-in**, copy the **Key** and the **Value** from the **Allow only this organization with device management (MDM)** row. The value isn't [`deploymentOrganizationUuid`](/docs/third-party/claude-desktop/configuration#deploymentorganizationuuid), which is a UUID you generate.

**3. Add the key to the managed profile**

Put the key in one of the [locations the app reads](/docs/third-party/claude-desktop/mdm#4-deploy-the-configuration). Enter a single ID without braces or quotation marks. For several organizations, enter a JSON array as one string, such as `["ID-1","ID-2"]`.

* **Windows**: use a String value (`REG_SZ`) in the same hive as the profile's other keys. The app ignores user policy (`HKCU`) when machine policy (`HKLM`) holds any value.
* **macOS**: if the Mac has a machine profile for the app, add the key to that profile
* **[Configuration template](/docs/third-party/claude-desktop/mdm#export-a-configuration-template)**: use the **Required organization** setting

**4. Restart Claude Desktop**

Restart the app after the profile reaches the device. A user who signs in to standard Claude Desktop with an account that isn't in your organization sees "This account is not approved by your enterprise admin" and can only log out.

If the value lists only other IDs, or the app can't read it, the app uses only the profile and the console's settings stop applying. Correct the value and restart Claude Desktop. If the console's settings don't return, have the user [sign in to your organization again](/docs/third-party/claude-desktop/admin-console-migration#devices-with-a-managed-profile).

If the profile selects the Claude API, `forceLoginOrgUUID` alone doesn't limit **Sign in with Claude Console**. See [Limit Claude Console sign-in to your organizations](/docs/third-party/claude-desktop/claude-api#limit-claude-console-sign-in-to-your-organizations).

### Keep a device on its managed profile

On Claude Desktop 2.37337.0 or later, a user who belongs to any organization that uses the admin console can move a device to that organization's configuration by signing in. The organization doesn't have to be yours. To prevent the move, or to allow it only for your organization, set one of these keys in the device's [managed profile](/docs/third-party/claude-desktop/admin-console-migration#devices-with-a-managed-profile):

* **Prevent the move:** set `deploymentMode` to `3p` in a profile that says what the app connects to, or to `1p` in a profile that leaves the device on standard Claude Desktop. The app ignores the admin console, and a device that already moved leaves the console's configuration at its next launch. Devices on versions before 4.16336.0 also need `disableDeploymentModeChooser`, as described under [Restrict a device to one deployment mode](/docs/third-party/claude-desktop/mdm#restrict-a-device-to-one-deployment-mode).
* **Allow only your organization:** [set `forceLoginOrgUUID`](#allow-only-your-organization-with-mdm). The app ignores the admin console configuration of any other organization, and devices already on your organization's configuration stay on it. If the profile also sets an inference provider, the device runs on that provider unless a user signs in with a claude.ai account.

> [!WARNING]
>
> On a device that uses the admin console, adding one of these keys to a profile that sets only [app-behavior keys](/docs/third-party/claude-desktop/mdm#update-keys-and-managed-precedence) changes [which settings apply](/docs/third-party/claude-desktop/admin-console-migration#which-settings-apply-on-a-device-with-a-managed-profile). With `deploymentMode` set to `3p` or `1p`, or `disableDeploymentModeChooser` set to `true`, the profile becomes the device's whole configuration, and the device stops using the admin console. To keep users from dismissing the **Switch and restart** prompt, leave such a profile as it is and [require users to switch](#require-users-to-switch-to-your-organization).

## Users in more than one Claude organization

If a user also belongs to an organization that doesn't use the admin console, Claude Desktop opens in that organization and offers **Switch and restart** or **Not now**. A user who chooses **Not now** isn't asked again on that device, and can switch later from the account menu.

Each move into or out of your organization restarts the app. To leave, the user chooses **Log out** or another organization from the account menu, and signs in to Claude again. Leaving also ends their in-app sign-in to your inference provider.

### Require users to switch to your organization

To remove **Not now**, go to **Organization settings > Desktop 3P > Connection** and turn on the **Require this organization in Claude Desktop** switch under **Desktop sign-in**:

* **The prompt**: it appears the next time Claude Desktop starts or the user signs in, and the user can't dismiss it. Browsers aren't affected.
* **The account menu**: while the user is in your organization, the menu lists another organization only if that organization has the same switch on
* **[Devices with a managed profile](/docs/third-party/claude-desktop/admin-console-migration#devices-with-a-managed-profile)**: if the profile sets an inference provider or bootstrap keys, no prompt appears while the app is open on the profile's configuration

### When another organization blocks the switch

Another Claude Enterprise organization can [block other accounts](#block-other-accounts-in-claude-desktop). If it has the block on and your organization doesn't, a user who uses Claude Desktop signed in to that organization can't then switch to your organization on the same computer login. Devices already on your configuration stay on it until their user signs out or switches away.

To keep your organization available, ask that organization's administrators to add your organization's ID to their **Allowed organizations** list. Copy the ID from **Value** under **Desktop sign-in** on the **Connection** page. If that organization doesn't use the admin console, the list is under **Security** in **Organization settings > Organization and access**.

## Block other accounts in Claude Desktop

> [!NOTE]
>
> Under **Desktop sign-in** on the **Connection** page, the admin console shows the **Block other accounts after a member signs in** switch and the **Allowed organizations** row only if your organization has ever turned on the switch or already has a saved list. If the console doesn't show the switch, use device management (`forceLoginOrgUUID`) or tenant restrictions, as described under [Limit Claude Desktop to your organization](#limit-claude-desktop-to-your-organization).

The switch keeps personal accounts and other organizations' accounts out of Claude Desktop without device management. After a user uses Claude Desktop signed in to your organization, the app blocks other accounts for that computer login from its next start. The block also applies on personal devices.

> [!WARNING]
>
> The person at the device can [remove the block](#unblock-other-accounts-in-claude-desktop), so the switch doesn't enforce sign-in. To enforce sign-in to your organization, deploy [`forceLoginOrgUUID`](#allow-only-your-organization-with-mdm) through device management. On a device that has the key, the key's value applies instead of the switch and the **Allowed organizations** list. On a device whose managed profile [restricts the deployment mode](/docs/third-party/claude-desktop/mdm#restrict-a-device-to-one-deployment-mode), the switch and the list don't apply, so set `forceLoginOrgUUID` in that profile.

Check what the block covers:

* **Accounts that stay allowed**: accounts in your organization and in the organizations on your **Allowed organizations** list. An account in your organization can also be in another organization that has this switch on. Where that account uses Claude Desktop, the other organization and the organizations on the other organization's list stay allowed too.
* **In-app inference providers**: people can still set up an inference provider [in the app](/docs/third-party/claude-desktop/in-app-configuration) or use the [Claude API account sign-in](/docs/third-party/claude-desktop/claude-api#which-devices-offer-the-claude-api-account-sign-in). To stop both on devices that use standard Claude Desktop, [set `deploymentMode` to `1p`](/docs/third-party/claude-desktop/mdm#restrict-a-device-to-one-deployment-mode) in a managed profile. Set [`forceLoginOrgUUID`](#allow-only-your-organization-with-mdm) there too, because the block doesn't apply on those devices.
* **Outside the block**: sign-ins outside Claude Desktop, such as claude.ai in a browser and the mobile apps, and other computer logins on the same device

### What people see when other accounts are blocked

People can see these messages in standard Claude Desktop:

* **"This account is not approved by your enterprise admin"**: the account isn't in an allowed organization. The person can only log out.
* **"Restricted by your admin"**: the organization in the menu isn't allowed
* **"Couldn't switch to the required organization" or "Waiting to switch to the required organization"**: the app couldn't move the account to one of its allowed organizations, and tries again on its own. The person can also reopen the app, or log out and sign in again.
* **"Organization not allowed on this computer"**: a Code session or a task tried to start in an organization that isn't allowed. Versions from 4.23118.0 and before 6.6395.0 show "Couldn't verify your sign-in".

While the app runs on your configuration with your block on, the account menu lists another organization only if it is allowed and has [**Require this organization in Claude Desktop**](#require-users-to-switch-to-your-organization) on.

### Unblock other accounts in Claude Desktop

You can allow one organization, or remove the block. The controls are under **Desktop sign-in** in **Organization settings > Desktop 3P > Connection**.

* **One organization**: click **Edit list** in the **Allowed organizations** row, add the organization's ID on its own line below your organization's ID, and click **Save**. If the block is off, save the list before you turn the block on.
* **Every device**: turn off the **Block other accounts after a member signs in** switch. Remove users from your organization only after their devices [get the change](#when-devices-get-a-change-to-the-block), because a removed user's device can't get it.
* **One device**: ask the person at the device to sign out of your organization, quit Claude Desktop, and delete the `saved-org-lock.json` file from the [application data directory](/docs/third-party/claude-desktop/data-storage#where-data-lives). The block returns if a user signs in to your organization there while the switch is on.

The block also ends by itself at the first app start about 30 days after a user last used Claude Desktop on the device while signed in to your organization.

### When devices get a change to the block

A device gets a change to the **Block other accounts after a member signs in** switch or to the **Allowed organizations** list when a user next uses Claude Desktop there while signed in to your organization. When the change allows more accounts, the app applies it without a restart. Before Claude Desktop 6.28899.2, standard Claude Desktop applies the change at its next start, and a user might need to quit and open it twice.

To get the change to a device sooner:

* **A user is signed in to your organization there**: ask the user to quit Claude Desktop and open it again. Closing its window isn't enough.
* **A blocked account is signed in there**: the device doesn't get the change. Ask the person to log out and sign in to your organization. If the person has no account in your organization, follow the **One device** steps under [Unblock other accounts in Claude Desktop](#unblock-other-accounts-in-claude-desktop).