# Configure Auto mode
Source: https://claude.com/docs/third-party/claude-desktop/auto-mode

Turn Auto mode on or off in Claude Desktop on 3P, add allow and block rules, choose the classifier model, and run vetted tools without review

In [**Auto mode**](/docs/third-party/claude-desktop/configuration#automodeenabled), a safety classifier reviews Claude's actions and blocks the ones it judges risky.

> [!NOTE]
>
> For who reviews actions on a gateway deployment, see [Auto mode checks](/docs/third-party/claude-desktop/gateway-auto-mode).

## Turn Auto mode on or off

[`autoModeEnabled`](/docs/third-party/claude-desktop/configuration#automodeenabled) controls **Auto mode**, which needs a [model that supports it](https://code.claude.com/docs/en/permission-modes#eliminate-prompts-with-auto-mode).

* **Not set**: Code sessions offer **Auto mode** and new sessions start in it unless the user has already chosen another mode or a Claude Code `permissions.defaultMode` applies.
* **`true`**: also offers the mode in tasks in the Claude tab
* **`false`**: removes **Auto mode** from both tabs

While **Auto mode** is available, its safety classifier also decides shell commands in **Plan** mode. In Claude Desktop 20.12914.0 or later, the classifier also decides, in Code sessions in **Plan** mode, calls to tools of your MCP servers and built-in connectors that the server marks as read-only. If the classifier allows the call, Claude uses the tool without asking the user, unless your configuration sets the tool to `ask`. In Code sessions, a separately deployed Claude Code [managed-settings file](/docs/third-party/claude-desktop/code#interaction-with-claude-code%E2%80%99s-own-managed-settings) that sets `disableAutoMode` to `"disable"` also turns **Auto mode** off, whatever `autoModeEnabled` is set to.

## Tune the Auto mode classifier

To tell the Auto mode safety classifier what your organization trusts, or to add block and allow rules, use [`autoModeRules`](/docs/third-party/claude-desktop/configuration#automoderules). The key takes the value of Claude Code's [`autoMode` settings](https://code.claude.com/docs/en/auto-mode-config), and applies to tasks and to Code sessions, including those on an SSH host.

**1. Write the rules**

For example, describe an internal service, add one allow rule, and add one block rule:

```json theme={null}
{
  "autoModeRules": {
    "environment": [
      "$defaults",
      "Key internal services: the ticket tracker at tickets.example.corp"
    ],
    "allow": [
      "$defaults",
      "Creating and updating tickets in the ticket tracker is allowed: routine support work"
    ],
    "hard_deny": [
      "$defaults",
      "Never publish a package"
    ]
  }
}
```

* **Start each list with `"$defaults"`** to keep the built-in rules. An `environment`, `allow`, or `hard_deny` list without it can [replace them](https://code.claude.com/docs/en/auto-mode-config#override-the-block-and-allow-rules).
* **Use [`disabledBuiltinTools`](/docs/third-party/claude-desktop/configuration#disabledbuiltintools) to block a tool for certain.** A model applies these rules, and an `allow` rule can overrule a `soft_deny` rule.
* **Use `hard_deny` for what a user shouldn't allow after one block.** In Claude Desktop 19.39161.1 or later, after the classifier blocks a command in a Code session, Claude Code usually asks the user, who can allow it, also where your `soft_deny` rule blocked it. It doesn't ask about a command that your `hard_deny` rule blocked, except after [repeated blocks](https://code.claude.com/docs/en/permission-modes#repeated-block-thresholds), when it asks about any blocked call.
* **A value that Claude Desktop can't read turns Auto mode off** until you correct it, for example one with a misspelled member or more than 16,384 characters of JSON.

**2. Set the key**

Set `autoModeRules` where your devices [get their configuration](/docs/third-party/claude-desktop/configuration-format#which-configuration-source-applies-on-a-device). A device on the [Enterprise Admin Console's configuration](/docs/third-party/claude-desktop/admin-console-migration#which-settings-apply-on-a-device-with-a-managed-profile) ignores the key from the other sources. For those devices, set `autoModeRules` in the [admin console](/docs/third-party/claude-desktop/admin-console#what-you-can-configure).

**3. Confirm that the rules apply**

Add a `hard_deny` rule for a harmless shell command on one device, such as `"Never run the logger command"`. Quit and reopen Claude Desktop, and start a session in **Auto mode**. Ask Claude to run that command, and check that the classifier blocks it.

## Set Auto mode rules in Claude Code managed settings

You can also deploy Claude Code's [`autoMode` settings](https://code.claude.com/docs/en/auto-mode-config) in [Claude Code managed settings](https://code.claude.com/docs/en/managed-settings) on each device. Use them for a `claude` command that runs in a terminal or in a session's shell, which doesn't get `autoModeRules`. A session that gets both combines the lists.

**1. Check which sessions read the settings**

* **Tasks** read the managed settings on the device, and don't get `autoMode` entries from [server-managed settings](https://code.claude.com/docs/en/server-managed-settings).
* **Local Code sessions** read the managed settings on the device too, unless server-managed settings or [a Claude apps gateway's `code` settings](https://code.claude.com/docs/en/claude-apps-gateway-config#apply-code-settings-in-the-code-tab) [take priority](https://code.claude.com/docs/en/managed-settings#how-claude-code-combines-managed-sources). They also read `autoMode` entries from the user's own `~/.claude/settings.json`, which tasks don't read. To draft those entries, the user can run `/auto-mode-setup` in a local Code session.
* **For Code sessions on an SSH host**, see [Managed configuration on the remote host](/docs/third-party/claude-desktop/ssh-policy#managed-configuration-on-the-remote-host).

**2. Write the settings**

For example, on a device with no other Claude Code managed settings, use this file to describe an internal service:

```json managed-settings.json theme={null}
{
  "parentSettingsBehavior": "merge",
  "autoMode": {
    "environment": [
      "$defaults",
      "Key internal services: the ticket tracker at tickets.example.corp"
    ]
  }
}
```

* **Keep `parentSettingsBehavior`.** Without it, Claude Code ignores the [managed policy](/docs/third-party/claude-desktop/code-keys#applied-as-managed-policy) values that Claude Desktop supplies to tasks and Code sessions, except [in a Code session that gets `code` settings from a Claude apps gateway](/docs/third-party/claude-desktop/code#interaction-with-claude-code%E2%80%99s-own-managed-settings).
* **If the device already has a Claude Code managed-settings file, profile, or `HKLM` registry policy, add the `autoMode` block to it.** By default, Claude Code [reads most keys from one managed source](https://code.claude.com/docs/en/managed-settings#how-claude-code-combines-managed-sources), so a second source is either ignored or hides the first.
* **Leaving `"$defaults"` out removes the built-in rules from some lists only.** In tasks and local Code sessions, Claude Code combines your lists with the `environment`, `allow`, and `soft_deny` lists that Claude Desktop sends, which start with `"$defaults"`.
  * **`allow` or `environment`**: if your list has entries but leaves out `"$defaults"`, Claude Desktop's list doesn't restore the built-in entries for that list. Claude Desktop's own entries in that list still apply. Before Claude Desktop 6.6395.0, Claude Desktop's list restored the built-in `environment` entries.
  * **`soft_deny`**: a list without `"$defaults"` keeps the built-in `soft_deny` rules, because Claude Desktop's list restores them
  * **`hard_deny`**: a list without `"$defaults"` can replace the built-in `hard_deny` rules

**3. Deploy the settings**

Follow [Add a key to Claude Code managed settings](/docs/third-party/claude-desktop/code-managed-settings) on each device.

* **In a macOS configuration profile for Claude Code**: use the same keys as in `managed-settings.json`, with nested settings as dictionaries and lists as arrays
* **In a Windows registry policy**: put the file's JSON in the `Settings` value under `HKLM\SOFTWARE\Policies\ClaudeCode`

**4. Check the entries**

On a device that has the Claude Code CLI, run `claude auto-mode config` in a terminal to check that the CLI reads your entries. It lists your entries among the built-in rules, and any from the user's `~/.claude/settings.json`. It doesn't list the entries that Claude Desktop adds to tasks and local Code sessions.

## Choose the Auto mode classifier model

In **Auto mode**, sessions [ask your model provider for a review first](https://code.claude.com/docs/en/permission-modes#server-side-classifier-review), except on a gateway where [server-side Auto mode checks](/docs/third-party/claude-desktop/gateway-auto-mode) are off. When the provider doesn't review the session, Claude Code's built-in safety check does.

The built-in safety check uses Claude Sonnet 5 by default, and [some sessions use a different model](https://code.claude.com/docs/en/permission-modes#default-classifier-model). The check sends Claude Code's ID for Sonnet 5, such as `claude-sonnet-5` on a gateway or `us.anthropic.claude-sonnet-5` with your region's prefix on Amazon Bedrock.

If you set [`inferenceModels`](/docs/third-party/claude-desktop/configuration#inferencemodels) without that exact ID, or if the check's first request in a session fails, the check can use the session's own model. To keep the check on one model, choose a model that your provider serves, such as Claude Sonnet 5. The model you choose doesn't affect your provider's reviews.

> [!NOTE]
>
> The built-in safety check [ends for all organizations](/docs/third-party/claude-desktop/gateway-auto-mode#keep-auto-mode-working-after-the-built-in-safety-check-ends). Choosing a model doesn't bring the check back once it has [ended](/docs/third-party/claude-desktop/gateway-auto-mode#what-users-see-after-the-built-in-safety-check-ends).
>
> After the check ends for all organizations, `autoModeClassifierModel` has no effect in Claude Desktop 19.9903.1 or later. Claude Desktop then asks the provider for the review even where server-side Auto mode checks are off. Remove `autoModeClassifierModel` once the built-in safety check has ended and you have updated every device.

**1. Pick the model ID**

This example sets Claude Sonnet 4.6. Replace the IDs with your provider's:

```json theme={null}
{
  "inferenceModels": ["claude-sonnet-5", "claude-sonnet-4-6"],
  "autoModeClassifierModel": "claude-sonnet-4-6"
}
```

* **Use [your provider's ID](/docs/third-party/claude-desktop/models#model-list-and-default-model) for an Anthropic model that it serves.** Claude Desktop ignores a value that it can tell is something else, such as the Claude API's ID on Amazon Bedrock. If the provider refuses the ID, every action that the built-in safety check reviews is [blocked](https://code.claude.com/docs/en/errors#auto-mode-cannot-determine-the-safety-of-an-action).
* **If you set [`inferenceModels`](/docs/third-party/claude-desktop/configuration#inferencemodels), also list the ID there and in any [permission policy](/docs/third-party/claude-desktop/admin-console#per-group-permission-policies) that sets the model list.** A model that isn't listed doesn't take effect.
* **Don't use Claude Opus 5, Sonnet 5.5, or Opus 5.5.** Claude Code [ignores an ID that names one of these models](https://code.claude.com/docs/en/permission-modes#classifier-model-not-reviewing) and chooses the model as if you hadn't set this key.
* **A weaker model may allow actions that the default would block**

**2. Set the classifier model**

To choose the model for tasks and Code sessions, set [`autoModeClassifierModel`](/docs/third-party/claude-desktop/configuration#automodeclassifiermodel) where your devices [get their configuration](/docs/third-party/claude-desktop/configuration-format#which-configuration-source-applies-on-a-device):

* **MDM profile or bootstrap server**: add the key to the profile or to the server's response
* **[In-app configuration window](/docs/third-party/claude-desktop/in-app-configuration)**: enter the model's ID in the **Auto mode classifier model** field under **Capabilities**
* **[Enterprise Admin Console](/docs/third-party/claude-desktop/admin-console#what-you-can-configure)**: open **Organization settings**, go to the **Capabilities** page under **Desktop 3P**, enter the model's ID in the **Auto mode classifier model** field, and click **Save changes**. A device on the [console's configuration](/docs/third-party/claude-desktop/admin-console-migration#which-settings-apply-on-a-device-with-a-managed-profile) ignores the key from the other sources.

**3. Check for a model set in Claude Code**

Check where your devices also set [`CLAUDE_CODE_AUTO_MODE_MODEL`](https://code.claude.com/docs/en/permission-modes#choose-the-classifier-model), Claude Code's environment variable for this model:

* **In [Claude Code managed settings](https://code.claude.com/docs/en/managed-settings) on the device**: tasks and local Code sessions use the value in place of `autoModeClassifierModel`. Use the same ID in both. Otherwise, a device switches to the managed value without warning when it updates to Claude Desktop 5.11492.5 or later. Earlier versions ignore the value. To deploy these settings, see [Set Auto mode rules in Claude Code managed settings](#set-auto-mode-rules-in-claude-code-managed-settings).
* **In a user's `~/.claude/settings.json`**: tasks and Code sessions ignore the value
* **In a user's shell profile, the device's environment variables, or [the variables that a user saves in Code](https://code.claude.com/docs/en/desktop#environment-variables-in-local-sessions)**: tasks and Code sessions ignore the value. Before Claude Desktop 5.11492.0, Code sessions could use it.

**4. Confirm the model on one device**

1. Quit and reopen Claude Desktop
2. Start a session in **Auto mode** on a model other than the one you set
3. Have Claude call a connector tool. If Code shows a card with **Stop** and **Continue**, select **Continue**.
4. Check your provider's or gateway's logs for requests to the model you set

If these requests don't appear, open `cli-diagnostics-log.txt` in the [diagnostic report](/docs/third-party/claude-desktop/installation#verifying-the-deployment). A [`verdict` line](/docs/third-party/claude-desktop/gateway-auto-mode#auto-mode-check-results-in-the-diagnostic-report) from your test means that your provider reviewed the action, which is expected. Without one, see [When your model doesn't review](https://code.claude.com/docs/en/permission-modes#classifier-model-not-reviewing).

## Run vetted connector tools without classifier review

In [**Auto mode**](/docs/third-party/claude-desktop/configuration#automodeenabled) in the Claude tab, the safety classifier reviews Claude's calls to a connector tool whose [`toolPolicy`](/docs/third-party/claude-desktop/configuration#tool-permissions-for-managed-mcp-servers) in `managedMcpServers` is `"allow"`, and can block them. To run a tool without that review, add a `permissions.allow` rule for it to your Claude Code managed settings, beside any `autoMode` block:

```json managed-settings.json theme={null}
{
  "parentSettingsBehavior": "merge",
  "permissions": {
    "allow": ["mcp__tickets__create_ticket"]
  }
}
```

Write the rule as [`mcp__<server>__<tool>`](https://code.claude.com/docs/en/permissions#mcp), from the `name` of the server's `managedMcpServers` entry and the tool's name. In both names, replace each character that isn't an ASCII letter or digit, `_`, or `-` with `_`. For example, a server named `Ticket Tracker` becomes `Ticket_Tracker`. The rule doesn't cover the server's other tools.

> [!WARNING]
>
> Claude runs a connector tool named in `permissions.allow` with no classifier review, whatever the call's arguments and even if the server marks the tool as destructive. A `permissions.ask` or `permissions.deny` rule for the same tool still applies. Keep `parentSettingsBehavior` set to `"merge"` in that file, so that a `toolPolicy` of `"ask"` for the tool goes on asking.
>
> In a Code session, an allow rule for a [Claude in Chrome](/docs/third-party/claude-desktop/browser#claude-in-chrome) tool doesn't end the review: the safety classifier still reviews calls such as a navigation, typing, or running a script, and where the classifier can't run, Claude Code asks the user. Claude Desktop 20.24353.0 or later runs Claude in Chrome calls without a review when the session is in bypass permissions mode. Earlier versions do so only after the built-in safety check ends.
>
> List only tools that you would let run unattended, and leave destructive ones out. The rule matches by name. If a user's own MCP server has the same server name, the rule also covers a tool of the same name on it.