# Deploy Claude Desktop on 3P with Amazon Bedrock
Source: https://claude.com/docs/third-party/claude-desktop/bedrock

Set up AWS, choose an authentication path for your organization, and configure Claude Desktop on 3P to use Claude models on Amazon Bedrock

This page is for IT administrators who deploy Claude Desktop on 3P with Amazon Bedrock. If you only need the list of configuration keys, skip to [Configuration keys](#configuration-keys).

## Choose an authentication approach

Amazon Bedrock supports several ways to authenticate, and the right one depends on whether your end users already work with AWS and whether you need per-user identity in CloudTrail.

| Scenario | Use | Per-device prerequisite | Per-user CloudTrail identity | Notes |
| - | - | - | - | - |
| Proof of concept, single team | [Bearer token](#bearer-token) (`inferenceBedrockBearerToken`) | None | No (shared key) | A long-lived secret distributed in the managed profile. Simplest to start; not recommended for broad rollout. |
| Broad rollout to users without AWS tooling | [In-app AWS sign-in](#in-app-aws-sign-in) (`inferenceBedrockSso*`) | None | Yes | Users sign in through IAM Identity Center inside the app. No AWS CLI required. |
| Developers who already use the AWS CLI | [Named profile](#named-profile) (`inferenceBedrockProfile`) | AWS CLI v2 and a pushed `~/.aws/config` | Yes | IT can distribute the AWS config file directly; the app runs `aws sso login` for the user when the session expires. |
| You run an authenticating proxy in front of Amazon Bedrock | [Identity provider sign-in](#sign-in-with-your-identity-provider) (`inferenceIdpOidc`) | None | At your proxy | Users sign in with your identity provider; the proxy calls Amazon Bedrock with its own AWS credentials. |
| You already operate an LLM gateway (Anthropic Messages API) | [Gateway provider](/docs/third-party/claude-desktop/gateway) instead of Amazon Bedrock | None | At your gateway | The gateway holds the AWS credentials; the app authenticates only to the gateway. |

Where a long-lived key in the managed profile isn't acceptable, you can also set [`inferenceCredentialHelper`](/docs/third-party/claude-desktop/configuration#inferencecredentialhelper) to an executable that prints an Amazon Bedrock bearer token to stdout at runtime.

When more than one credential is configured, the app uses the first one present in this order: identity provider sign-in, in-app AWS sign-in, named profile, credential helper, bearer token. To remove ambiguity, set `inferenceCredentialKind` explicitly (see the [Configuration reference](/docs/third-party/claude-desktop/configuration#inferencecredentialkind)).

## Set up AWS

Perform these steps once, whichever authentication approach you chose. You need an AWS role that can use Amazon Bedrock, can manage IAM Identity Center, and has the AWS Marketplace permissions listed in [AWS's model access documentation](https://docs.aws.amazon.com/bedrock/latest/userguide/model-access.html#model-access-permissions).

**1. Enable Claude models in Amazon Bedrock**

Use [AWS's list of models by region](https://docs.aws.amazon.com/bedrock/latest/userguide/models-region-compatibility.html#model-regions-anthropic) to confirm that AWS offers the Claude models you intend to deploy in the region you plan to set as [`inferenceBedrockRegion`](/docs/third-party/claude-desktop/configuration#inferencebedrockregion). Then enable those models in the AWS account that hosts Amazon Bedrock:

* **Commercial AWS account**: in the [Amazon Bedrock console](https://console.aws.amazon.com/bedrock/) for that region, go to the **Model catalog**, select a Claude model, and submit the use case details if AWS asks for them. Then send one request to each model, for example from the console's playground. With that first request, you accept the model's end user license agreement, and AWS enables the model for everyone in the account. Your users don't need the AWS Marketplace permissions.
* **AWS GovCloud (US) account**: enable the models in the linked commercial AWS account first, then in the GovCloud account, as described in [Access Amazon Bedrock foundation models in AWS GovCloud (US)](https://docs.aws.amazon.com/bedrock/latest/userguide/model-access.html#model-access-govcloud) in the AWS documentation.

**2. Create an IAM Identity Center permission set**

Skip this step if you chose the bearer-token or identity provider sign-in approach. The named-profile and in-app AWS sign-in approaches both use IAM Identity Center to issue per-user AWS credentials.

In the [IAM Identity Center console](https://console.aws.amazon.com/singlesignon/), create a permission set with an inline policy that allows Amazon Bedrock inference. The minimal policy is:

```json theme={null}
{
  "Version": "2012-10-17",
  "Statement": [{
    "Effect": "Allow",
    "Action": [
      "bedrock:InvokeModel",
      "bedrock:InvokeModelWithResponseStream"
    ],
    "Resource": "*"
  }]
}
```

Set the permission set's **Session duration** to between 8 and 12 hours. This value sets how long each set of temporary AWS credentials lasts before the app requests a new set from IAM Identity Center. It does not control how often users sign in. Sign-in frequency follows the access portal session duration, described under [What users experience](#what-users-experience).

**3. Federate Identity Center to your IdP (optional)**

If your organization uses Microsoft Entra ID, Okta, or another SAML identity provider, you can configure it as the identity source for IAM Identity Center so users sign in with their existing corporate credentials. The per-device steps on this page are unchanged. See [Connect to an external identity provider](https://docs.aws.amazon.com/singlesignon/latest/userguide/manage-your-identity-source-idp.html) in the AWS documentation.

**4. Assign users to the permission set**

In IAM Identity Center, assign the permission set to the AWS account that hosts Amazon Bedrock, and add the users or groups who should have access.

**5. Record the values you need for device configuration**

From the IAM Identity Center **Settings** page, note:

* **AWS access portal URL**: of the form `https://d-xxxxxxxxxx.awsapps.com/start` (or your custom subdomain)
* **Identity Center region**: the region where Identity Center is enabled, which may differ from your Amazon Bedrock region
* **AWS account ID**: the 12-digit ID of the AWS account that you assigned the permission set to
* **Permission set name**: the name you gave the permission set above

## Prepare devices

### Bearer token

No per-device preparation is required. In the [Amazon Bedrock console](https://console.aws.amazon.com/bedrock/home#/api-keys), generate an API key. The key's underlying IAM principal must be allowed the `bedrock:CallWithBearerToken` action; without it, requests return an authorization error even though the key was created. You will place the key in the managed configuration; see [Configure the app](#configure-the-app).

### In-app AWS sign-in

No per-device preparation is required. The sign-in experience uses **your organization's AWS IAM Identity Center instance**; the app registers an OIDC client dynamically with your Identity Center at runtime, so you do not create or distribute a client ID. Distribute the four `inferenceBedrockSso*` keys in the managed configuration (see [Configure the app](#configure-the-app)).

For token storage and the limits of this approach, see [How in-app AWS sign-in works](#how-in-app-aws-sign-in-works).

#### Allow network egress

The sign-in flow and token refresh reach the IAM Identity Center endpoints for the region you set as `inferenceBedrockSsoRegion`:

* `oidc.<sso-region>.amazonaws.com`
* `portal.sso.<sso-region>.amazonaws.com`

These hosts are included automatically in the **Egress** section of the in-app configuration window when the SSO keys are set, so if you built your firewall allowlist from that output, no additional changes are needed. The browser step also reaches your AWS access portal (`*.awsapps.com`) and, if federated, your external identity provider.

### Named profile

To use a named profile:

1. Install AWS CLI v2 on each device.
2. Define the named profile in each device's AWS config file, `~/.aws/config` (macOS and Linux) or `%USERPROFILE%\.aws\config` (Windows). You can distribute that file through your device-management tooling, so that users don't need to run `aws configure sso`.
3. Set `inferenceBedrockProfile` to the profile's name in the [managed configuration](#configure-the-app).

A profile that uses IAM Identity Center looks like:

```ini theme={null}
[profile claude-desktop]
sso_session = corp
sso_account_id = 123456789012
sso_role_name = ClaudeDesktopAccess
region = us-west-2

[sso-session corp]
sso_start_url = https://d-xxxxxxxxxx.awsapps.com/start
sso_region = us-east-1
sso_registration_scopes = sso:account:access
```

When the cached IAM Identity Center token is missing or expired, the app prompts the user to sign in and runs `aws sso login --profile claude-desktop` itself, which opens the browser for IAM Identity Center sign-in and caches a token under `~/.aws/sso/cache/`. Users can also run the command in a terminal; the app and the CLI share the same token cache. When the token can be refreshed silently, the app does so without prompting.

In [SSH remote sessions](/docs/third-party/claude-desktop/ssh-bedrock#amazon-bedrock-with-a-named-profile), Claude Code signs in on the host, not on the device. Each host needs a profile of the same name. If that profile needs a sign-in, users sign in to the profile on the host.

#### Locations of the AWS CLI and its configuration files

To run `aws sso login`, the app locates the AWS CLI by searching the launch environment's `PATH`, the user's login-shell `PATH`, and standard install locations such as `/usr/local/bin` and `/opt/homebrew/bin` on macOS. If your fleet installs the AWS CLI somewhere else, or you want every device to use one specific binary, set `inferenceBedrockAwsCliPath` to the absolute path of the executable.

If your AWS configuration files are not at the default location, set `inferenceBedrockAwsDir` to the directory that contains them.

### Sign in with your identity provider

Use this approach when a proxy in front of Amazon Bedrock validates tokens from your OpenID Connect identity provider, such as Microsoft Entra ID or Okta. Each user signs in with the identity provider, and Claude Desktop sends the user's token as `Authorization: Bearer` on every inference request to the proxy at `inferenceBedrockBaseUrl`. The proxy calls Amazon Bedrock with its own AWS credentials. Claude Code sessions started from the app use the same token (`AWS_BEARER_TOKEN_BEDROCK`) and proxy URL. Requires Claude Desktop 2.7032.0 or later.

Set `inferenceCredentialKind` to `external-idp` (in the in-app configuration window, set **Credential kind** to **Identity provider sign-in (OIDC)**). Example `.mobileconfig` payload (Okta):

```xml theme={null}
<key>inferenceProvider</key>
<string>bedrock</string>
<key>inferenceBedrockRegion</key>
<string>us-west-2</string>
<key>inferenceBedrockBaseUrl</key>
<string>https://bedrock-proxy.example.corp</string>
<key>inferenceCredentialKind</key>
<string>external-idp</string>
<key>inferenceIdpOidc</key>
<string>{"issuer":"https://YOUR_ORG.okta.com","clientId":"YOUR_CLIENT_ID","redirectPort":53180}</string>
<key>inferenceModels</key>
<string>["us.anthropic.claude-sonnet-5"]</string>
```

[`inferenceIdpOidc`](/docs/third-party/claude-desktop/configuration#inferenceidpoidc) takes the same fields as the gateway provider's [`inferenceGatewayOidc`](/docs/third-party/claude-desktop/gateway#inferencegatewayoidc), and you register the identity-provider application the same way; see [Set up single sign-on](/docs/third-party/claude-desktop/gateway-sso#set-up-single-sign-on). To sign in through the [OS identity broker](/docs/third-party/claude-desktop/entra-broker) instead of the browser (Microsoft Entra ID only), set `inferenceIdpAuthFlow` to `broker`.

If you manage this configuration from the Enterprise Admin Console, developers sign in to your organization from Claude Code in the terminal, and the sign-in flow isn't `broker`, add a second redirect URI before they use Claude Code 2.1.336 or later. See [Register the redirect URI for the terminal](/docs/third-party/claude-desktop/admin-console-claude-code#register-the-redirect-uri-for-the-terminal). If the sign-in flow is `broker`, Claude Code in the terminal can't use the proxy until you [allow browser sign-in](/docs/third-party/claude-desktop/entra-broker#allow-browser-sign-in-where-your-gateway-uses-the-entra-broker). The steps to allow browser sign-in include how to add the redirect URI.

Notes:

* `inferenceBedrockBaseUrl` (your proxy) is required: Amazon Bedrock endpoints, including VPC endpoints, reject identity-provider tokens. Without a proxy, use [in-app AWS sign-in](#in-app-aws-sign-in).
* The app doesn't discover models with this approach, so list the model IDs in `inferenceModels`.
* The proxy receives the OIDC ID token by default and must check that its `aud` is your `clientId`; for a proxy that validates OAuth access tokens, set `bearerTokenType` and `scopes` in [`inferenceIdpOidc`](/docs/third-party/claude-desktop/configuration#inferenceidpoidc).

## Configure the app

1. On an evaluation device, open the [in-app configuration window](/docs/third-party/claude-desktop/in-app-configuration#open-the-configuration-window) (**Developer > Configure Third-Party Inference…**).

2. In the **Connection** section, set **Inference provider** to **Bedrock**.

3. In the **Bedrock credentials** card, fill in the [connection fields](#connection-fields).

4. Under **Models**, add a **Model list** entry using the Amazon Bedrock inference-profile ID, for example `us.anthropic.claude-sonnet-5`. With a bearer token or credential helper, [the list is optional](#list-your-amazon-bedrock-models).

   In an AWS GovCloud (US) region (`us-gov-*`), use inference-profile IDs that start with `us-gov.` in place of `us.`. To allow the app through your firewall in these regions, see the FIPS endpoints on the **Amazon Bedrock** tab under [Inference provider hosts](/docs/third-party/claude-desktop/firewall#inference-provider-hosts).

5. Click **Export** to produce a `.mobileconfig` (macOS) or `.reg` (Windows) file, and [deploy the file with MDM](/docs/third-party/claude-desktop/mdm).

### Connection fields

Enter the values for the authentication approach that you chose:

| Field | Bearer token | In-app AWS sign-in | Named profile |
| - | - | - | - |
| Credential kind | **Static API key** | **Interactive sign-in** | **Cloud vendor profile** |
| AWS region | for example, `us-west-2` | for example, `us-west-2` | for example, `us-west-2` |
| AWS bearer token | your Amazon Bedrock API key | *field hidden* | *field hidden* |
| Bedrock base URL | *optional* | *optional* | *optional* |
| AWS profile name | *field hidden* | *field hidden* | `claude-desktop` |
| AWS config directory | *field hidden* | *field hidden* | *only if not `~/.aws`* |
| AWS CLI path | *field hidden* | *field hidden* | *optional* |
| AWS SSO start URL | *field hidden* | `https://d-xxxxxxxxxx.awsapps.com/start` | *field hidden* |
| AWS SSO region | *field hidden* | for example, `us-east-1` | *field hidden* |
| AWS SSO account ID | *field hidden* | `123456789012` | *field hidden* |
| AWS SSO role name | *field hidden* | `BedrockInference` | *field hidden* |
| Bedrock service tier | *optional* | *optional* | *optional* |

For the other authentication approaches, select a different **Credential kind**:

* **[Identity provider sign-in](#sign-in-with-your-identity-provider)**: select **Identity provider sign-in (OIDC)**
* **[Credential helper](/docs/third-party/claude-desktop/configuration#inferencecredentialhelper)**: select **Helper script**

### Configuration keys

Set `inferenceProvider` to `bedrock`, supply a region, and provide exactly one credential source.

[Entry labels](/docs/third-party/claude-desktop/configuration#entry-labels) says what each label means.

#### `inferenceBedrockRegion`

stringSince 1.2581.0

**AWS region.** AWS region for the Bedrock runtime endpoint.

***

#### `inferenceBedrockBaseUrl`

string

Consent required (A value that a bootstrap server delivers applies only after the user approves it, unless machine-scoped device management set that server's address. The trustBootstrapDelivery key overrides that default. A value set in an MDM profile, the local configuration file or the Enterprise Admin Console needs no approval.)

Origin-pinned (A URL that a bootstrap server delivers must share the origin of bootstrapUrl, or Claude Desktop drops it. The limit is lifted when bootstrapOidc is set, and it does not apply to a value set in an MDM profile, the local configuration file or the Enterprise Admin Console.)

Since 1.2581.0

**Bedrock base URL.** For VPC endpoints or gateway proxies. Enter https\:// and the host, plus any path it needs. Amazon’s Bedrock Mantle hosts need /anthropic.

***

#### `inferenceBedrockServiceTier`

enumSince 1.5186.0

**Bedrock service tier.** Sent as the X-Amzn-Bedrock-Service-Tier header. Leave unset for on-demand.

One of: `flex`, `priority`

***

#### `inferenceBedrockBearerToken`

stringSince 1.2581.0

**AWS bearer token.** Static bearer token for inference. For providers that support profile or helper-script credentials, prefer those.

***

#### `inferenceBedrockSsoStartUrl`

string

Consent required (A value that a bootstrap server delivers applies only after the user approves it, unless machine-scoped device management set that server's address. The trustBootstrapDelivery key overrides that default. A value set in an MDM profile, the local configuration file or the Enterprise Admin Console needs no approval.)

Since 1.6259.0

**AWS SSO start URL.** Enables in-app AWS sign-in (no AWS CLI needed). Set with the three SSO fields below.

***

#### `inferenceBedrockSsoRegion`

string

Consent required (A value that a bootstrap server delivers applies only after the user approves it, unless machine-scoped device management set that server's address. The trustBootstrapDelivery key overrides that default. A value set in an MDM profile, the local configuration file or the Enterprise Admin Console needs no approval.)

Since 1.6259.0

**AWS SSO region.** IAM Identity Center home region.

***

#### `inferenceBedrockSsoAccountId`

string

Consent required (A value that a bootstrap server delivers applies only after the user approves it, unless machine-scoped device management set that server's address. The trustBootstrapDelivery key overrides that default. A value set in an MDM profile, the local configuration file or the Enterprise Admin Console needs no approval.)

Since 1.6259.0

**AWS SSO account ID.** 12-digit AWS account ID assigned to users in IAM Identity Center.

***

#### `inferenceBedrockSsoRoleName`

string

Consent required (A value that a bootstrap server delivers applies only after the user approves it, unless machine-scoped device management set that server's address. The trustBootstrapDelivery key overrides that default. A value set in an MDM profile, the local configuration file or the Enterprise Admin Console needs no approval.)

Since 1.6259.0

**AWS SSO role name.** IAM Identity Center permission set that lets users run Claude in the account above.

> [accordion] More detail
>
> The permission set needs:
>
> * **Bedrock:** `bedrock:InvokeModel*`
> * **Claude Platform on AWS:** `aws-external-anthropic:CreateInference`, `sts:GetWebIdentityToken` and `sts:TagGetWebIdentityToken`
>
> Code sessions over SSH to a Linux or macOS host sign in with an AWS profile of the host's that uses this account and role. Each user sets one up there with `aws configure sso --use-device-code`, which needs no browser on the host.

***

#### `inferenceBedrockProfile`

string

Consent required (A value that a bootstrap server delivers applies only after the user approves it, unless machine-scoped device management set that server's address. The trustBootstrapDelivery key overrides that default. A value set in an MDM profile, the local configuration file or the Enterprise Admin Console needs no approval.)

Since 1.2581.0

**AWS profile name.** AWS named profile to use for inference credentials.

> [accordion] More detail
>
> Code sessions over SSH to a Linux or macOS host sign in with that host's profile of this name.
>
> * **Set up:** each user needs the profile on each host.
> * **Permissions:** give it inference access only. Claude's `aws` commands there use it too.
> * **Launcher:** with `claudeCodeProcessWrapperEnabled` on, a host's launcher leads.
> * **Unset, or files outside the home:** see `inferenceBedrockAwsDir`.

***

#### `inferenceBedrockAwsDir`

string

Consent required (A value that a bootstrap server delivers applies only after the user approves it, unless machine-scoped device management set that server's address. The trustBootstrapDelivery key overrides that default. A value set in an MDM profile, the local configuration file or the Enterprise Admin Console needs no approval.)

Since 1.2581.0

**AWS config directory.** Folder with AWS config/credentials. Defaults to \~/.aws when no bearer token is set.

> [accordion] More detail
>
> Code sessions over SSH read the AWS files from the same folder under the user's home folder on the host. If it is not inside the home folder on this computer, they need a launcher. With `inferenceBedrockProfile` unset, the `default` profile is used, but never from `~/.aws`: there a launcher is needed too. Use regular files, not links, in a folder of their own. Keep a `credential_process` program where the user cannot write.

***

#### `inferenceBedrockAwsCliPath`

string

Consent required (A value that a bootstrap server delivers applies only after the user approves it, unless machine-scoped device management set that server's address. The trustBootstrapDelivery key overrides that default. A value set in an MDM profile, the local configuration file or the Enterprise Admin Console needs no approval.)

Since 1.13576.0

**AWS CLI path.** Absolute path to the aws executable. Leave unset to find it on PATH.

***

#### List your Amazon Bedrock models

Set `inferenceModels` to a list of Amazon Bedrock inference-profile IDs, for example `us.anthropic.claude-sonnet-5`. With a bearer token or credential helper, Claude Desktop auto-discovers available Claude models from your account if `inferenceModels` is unset. With the other credential types, the list is required.

Application-inference-profile ARNs and provisioned-throughput ARNs are also accepted; pair them with a [`labelOverride`](/docs/third-party/claude-desktop/configuration#inferencemodels) so the picker shows a readable name instead of the raw ARN. Also set [`behavesAs`](/docs/third-party/claude-desktop/models#map-an-unrecognized-model-id-to-a-claude-model) to the Claude model behind the ARN, so that `maxEffort` and `defaultModelEffort` apply to the model. Sessions on the ARN then also assume that model's context window. See the [Configuration reference](/docs/third-party/claude-desktop/configuration#inferencemodels).

Without a list, the model picker can offer every Claude inference profile that your account lists, including `global.` profiles, and a new session can start on a `global.` profile. AWS can process a request to a `global.` profile in [any commercial AWS Region](https://docs.aws.amazon.com/bedrock/latest/userguide/inference-profiles-support.html). A sub-agent that asks for a model by a tier alias, such as `opus`, can also change prefix: when your account lists no profile with the session's prefix for that model, the sub-agent uses another profile for the model.

To limit the models that sessions and sub-agents run on to one prefix, such as `eu.`, set `inferenceModels` to IDs with that prefix only. A sub-agent then uses a listed ID or the session's own model.

### Keep Auto mode working after the built-in safety check ends

In [**Auto mode**](/docs/third-party/claude-desktop/configuration#automodeenabled), a safety check reviews Claude's actions and blocks the ones it judges risky. Sessions ask your model provider for the review. Each request that asks for the review describes the session to the provider, with details such as folder paths and a user name.

Claude Code, which runs Claude Desktop's sessions, has a built-in safety check that reviews actions when your provider doesn't. The built-in safety check ends on February 16, 2027, at 10 AM Pacific Time (18:00 UTC), for all organizations. In announcements about this change, "client-side checks" means the built-in safety check, and "server-side checks" means the provider's review.

After the built-in safety check ends, sessions that get the provider's review work as before. An action that needs a review and doesn't get one [waits for a user's approval or doesn't run](/docs/third-party/claude-desktop/gateway-auto-mode#what-users-see-after-the-built-in-safety-check-ends). To keep Auto mode working, do the following before the check ends:

1. **Confirm that your provider reviews actions.** For each model that your users can select, follow [Test Auto mode checks on one device](/docs/third-party/claude-desktop/gateway-auto-mode#test-auto-mode-checks-on-one-device), starting at the step **Start a Code session in Auto mode**. Skip any instruction about the **Server-side Auto mode checks** setting, which has no effect with this provider. The test passes when the diagnostic report shows a `verdict` line and doesn't show a `no_verdict` line.

   Where the [results table](/docs/third-party/claude-desktop/gateway-auto-mode#auto-mode-check-results-in-the-diagnostic-report) tells you to check a gateway, check the proxy that you set with a base URL key, if you use one.

2. **Update Claude Desktop to 19.9903.1 or later on every device.** After the check ends, turns in Auto mode can fail on earlier versions. If you install Claude Code on SSH hosts yourself, [update those hosts first](/docs/third-party/claude-desktop/ssh-remote-sessions#install-new-versions-before-devices-update).

If, by the time the built-in safety check ends, your provider doesn't review actions for a model that your users need, turn off **Allow Auto mode** ([`autoModeEnabled`](/docs/third-party/claude-desktop/configuration#automodeenabled)). This removes Auto mode from the Claude tab and the Code tab once each user [quits and reopens Claude Desktop](/docs/third-party/claude-desktop/configuration-format#when-a-configuration-change-on-a-device-takes-effect).

After the built-in safety check ends, sessions ask your provider for the review even if the `CLAUDE_CODE_AUTO_MODE_SERVER` variable is `0`. If you rely on that variable to stop Code sessions from sending session details to your provider, turn off **Allow Auto mode** before the check ends.

### Review of shell commands in Manual mode

In Claude Desktop 19.39161.1 or later, a session in the Claude tab in **Manual** mode asks your inference provider to review Claude's shell commands and the sub-agents that Claude starts, even where [`autoModeEnabled`](/docs/third-party/claude-desktop/configuration#automodeenabled) is `false`. That includes a scheduled task's runs, and a chat where [advanced file analysis](/docs/third-party/claude-desktop/chat#advanced-file-analysis) is on. No Claude Desktop setting turns this review off.

* **What the provider receives**: each request of such a session describes the session, with details such as folder paths and a user name.
* **If the review flags a command**: the command doesn't run, and Claude doesn't ask the user.
* **If a command gets no verdict**: your [`builtinToolPolicy`](/docs/third-party/claude-desktop/configuration#builtintoolpolicy) decides. By default, the command runs, but Claude can refuse it if the request's content prevented the review, for example because the request was too long. With `Bash` set to `"ask"`, Claude asks the user first.
* **If you send requests through your own proxy**: have the proxy pass each request through unchanged. If the proxy refuses requests that ask for the review, turns in the Claude tab can fail.

On an earlier model, Claude's main conversation doesn't ask for the review and sends no session details for it, so your `builtinToolPolicy` decides on every command. The earlier models are the Claude 3 models (including 3.5 and 3.7), Claude Opus 4 and 4.1, and Claude Sonnet 4 and 4.5.

## What users experience

| Approach | First launch | Re-authentication |
| - | - | - |
| Bearer token | The app shows a welcome screen, and the user clicks its button to continue. | Never, until you rotate the key in the managed profile. |
| In-app AWS sign-in | The app shows a **Sign in with AWS** page; the user approves in the browser, and the app closes the sign-in page. | When the IAM Identity Center access portal session expires (defaults to 8 hours; configurable up to 90 days). The app prompts in-app; no terminal needed. |
| Named profile | The same welcome screen if the AWS SSO cache is fresh; otherwise the app prompts in-app and runs `aws sso login` for the user, which opens the browser. | When the IAM Identity Center session expires, the app prompts in-app and re-runs `aws sso login`. |
| Identity provider sign-in | The app shows a sign-in page; the user signs in at your identity provider. | When the token expires, the app renews it silently; it prompts again if the renewal fails. See [Refresh tokens and session lifetime](/docs/third-party/claude-desktop/gateway-sso#refresh-tokens-and-session-lifetime). |

For in-app AWS sign-in, the browser flow runs on the host (outside the sandbox), so it uses the user's existing identity-provider session and any security keys or passkeys configured on the device. The **AWS access portal session duration** setting (IAM Identity Center → **Settings** → **Authentication**) controls how long users stay signed in across app restarts. To force a user to sign in again sooner, delete their active session from the IAM Identity Center console.

With a named profile and `inferenceBedrockAwsCliPath` unset, if the app can't find the AWS CLI, it can't run `aws sso login` for the user. It tells the user to install the AWS CLI and sign in again.

## How in-app AWS sign-in works

When all four `inferenceBedrockSso*` keys are set, the app shows a **Sign in with AWS** page at first launch. Clicking the button starts an OAuth device-authorization flow with your IAM Identity Center's OIDC endpoint and opens the AWS access portal in the system browser. The app displays a short verification code so the user can confirm that the browser prompt matches the app that requested it. Identity Center redirects the user to whichever identity provider you have configured (Entra ID, Okta, Google Workspace, or the Identity Center built-in directory).

* **After sign-in**: the app stores the IAM Identity Center access token and refresh token encrypted with the operating system's secure storage (Keychain on macOS, DPAPI on Windows) and dismisses the sign-in page.
* **At the start of each task or Code session**: the app exchanges the stored token with IAM Identity Center for short-lived AWS credentials scoped to the configured account and permission set, and writes them to the session's AWS credentials files, described under [Transient credential files](/docs/third-party/claude-desktop/data-storage#transient-credential-files). The session reads them through `AWS_SHARED_CREDENTIALS_FILE` and `AWS_PROFILE`, so the secret values are never passed as environment variables.
* **If the stored token expires or is revoked**: the app shows a **Sign in again** prompt; clicking it reopens the AWS access portal in the browser. If you deploy a different `inferenceBedrockSsoStartUrl`, the app finds no stored token for the new URL and shows the sign-in page on next launch.

### Notes and limitations

* **All four keys required.** A partial set does not enable in-app sign-in. If `inferenceCredentialKind` is set to `interactive`, the app treats the configuration as invalid, logs an error that names the missing keys, and does not connect until they are supplied. If `inferenceCredentialKind` is not set, the app uses whichever other credential the configuration provides, or reports that no credential is configured.
* **One account and role per deployment.** Every user in a given managed configuration signs in to the same AWS account and assumes the same permission set. To give different groups different Amazon Bedrock permissions, deploy distinct configuration profiles with different `inferenceBedrockSsoRoleName` values.
* **Mid-session credential refresh.** The app checks the AWS credentials' expiry before each turn. When the credentials are close to expiring, the app silently exchanges the stored IAM Identity Center token for new AWS credentials.
* **Code sessions in WSL.** In Claude Desktop 20.10192.0 or later, in-app AWS sign-in also works in Code sessions in Windows Subsystem for Linux (WSL). Claude Code in the WSL distribution reads the credentials file from the Windows drive, so the distribution must mount that drive, as it does by default. An earlier version can refuse to start these sessions.
* **Connection probe.** The in-app **Test connection** button completes the AWS sign-in if needed, then sends a short test request to a model from your **Models** list through the app's Claude Code runtime. Add at least one model first, because this credential type cannot discover models automatically. If the app has not yet finished downloading its Claude Code runtime, the test reports that it cannot run; wait a moment and try again. Named-profile mode behaves the same way.

## Troubleshoot

To check each key's value and whether the provider settings are valid, see [Verifying the deployment](/docs/third-party/claude-desktop/installation#verifying-the-deployment). To find out why the app doesn't enter 3P mode, see [Troubleshoot installation and setup](/docs/third-party/claude-desktop/installation-troubleshooting#the-app-shows-the-claude-ai-sign-in-screen). Application log locations are listed in [User identity and local data](/docs/third-party/claude-desktop/data-storage#where-data-lives).