# Deploy with a bootstrap server
Source: https://claude.com/docs/third-party/claude-desktop/bootstrap

Host an HTTPS endpoint that returns each user's configuration, for organizations without MDM or with role-based configuration too complex for per-group profiles

A **bootstrap server** is an HTTPS endpoint you host that authenticates each user against your identity provider and returns that user's configuration as JSON. Use it when your organization doesn't have MDM, or when configuration varies too widely for per-group profiles: per-user gateway credentials, per-team model allowlists, or per-user OpenTelemetry attribution. When one configuration or a few group-scoped profiles cover your fleet, [deploying with MDM](/docs/third-party/claude-desktop/mdm) is simpler; most MDMs support role-based distribution.

> [!WARNING]
>
> Your bootstrap server is fully trusted. Its response can set inference credentials, the egress allowlist, MCP servers, and every other key in the [published schema](#response-schema). Treat compromise of this endpoint as credential compromise: restrict who can deploy it, log every response, and harden it as you would any secrets-issuing service.

## Set up a bootstrap server

1. Choose how the app [authenticates to your server](#authentication), and follow the steps for that mode.
2. Host an HTTPS endpoint that [authenticates and authorizes each caller](#server-responsibilities). You can start from the [reference Node.js handler](#mapping-groups-to-profiles).
3. Return the caller's configuration as a [JSON response](#response). Include every key that you want applied, because a key that your server can set isn't inherited from MDM.
4. Put the [bootstrap keys](#mdm-configuration-keys), which point at your server, on each device in one of these ways:
   * **With MDM:** deploy a profile that sets `bootstrapUrl` (and `bootstrapOidc` if you use a separate identity provider).
   * **Without MDM:** give each user a small JSON file containing those keys, which they load from **Developer → Configure Third-Party Inference… → Import configuration**. A user can change or remove imported keys, so this path alone doesn't keep a device on your server's configuration.
5. Open Claude Desktop on a test device, and sign in if the app asks you to. If your settings don't apply, see [Troubleshooting](#troubleshooting).

On a device whose MDM profile carries the bootstrap keys, a user who signs in to any organization that uses the [Enterprise Admin Console](/docs/third-party/claude-desktop/admin-console) can move the device to that organization's configuration. The app then stops contacting your server. To prevent that, restrict the device to Claude Desktop on 3P in the profile itself, as described under [Restrict a device to one deployment mode](/docs/third-party/claude-desktop/mdm#restrict-a-device-to-one-deployment-mode).

## How it works

When a bootstrap response is available, it **is** the effective configuration. The MDM profile supplies the trust anchor (`bootstrapUrl`, optional `bootstrapOidc` or `bootstrapHeaders`/`bootstrapHeadersHelper`, and the `bootstrapEnabled` opt-out), and Claude Desktop does not consult MDM for any key the bootstrap server is permitted to set. A bootstrap-settable key that your response **omits** is treated as unset, not inherited from MDM.

The app gets its configuration in this order:

1. Your managed configuration (MDM or imported) sets `bootstrapUrl` (and `bootstrapOidc` if you use a separate identity provider).
2. At launch, the app authenticates via one of the [modes below](#authentication) and sends `GET <bootstrapUrl>` with the resulting `Authorization: Bearer <token>` or the request headers you configured.
3. Your server validates the token, **authorizes** the caller against your directory or entitlement source, and returns a JSON object whose keys are the same managed-configuration key names documented in the [configuration reference](/docs/third-party/claude-desktop/configuration).
4. The app validates each key against the [response schema](#response-schema), drops anything it doesn't recognize, and applies the result as the effective configuration.
5. The response is cached in memory (until your `expiresAt`, or 1 hour by default). The app also re-checks in the background every [`configRecheckIntervalMinutes`](/docs/third-party/claude-desktop/configuration#configrecheckintervalminutes) (10 minutes by default, 2 to 30 allowed) with a conditional request, so an unchanged configuration costs your server a `304` (see [Caching and `expiresAt`](#caching-and-expiresat)).

If the user has not yet signed in, or the fetch fails with no cached response from this session, the app starts in a degraded state with no inference provider configured and prompts the user to sign in, unless the device can use [its own inference connection](#devices-that-set-their-own-inference-connection). To plan for outages, see [Availability](#availability).

## Server responsibilities

The response can carry inference credentials, so an unauthenticated or under-authorized endpoint leaks those credentials to anyone who can reach the URL. Host the endpoint on your private network (VPC, corporate intranet, or behind your zero-trust access proxy) rather than the public internet; reachability from managed devices is sufficient.

**Authenticate.** Verify the bearer token's signature against your identity provider's JWKS, and check `iss`, `aud`, and `exp`. Reject anything else with `401`.

**Authorize.** Verifying the token proves *who* the caller is, not that they're entitled to a configuration. Check the caller's identity claim against your directory before returning a response:

| Identity provider | Stable per-user claim | Group/role claim |
| - | - | - |
| Microsoft Entra ID | `oid` (directory object ID) | `roles` (app roles) or `groups` |
| Okta | `uid` or `sub` | `groups` (via a custom claim rule) |
| Generic OIDC | `sub` | provider-specific |

Return `403` when the token is valid but the caller is not entitled. Do not authorize on `email` or `preferred_username` alone; those claims are mutable and may be absent for guest or external-identity users.

**Key the response on the caller** when configuration needs to differ. A single default profile returned to every entitled user is valid; vary by user or group only where you need per-user credentials, model allowlists, or telemetry attribution.

### Mapping groups to profiles

The common pattern is one profile per directory group or app role. For Entra, define an app role on the registration (for example `cowork-power-user`), assign it to a group via **Enterprise applications → Users and groups**, and select the profile from the token's `roles` claim. For Okta, the equivalent is a `groups` claim on your custom authorization server; match on `payload.groups`. Moving a user between groups in your directory is picked up at the next refetch with no profile re-push to devices; the new configuration takes effect when the user's app next launches.

The following reference Node.js handler shows token validation, role-based authorization, and profile selection:

```js theme={null}
import { createRemoteJWKSet, jwtVerify } from "jose";

const TENANT = process.env.ENTRA_TENANT;
const CLIENT_ID = process.env.CLIENT_ID;
const JWKS = createRemoteJWKSet(
  new URL(`https://login.microsoftonline.com/${TENANT}/discovery/v2.0/keys`),
);

const BASE = {
  inferenceProvider: "gateway",
  inferenceGatewayBaseUrl: "https://YOUR_GATEWAY_HOST",
  inferenceGatewayAuthScheme: "bearer",
};
const PROFILES = {
  default: { ...BASE, inferenceModels: ["claude-sonnet-5"] },
  power: {
    ...BASE,
    inferenceModels: ["claude-opus-5", "claude-sonnet-5"],
    allowedEgressHosts: ["pypi.org", "registry.npmjs.org"],
  },
};
const ENTITLED_ROLES = new Set(["cowork-user", "cowork-power-user"]);

export async function handleBootstrap(req, res) {
  res.set("Cache-Control", "no-store");
  const token = (req.headers.authorization ?? "").replace(/^Bearer /, "");
  let payload;
  try {
    ({ payload } = await jwtVerify(token, JWKS, {
      issuer: `https://login.microsoftonline.com/${TENANT}/v2.0`,
      audience: CLIENT_ID,
      algorithms: ["RS256"],
    }));
  } catch {
    return res.status(401).json({ error: "invalid_token" });
  }
  const roles = payload.roles ?? [];
  if (!roles.some((r) => ENTITLED_ROLES.has(r))) {
    return res.status(403).json({ error: "not_entitled" });
  }
  const profile = roles.includes("cowork-power-user")
    ? PROFILES.power
    : PROFILES.default;
  return res
    .status(200)
    .json({ ...profile, expiresAt: Date.now() + 3600_000 });
}
```

Set `Cache-Control: no-store` on the response. Without it, a reverse proxy or CDN between the app and your endpoint may cache one user's credentials and serve them to the next user.

## Authentication

To get its configuration, the app sends either the signed-in user's bearer token or request headers that you configure. If you configure no headers and the user needs to sign in, the app first sends a request with no bearer token. Answer that request with `401`.

Choose a mode by setting its keys alongside `bootstrapUrl`:

| Mode | When to use it | MDM keys |
| - | - | - |
| **Separate identity provider (PKCE)** | Users sign in through your existing OIDC provider (Microsoft Entra ID, Okta, Ping, or another provider that doesn't require a client secret). The app runs an OAuth authorization-code grant with PKCE in the system browser. | `bootstrapUrl` and `bootstrapOidc` |
| **Bootstrap server as authorization server (device code)** | Your bootstrap server (or the gateway it fronts) implements RFC 8414 discovery and the RFC 8628 device-code grant. One sign-in covers both the configuration fetch and inference when they share an origin. | `bootstrapUrl` only |
| **Request headers (no per-user sign-in)** | The endpoint authenticates the device or a service account rather than the user: a static `Authorization: Basic …` or API-key header, or a short-lived token a script on the device fetches from your secrets manager. No browser step; the response cannot vary by signed-in user unless your headers identify one. | `bootstrapUrl` and `bootstrapHeaders` and/or `bootstrapHeadersHelper` |

### Separate identity provider (PKCE)

**1. Register a public client in your identity provider**

Register a native or public application with a loopback redirect URI and no client secret. The registration is identical to the one used for [gateway single sign-on](/docs/third-party/claude-desktop/gateway-sso#set-up-single-sign-on); if you already have that, reuse it. See the [provider notes](#provider-notes) below for redirect-URI specifics.

For Microsoft Entra ID, also set an **Application ID URI** on the registration (App registration → **Expose an API** → **Set**; accept the default `api://CLIENT_ID`). The `CLIENT_ID/.default` scope in the next step does not resolve without it.

**2. Choose the scope your server will validate**

The app sends the OAuth **access token** as the bearer. Your server validates that token's `aud`, so the scope you request must produce a token whose audience your server accepts. This is provider-specific:

| Provider | Scope to request | Resulting `aud` |
| - | - | - |
| Microsoft Entra ID | `openid offline_access CLIENT_ID/.default` | your client ID |
| Okta (custom authorization server) | `openid offline_access YOUR_API_SCOPE` | your authorization server's audience |
| Generic OIDC | `openid offline_access` plus your API's resource scope | provider-specific |

Include `offline_access` so the app receives a refresh token and can renew silently between launches.

> [!WARNING]
>
> For Entra, use the bare-GUID form `CLIENT_ID/.default`, **not** `api://CLIENT_ID/.default`. The `api://` form works on the initial authorize but fails on the refresh grant with `AADSTS90009` when the client and resource are the same application.

**3. Validate the token in your server**

See [Server responsibilities](#server-responsibilities). What the token's `iss` and `aud` look like depends on your provider:

| Provider | `iss` to expect | `aud` to expect | JWKS URL |
| - | - | - | - |
| Microsoft Entra ID (token version `2`) | `https://login.microsoftonline.com/TENANT/v2.0` | your client ID | `https://login.microsoftonline.com/TENANT/discovery/v2.0/keys` |
| Okta (custom authorization server) | `https://YOUR_DOMAIN.okta.com/oauth2/AUTH_SERVER_ID` | the audience configured on that authorization server | `<issuer>/v1/keys` |

**Entra token version.** A new Entra app registration emits v1-format access tokens by default, with `iss` = `https://sts.windows.net/TENANT/` and `aud` = `api://CLIENT_ID`. Set the accepted-token-version field in the registration's **Manifest** to `2` so tokens match the table above. The portal shows this field as either `accessTokenAcceptedVersion` or `api.requestedAccessTokenVersion` depending on the manifest view; set whichever you see. If you cannot change it, your server must accept both the v1 and v2 forms.

**Group and role claims.** Entra does not emit `groups` or `roles` in access tokens by default. Enable the groups claim under App registration → **Token configuration**, or define **App roles** and assign users via **Enterprise applications**. The `oid` claim is always present. For Okta, create a custom authorization server with an audience that your bootstrap server validates, and add a `groups` claim with a group filter to that authorization server.

**4. Configure and export from Claude Desktop**

Install Claude Desktop on an admin workstation (see [Installation](/docs/third-party/claude-desktop/installation)). [Open the configuration window](/docs/third-party/claude-desktop/in-app-configuration#open-the-configuration-window). In the **Source** section, fill in the **Bootstrap config URL** card:

| Field | Value |
| - | - |
| Bootstrap config URL | `https://YOUR_BOOTSTRAP_HOST/user/bootstrap` |
| Bootstrap OIDC parameters → Client ID | `YOUR_CLIENT_ID` |
| Bootstrap OIDC parameters → Issuer URL | `https://login.microsoftonline.com/YOUR_TENANT_ID/v2.0` |
| Bootstrap OIDC parameters → Scopes | `openid offline_access YOUR_CLIENT_ID/.default` |
| Bootstrap OIDC parameters → Redirect port | leave empty for Entra; set for Okta |

Click **Sign in** to test against your typed values. Once authenticated, the card shows the keys your server supplied. Click **Export** and choose the format your MDM expects, such as `.mobileconfig` or `.reg`. An ADMX template holds no values, so with ADMX you enter them in your management console. See [Deploy the configuration](/docs/third-party/claude-desktop/mdm#4-deploy-the-configuration) for per-platform instructions.

#### Provider notes

| Provider | Redirect URI to register | Redirect port field |
| - | - | - |
| Microsoft Entra ID | `http://127.0.0.1/callback` under **Mobile and desktop applications** | Leave empty (any local port allowed) |
| Okta | `http://127.0.0.1:53180/callback` (any fixed port) on a **Native** application | Set to the registered port |
| Other OIDC | `http://127.0.0.1/callback` | Set only if exact-port match is enforced |

Register the redirect URI with `127.0.0.1` rather than `localhost`, because the app sends `http://127.0.0.1:<port>/callback` by default. If your identity provider accepts only `localhost` in a registered redirect URI, set the `redirectHost` field of [`bootstrapOidc`](/docs/third-party/claude-desktop/configuration#bootstrapoidc) to `localhost` and register `http://localhost/callback` instead, or `http://localhost:<port>/callback` when you set a redirect port.

Authentication for inference is independent of bootstrap and depends on what your response provisions; see the relevant provider page ([gateway SSO](/docs/third-party/claude-desktop/gateway-sso), [Google Cloud's Agent Platform](/docs/third-party/claude-desktop/vertex), [Amazon Bedrock](/docs/third-party/claude-desktop/bedrock), [Microsoft Foundry](/docs/third-party/claude-desktop/foundry), [Claude Platform on AWS](/docs/third-party/claude-desktop/claude-platform-on-aws), [Claude Models on Google Cloud (Anthropic managed)](/docs/third-party/claude-desktop/google-cloud-anthropic-managed)).

### Bootstrap server as authorization server (device code)

Set only `bootstrapUrl` in MDM. The app discovers your authorization endpoints via RFC 8414 and runs an RFC 8628 device-code grant. The bearer is reused for inference when `inferenceGatewayBaseUrl` shares the `bootstrapUrl` origin and `inferenceCredentialKind` is `interactive`, so the user signs in once for the configuration fetch and for inference.

**1. Publish RFC 8414 discovery metadata**

Serve a metadata document under the `bootstrapUrl` path. If `bootstrapUrl` ends in `/bootstrap` or `/user/bootstrap`, that suffix is stripped to form the issuer base.

```text theme={null}
GET https://YOUR_BOOTSTRAP_HOST/.well-known/oauth-authorization-server
```

```json theme={null}
{
  "issuer": "https://YOUR_BOOTSTRAP_HOST",
  "token_endpoint": "https://YOUR_BOOTSTRAP_HOST/oauth/token",
  "device_authorization_endpoint": "https://YOUR_BOOTSTRAP_HOST/oauth/device"
}
```

Every endpoint URL must share the `bootstrapUrl` origin. Metadata that points off-origin is rejected.

**2. Implement the device-code grant**

`POST` to `device_authorization_endpoint` returns:

```json theme={null}
{
  "device_code": "EXAMPLE-DEVICE-CODE-OPAQUE-TO-CLIENT",
  "user_code": "ABCD-EFGH",
  "verification_uri": "https://YOUR_BOOTSTRAP_HOST/activate",
  "verification_uri_complete": "https://YOUR_BOOTSTRAP_HOST/activate?user_code=ABCD-EFGH",
  "interval": 5,
  "expires_in": 600
}
```

`verification_uri` and `verification_uri_complete` must share the `bootstrapUrl` origin; federate behind your own pages rather than returning an upstream provider's URL directly. The app opens the verification URL in the user's browser and shows the user code.

The app polls `token_endpoint` with `grant_type=urn:ietf:params:oauth:grant-type:device_code` and the `device_code`. Return `{"error":"authorization_pending"}` until the user approves, then:

```json theme={null}
{ "access_token": "eyJhbGciOiJSUzI1NiIs...", "expires_in": 3600 }
```

The app limits the polling interval to between 1 and 30 seconds, and the grant times out after 5 minutes. The app limits the token lifetime you return to between 5 minutes and 30 days.

When `inferenceGatewayBaseUrl` shares the `bootstrapUrl` origin, so the same sign-in also serves inference, you may also return a `refresh_token` (optionally with `refresh_token_expires_in` in seconds). As the access token nears expiry during use, Claude Desktop then renews it with an RFC 6749 `grant_type=refresh_token` POST to your `token_endpoint` rather than interrupting the user. The configuration fetch at launch still asks the user to sign in if the access token itself has already expired. Answer `400` with `{"error":"invalid_grant"}` to revoke the refresh token and require a fresh sign-in.

**3. Serve the configuration endpoint**

On `GET <bootstrapUrl>` with a valid bearer, look up the user from the token claims and return their configuration (see [the HTTP contract](#the-http-contract)).

### Request headers (no per-user sign-in)

Use this mode instead of embedding `user:password@` in `bootstrapUrl`, which the app refuses.

Set one or both of these keys, described under [MDM configuration keys](#mdm-configuration-keys):

* `bootstrapHeaders`: a JSON object of headers to send on every bootstrap fetch
* `bootstrapHeadersHelper`: the absolute path of an executable that prints such an object on stdout

When either key is set and `bootstrapOidc` is not, the app treats the headers as sufficient authentication and fetches the configuration without prompting the user to sign in.

If your server answers `401` or `403`, the app discards the cached helper output so the next fetch (the next background check, or a relaunch) re-runs the helper.

* **`401` or `403` at launch**: the app also shows a sign-in prompt. That sign-in succeeds only if your server implements the [device-code grant](#bootstrap-server-as-authorization-server-device-code), so a headers-only server should return `401`/`403` only for a genuinely unusable credential.
* **`401` or `403` on a background check**: the app keeps the running configuration and retries at the next check without prompting.

A signed-in user's bearer token replaces any `Authorization` header you configured. The app reads `bootstrapHeaders` and `bootstrapHeadersHelper` from device management or the local configuration file only, never from the bootstrap response, and header values are masked in the diagnostic report. [Origin pinning](#origin-pinning) applies in this mode exactly as in device-code mode.

## The HTTP contract

### Request

```http theme={null}
GET /user/bootstrap HTTP/1.1
Host: YOUR_BOOTSTRAP_HOST
Authorization: Bearer eyJhbGciOiJSUzI1NiIs...
If-None-Match: "abc123"
```

In request-headers mode the `Authorization` line is whatever your configured headers supply.

The path is whatever you set in `bootstrapUrl`; there is no required path. Redirects are **not** followed: a `3xx` is treated as an error so a same-origin open redirect cannot exfiltrate the bearer. The request times out after 30 seconds.

### Response

Return `200 OK` with `Content-Type: application/json` and a JSON object whose keys are a subset of the [published response schema](#response-schema). Keys use the exact managed-configuration key names. For a device before Claude Desktop 19.28495.0, return the [earlier name](/docs/third-party/claude-desktop/configuration#earlier-names-of-six-keys) of a key that has one. The app ignores keys that it doesn't recognize. An [invalid value](#invalid-values-in-a-response) can turn a restriction on.

```json theme={null}
{
  "inferenceProvider": "gateway",
  "inferenceGatewayBaseUrl": "https://llm-gateway.example.corp",
  "inferenceCredentialKind": "interactive",
  "inferenceModels": ["claude-opus-5", "claude-sonnet-5"],
  "managedMcpServers": [{ "name": "internal-tools", "url": "https://mcp.example.corp/sse", "transport": "sse" }],
  "allowedEgressHosts": ["*.example.corp", "pypi.org"],
  "otlpResourceAttributes": { "user.email": "alice@example.corp", "team": "trading" },
  "expiresAt": 1778700000
}
```

| Status | App behavior |
| - | - |
| `200` | Parse and apply. |
| `304` | Re-serve the cached response (the app sends `If-None-Match` when it has one). |
| `401`, `403` | Discard the cached token and prompt the user to sign in again. A `401` on a background refresh keeps the running configuration. When the same sign-in also serves inference, the app treats that `401` as an ended session and asks the user to sign in again; otherwise it retries at the next check without prompting. |
| Other non-2xx, or `3xx` | Fetch error. Falls back to the last good response from this session if one exists; otherwise the app stays in the degraded sign-in state. |

> [!WARNING]
>
> A `200` that is not a JSON object (an empty body, an HTML page from a captive portal or load balancer, or a JSON array) is a parse error. Make sure intermediate proxies do not rewrite the response.

### Response schema

The full set of bootstrap-settable keys is published as a machine-readable JSON Schema, generated from the same source as the [configuration reference](/docs/third-party/claude-desktop/configuration) and updated with each release:

* [`/third-party/claude-desktop/schemas/bootstrap-config-v2.schema.json`](/docs/third-party/claude-desktop/schemas/bootstrap-config-v2.schema.json) (recommended): nested response format with a discriminated `inference` object.
* [`/third-party/claude-desktop/schemas/bootstrap-config-v1.schema.json`](/docs/third-party/claude-desktop/schemas/bootstrap-config-v1.schema.json): flat format, with the managed-configuration key names at the top level as in the example above and in the [configuration reference](/docs/third-party/claude-desktop/configuration). The app accepts either format. This schema lists `coworkEgressAllowedHosts`, `coworkSessionRetentionDays`, `coworkVmDiskSizeGB`, and `coworkVmIpv6Enabled`, which are [earlier names](/docs/third-party/claude-desktop/configuration#earlier-names-of-six-keys). Claude Desktop 19.28495.0 or later accepts the newer names of these four keys too. The other two renamed keys, for endpoint detection and response (EDR), aren't in the bootstrap schemas.

Reference the schema with `"$schema"` in your response template, or with `# yaml-language-server: $schema=…` in YAML, for autocomplete and validation.

Each configuration key in both schemas carries an `x-availableInVersion` annotation naming the first Claude Desktop release that reads it. The app sends its version as `Claude/<version>` in the `User-Agent` header of the bootstrap request, so a server can vary its response by client version if it needs to.

> [!NOTE]
>
> Organization plugins and skills can be delivered over the network by returning `allowedPluginMarketplaces` in the bootstrap response (see [Plugin marketplaces](/docs/third-party/claude-desktop/plugin-marketplaces)), or through the filesystem `org-plugins/` directory described in [Deploy plugins from a directory](/docs/third-party/claude-desktop/organization-plugins).

A small set of keys, labeled **MDM only** in the [configuration reference](/docs/third-party/claude-desktop/configuration), are read from the device only. The app ignores them in your server's response. They include these keys:

* `bootstrapUrl`, `bootstrapOidc`, `bootstrapHeaders`, `bootstrapHeadersHelper`, `bootstrapEnabled`, and `trustBootstrapDelivery`: these keys tell the app which bootstrap server to use, how to sign in to it, and whether to trust it, so the server can't change them.
* `egressProxyUrl` and `egressProxyPacUrl`: the app may need the [network proxy](/docs/third-party/claude-desktop/network-proxy#pin-a-proxy-from-managed-configuration) to reach your endpoint in the first place, so these keys are read from device management or the local configuration file only.
* [`deploymentMode`](/docs/third-party/claude-desktop/mdm#restrict-a-device-to-one-deployment-mode): the app reads it from the device only.
* [`disableWslSessions`](/docs/third-party/claude-desktop/configuration#disablewslsessions): the app reads it from an MDM profile only.

The app also ignores loopback hosts (`127.0.0.1`, `localhost`, `[::1]`) in any URL-valued key of a response, regardless of scheme.

`managedMcpServers` entries are not restricted by transport: remote (`http`/`sse`) servers, local `stdio` commands, and the built-in `microsoft365` and `websearch` connectors can all be delivered in the bootstrap response. Because a `stdio` entry names a command that runs on the device, a bootstrap response can start local processes. Entries whose server URL or OAuth authorization-server URL is loopback or non-HTTPS are still dropped, and the desktop log (see [Troubleshooting](#troubleshooting)) records which keys were dropped and why.

### Invalid values in a response

When a key's value is invalid, such as a value of the wrong type, the app can apply a restrictive value in its place. For example, an invalid `isLocalDevMcpEnabled` counts as `false`. A `null` or an empty string counts as unset, not as invalid. To see what the app does with a key's invalid value, find the key's `x-whenUnreadable` annotation in the [response schema](#response-schema):

* **`{"applies": <value>}`**: the app applies that value
* **`{"unusable": true}`**: the app treats the key as set but unusable. For example, an invalid `managedMcpServers` list keeps the tools of plugins' servers blocked.
* **No annotation**: the app treats the key as unset

### Keys that require user consent

Some bootstrap-deliverable values point at local commands and credential files, change where a user signs in, or change where requests are sent. Examples are `inferenceCredentialHelper` and its related keys, `inferenceVertexCredentialsFile`, the AWS profile keys, the inference base URL keys, and connector or marketplace entries that name a local command or helper. The app applies these values only after the user approves them.

When a response delivers such a value for the first time, the app applies none of that response until the user approves it. The app opens an **Apply settings from your organization?** dialog that lists each pending value, and nothing in that response takes effect while the dialog waits. Clicking **Allow** records the approval and applies the whole response. Clicking **Quit**, pressing Esc, or closing the dialog quits the app, and it asks again the next time it opens.

Approval is per delivered value. If the server later changes an approved value, the dialog appears again. For a `managedMcpServers` or `allowedPluginMarketplaces` entry, one approval covers the entry's executable-related fields as a unit.

The desktop log (see [Troubleshooting](#troubleshooting)) names the keys awaiting consent and records the user's decision.

Whether the dialog appears depends on how `bootstrapUrl` reached the device:

* Deployed through machine-scoped device management (`HKLM` policy on Windows, a configuration profile on macOS, `/etc/claude-desktop` on Linux): delivered values are trusted without prompting, because the admin already made a device-level decision.
* Read from a local configuration file, or from user-scope registry policy: the dialog is shown by default.

The [`trustBootstrapDelivery`](/docs/third-party/claude-desktop/configuration#trustbootstrapdelivery) key overrides the default in either direction. The key is accepted from device management or the local configuration file only, never from the bootstrap response itself. When the rest of your configuration is a local file, set the key in that same file next to `bootstrapUrl`. Delivering only this key through device management makes the whole installation managed, and the app then ignores the local file entirely, including its `bootstrapUrl`.

In Claude Desktop 20.10192.0 or later, the [in-app configuration window](/docs/third-party/claude-desktop/in-app-configuration) shows the key as a **Trust bootstrap-delivered settings** menu with **Not set**, **Trust**, and **Ask each user**. Before Claude Desktop 20.10192.0, a profile that you export from the window leaves the key out when you turn the setting off. If you want the app to ask each user on devices where device management sets `bootstrapUrl`, select **Ask each user** and export the profile again.

The app asks for consent only for values that a bootstrap response delivers. The same keys delivered through device management apply without prompting. Versions that predate a key's availability ignore that key in a bootstrap response (the [configuration changelog](/docs/third-party/claude-desktop/configuration-changelog) records when each key became available), so a response can safely carry keys ahead of a fleet upgrade.

### Caching and `expiresAt`

| Field | Type | Description |
| - | - | - |
| `$schemaVersion` | `integer` | Wire-format marker: `2` for the nested format (bootstrap-config-v2, what the app's own JSON export writes), `1` for the flat format (bootstrap-config-v1). Optional: the client infers the format from the document shape; set it to state the format explicitly. |
| `expiresAt` | `number` | Unix epoch (seconds or milliseconds) after which the client should re-fetch this document. Optional; when absent the client uses its default refresh interval. |

> [accordion] \$schemaVersion details
>
> If you leave it out, the client infers the version from the document shape: 2 if any cluster key is present, otherwise 1.

> [accordion] expiresAt details
>
> If you leave it out, the app caches the response for 1 hour. A number ≥ 10¹² is read as Unix epoch **milliseconds**, and a smaller number as **seconds**.
>
> A failed re-fetch keeps the last good response from the current session and retries. The app only enters the degraded state when there has never been a usable response this session.

### Origin pinning

When no `bootstrapOidc` is set (device-code or request-headers mode), `inferenceGatewayBaseUrl`, `inferenceVertexBaseUrl`, `inferenceBedrockBaseUrl`, and `inferenceFoundryBaseUrl` must share the `bootstrapUrl` origin, or the app ignores the key. Origin pinning covers only these keys. A response can still choose the inference provider, the account that receives requests, and MCP servers on other hosts, so [protect your bootstrap server](#server-responsibilities) in every mode.

When you supply `bootstrapOidc`, your bootstrap server and gateway are independent hosts you control, so origin pinning is disabled and the response can name any HTTPS host. In this mode the bootstrap server's integrity is the only control on where inference traffic is sent.

## Availability

Run the endpoint across multiple replicas or regions behind a load balancer. Do not rely on response caching for availability, because responses are per-user and carry credentials. If your configuration data lives in a database, a read replica of that store improves availability without caching responses.

The app holds the full response **in memory** and doesn't save it for the next launch, but [files that the app writes for crash reporting](/docs/third-party/claude-desktop/data-storage#crash-files) can hold values from the response. If your bootstrap server is unreachable, users see the following:

* **When Claude Desktop launches**: the user stays in the degraded sign-in state until the server recovers, unless the device can use [its own inference connection](#devices-that-set-their-own-inference-connection). On Claude Desktop 3.6556.1 or later, the tasks, Code sessions, projects, and scheduled tasks already on the device stay listed during that time. On those versions, what scheduled tasks do depends on the device's own configuration:
  * **It sets no complete connection to your inference provider**: the tasks don't run until the app gets its configuration from your server, and then each task that missed a run runs once
  * **It sets a connection that [differs from your server's](#devices-that-set-their-own-inference-connection), in Claude Desktop 20.24353.0 or later**: the tasks don't run until the app gets a valid connection from your server
  * **It sets a complete connection, in any other case**: due tasks run with that connection, without the connectors, restrictions, and other settings that only your server sends. To keep a restriction on these runs, set it in the device's configuration too. Claude Desktop 20.12914.0 or later first waits for three failed tries to reach your server, about two minutes. Earlier versions don't wait
* **While Claude Desktop is running**: the app keeps the in-memory response and retries, so the outage doesn't disrupt active users until they relaunch.

### Devices that set their own inference connection

A device's own configuration can set both `bootstrapUrl` and a connection to an inference provider. If your server last named a different connection, Claude Desktop 20.24353.0 or later waits at launch for a valid connection from your server. While the app waits, users can't start sessions and scheduled tasks don't run.

Connections differ when they name a different provider, address, region, project, or workspace, for example. A rotated or per-user key can also count as a different connection, and so can an invalid value in your server's connection. After you correct an invalid value, have users restart Claude Desktop.

#### Restore service while your server is unavailable

On a device that [waits for your server's connection](#devices-that-set-their-own-inference-connection), correcting the connection in the device's profile doesn't restore service by itself. You also need to turn off `bootstrapEnabled`.

> [!WARNING]
>
> With `bootstrapEnabled` set to `false`, the app uses the settings in the profile. Your server's settings, including restrictions and OpenTelemetry export, apply only if you copy them into the profile. Deploy all of the profile changes together.
>
> Keep retention periods out of the profile. With a period in the profile, the app can [delete idle sessions](/docs/third-party/claude-desktop/data-storage#automatic-deletion-of-idle-sessions) minutes after the restart, including sessions that your server's settings keep, for example under a legal hold. Deleted sessions can't be recovered.
>
> If your organization uses the Enterprise Admin Console under HIPAA, wait for the outage to end instead, because these steps turn off the app's HIPAA restrictions.

If your organization uses the Enterprise Admin Console, check these points before you start:

* **Devices**: follow the steps only for devices whose profile sets `bootstrapUrl` to the console's address. A device that [moved to the console when its user signed in](/docs/third-party/claude-desktop/admin-console-migration#devices-with-a-managed-profile) ignores `bootstrapEnabled` and keeps waiting for the console.
* **Claude Code settings**: while `bootstrapEnabled` is `false`, the hooks, restrictions, and other [settings in the console's JSON](/docs/third-party/claude-desktop/admin-console-claude-code#add-claude-code-settings-as-json) don't apply in Claude Desktop, even if you copy the JSON into the profile. If you rely on those settings, wait for the outage to end instead.
* **Unsent messages and browser data**: have users save any unsent messages outside the app before each restart. Users lose those messages when the app stops using the console, and again when the app returns to the console. At both restarts, the app can also delete the built-in browser's saved tabs, addresses, and website sign-ins.

If your server sends different settings to different groups, replace the profile with [one profile for each group](/docs/third-party/claude-desktop/mdm#creating-profiles-for-multiple-user-groups), so that users keep their own connection and restrictions. Follow these steps for each profile.

1. Remove the old inference keys and any other outdated settings from the profile.
2. Add the connection, model list, restrictions, and other settings that your server sends. Write them in [the profile's own format](/docs/third-party/claude-desktop/configuration-format), with keys such as `inferenceProvider`.
   * **Credentials**: if your server sends each user their own inference credential, create a temporary credential for the profile. Leave out other credentials and identifiers that belong to one user, such as a personal token for an MCP server.
   * **Plugin marketplaces**: copy every `allowedPluginMarketplaces` entry, because the app uninstalls the plugins of a marketplace that the profile leaves out
   * **Built-in browser**: if you turned on the built-in browser in the Enterprise Admin Console, set `builtinBrowserEnabled` to `true` to keep the browser on. Also copy the console's **Browser site permissions** into the keys that [restrict which sites Claude can open](/docs/third-party/claude-desktop/browser#restrict-which-sites-claude-can-open), or Claude can open sites that you block in the console.
3. Remove `chatSessionRetentionDays`, `taskSessionRetentionDays` (or its earlier name, `coworkSessionRetentionDays`), and `codeSessionRetentionDays` from the profile, including values that the profile had before the outage. On Windows, also delete these values from the registry, because Windows keeps values that a `.reg` file leaves out. Your server's retention periods apply again when the app uses your server.
4. If you use the Enterprise Admin Console, remove `automatic3pImport` from the profile's [`claudeAiImport`](/docs/third-party/claude-desktop/configuration#claudeaiimport) value, even if the profile had that setting before the outage. On Windows, also remove the setting from the registry. If the setting stays on, the app can repeat the [automatic import](/docs/third-party/claude-desktop/import#automatic-import-of-earlier-third-party-sessions), and scheduled tasks that users deleted can return and run.
5. To keep users' earlier chats listed, add the [`deploymentOrganizationUuid`](/docs/third-party/claude-desktop/configuration#deploymentorganizationuuid) that your server sends, or remove that key if your server sends none. If `bootstrapUrl` points at the Enterprise Admin Console, use the UUID in that URL.
6. Set `disableEssentialTelemetry` and `disableNonessentialTelemetry` to `true`. Without a bootstrap server, both kinds of [telemetry](/docs/third-party/claude-desktop/telemetry) are on by default.
7. Set [`bootstrapEnabled`](#bootstrapenabled) to `false`.
8. Deploy the profile, and have users restart Claude Desktop. Users can then start sessions.

When your server is available again, set `bootstrapEnabled` to `true`, remove the inference keys from the profile, and have users restart Claude Desktop. Then revoke the temporary credential, if you created one.

### Settings that a device keeps between launches

Each device keeps a small record from the last response it applied, and applies the settings in that record at the next launch until the app applies a new response. Signing out of Claude Desktop deletes the record. It holds these values, when the response sets them:

* `deploymentOrganizationUuid` and `deploymentDisplayName`
* `disableEssentialTelemetry`, `disableNonessentialTelemetry`, `disableDeploymentModeChooser`, `microsoftAuthBroker`, `modelCatalogUrl`, and `quickEntryDefaultShortcut`
* Some restrictions that the response turns on, such as `isLocalDevMcpEnabled` set to `false`
* On Claude Desktop 7.37095.0 or later, [`disableAutoUpdates`](/docs/third-party/claude-desktop/configuration#disableautoupdates) set to `true`. Updates then stay blocked at each launch, with no time limit, until the app gets a usable response from your server at a launch, and that response leaves out the key or sets the key to `false`. The block ends at that launch or at the next launch. A `401`, a `5xx`, or a response to a request with nobody signed in doesn't end it, but signing out does.
* In Claude Desktop 19.28495.1 or later, a mark that the response leaves Claude's virtual machine unused, as `desktopHome` set to `off` does. At the next launch, the app then neither downloads nor starts the virtual machine until it applies a response from your server.

Apart from those values, the record can hold only the following:

* `skipWebFetchPreflight` set to `true`
* The tools and rules that `disabledBuiltinTools` blocks. The app uses the saved list if the device's own configuration doesn't set that key.
* A mark that `allowedEgressHosts` limits hosts. With that mark, the app treats the list as empty for previews in Code sessions until it applies a response, unless the device's own configuration sets that key.
* A mark that [your own MCP server handles Web Fetch](/docs/third-party/claude-desktop/web-tools#route-web-fetch-through-your-own-mcp-server). With that mark, Web Fetch is off until the app applies a response, unless the device's own configuration sets `managedMcpServers`.
* A mark that your server named [a different inference connection from the device's own](#devices-that-set-their-own-inference-connection)
* A mark that your server named the [Claude API](/docs/third-party/claude-desktop/claude-api) as the inference provider
* Some restrictions from a response that is [waiting for a restart](#when-configuration-changes-take-effect)

To be sure that one of these settings applies before the app gets a response, set it in the device's own configuration too.

The record holds no credentials, MCP servers, or other lists, such as the folders the app may use. It also doesn't hold whether the Claude and Code tabs are available. Apart from the marks for a different connection and for the Claude API, the record holds no inference provider settings.

### App updates before the first response

On macOS and Windows, where machine-wide device management sets `bootstrapUrl` to a server of your own, Claude Desktop checks for updates only after the app has applied a response from that server in that OS user account. Signing out doesn't stop the checks.

At the first launch in each OS user account, and after you point `bootstrapUrl` at another host, the app gets no update until it applies a response, which takes a sign-in where your server asks for one. Until then, **Check for Updates…** shows a message that begins "Your organization’s settings haven’t loaded yet". If users can't sign in with the version that they have, distribute a newer version through your MDM.

### When configuration changes take effect

When a background re-check returns changed values and a second check about 30 seconds later returns the same values, the change takes effect in one of these ways:

* **Without a restart**: a few settings, such as the banner, the display name, the token limit, `relaunchEnforcementHours`, and `configRecheckIntervalMinutes`. In Claude Desktop 20.3155.0 or later, the [egress allowlist](/docs/third-party/claude-desktop/web-tools#changes-to-the-egress-allowlist) is one of them. In Claude Desktop 20.10192.0 or later, a change to [`autoModeEnabled`](/docs/third-party/claude-desktop/configuration#automodeenabled) also needs no restart, and neither does turning on `artifactsEnabled`, `artifactsDesignEnabled`, or `artifactsSlidesEnabled`. In Claude Desktop 20.12914.0 or later, these changes also need no restart: a change to `inferenceModels`, setting `artifactsDesignEnabled` or `artifactsSlidesEnabled` to `false`, and adding a folder to `allowedWorkspaceFolders` without `isDefaultSelected` and without the `mode` `ro`. Making a folder writable, or removing `allowedWorkspaceFolders`, needs no restart either. If the response also changes a setting that needs a restart, a feature that you turn on, a changed model list, and changes to the folders wait for that restart. In Claude Desktop 20.24353.0 or later, these changes also need no restart, unless the response also changes a setting that does:

  * A change to `organizationInstructions`, `defaultModel`, or `disabledBuiltinTools`
  * A change to `isLocalDevMcpEnabled`, `isDesktopExtensionEnabled`, or `isDesktopExtensionSignatureRequired`. If you turn off local MCP servers or extensions while a Code session has work running, the app still asks for a restart.
  * A change to `sshHostAllowlist`, unless you remove the key or empty the list
  * A change to the [sensitivity labels](/docs/third-party/claude-desktop/connectors-m365-local-permissions#block-content-by-sensitivity-label) of the local Microsoft 365 connector
  * [Many changes to managed MCP servers](/docs/third-party/claude-desktop/managed-mcp-servers#change-rename-or-remove-a-server)

  For work that is already running on an SSH host, see [Work that can stop after a configuration change](/docs/third-party/claude-desktop/ssh-disconnects#work-that-can-stop-after-a-configuration-change).
* **At once, and with a restart**: in Claude Desktop 20.12914.0 or later, removing a folder from `allowedWorkspaceFolders`, making a folder read-only, or setting the key for the first time starts to apply before the restart, and can interrupt running sessions. In Claude Desktop 20.24353.0 or later, setting `disableEssentialTelemetry` or `disableNonessentialTelemetry` to `true` also starts to apply before the restart. So does setting `allowedPluginMcpServers` for the first time, removing entries from that list without adding any, or adding entries to `deniedPluginMcpServers`, unless a new `managedMcpServers` entry is waiting for that restart. The app still asks for the restart, because running work can keep its access to folders and servers until then
* **After a restart**: every other setting, including inference credentials, local servers in `managedMcpServers`, and, before Claude Desktop 20.12914.0, the model list. The app prompts the user to restart. In Claude Desktop 1.40609.0 and later, the user can keep working for [`relaunchEnforcementHours`](/docs/third-party/claude-desktop/configuration#relaunchenforcementhours), 24 hours by default. After that window the app blocks further use until it restarts, and it relaunches on its own after two minutes with no keyboard or pointer input and no Claude task running. In Claude Desktop 20.12914.0 or later, this relaunch also waits, for up to six hours, for a command that runs in the foreground of a Terminal tab, an upload, unsaved work in an artifact, and an import or export. On a Mac, it can wait up to six more hours for a locked keychain. Time in which the device sleeps doesn't count. The changed settings wait as long. To have the app wait for none of these, set `relaunchEnforcementHours` to `0`, which leaves users no time to finish.

Return `relaunchEnforcementHours` in the bootstrap response to change the window, and `configRecheckIntervalMinutes` to change how often running apps check for a new response. If a device's profile sets only [app-behavior keys](/docs/third-party/claude-desktop/mdm#update-keys-and-managed-precedence), the app can take these keys from the profile alone and ignore the response's values.

In the nested response format ([`bootstrap-config-v2`](#response-schema)) the two timing keys are under `lifecycle`, as `lifecycle.relaunchEnforcementHours` and `lifecycle.configRecheckIntervalMinutes`. Releases before 1.46388.1 read the window from `bootstrap.relaunchEnforcementHours` and do not read the `lifecycle` path, so move the value when your fleet updates (the flat-format key name is unchanged).

### Rotate an inference credential

When rotating an inference credential, keep the previous credential valid until your fleet has relaunched.

* **Devices that are running**: allow at least one re-check interval plus the relaunch window. With the defaults, that is `configRecheckIntervalMinutes` (10 minutes) plus `relaunchEnforcementHours` (24 hours), so about a day. In Claude Desktop 20.12914.0 or later, the relaunch can also wait for [unfinished work or a locked keychain](#when-configuration-changes-take-effect), so keep the previous credential valid for about three days.
* **Devices that are off**: keep the previous credential valid until their next launch.

## MDM configuration keys

[Entry labels](/docs/third-party/claude-desktop/configuration#entry-labels) says what each label means.

### `bootstrapEnabled`

booleanDefault: true

MDM only (You can set the key only in an MDM profile or the local configuration file. Claude Desktop ignores it in a bootstrap server's response. Where a key's description says MDM profile only, you cannot set the key in the local configuration file either.)

Since 1.10628.0

**Use bootstrap config.** Fetch and apply settings from the bootstrap config URL at launch. Turn off to keep the URL saved but skip the fetch.

***

### `bootstrapUrl`

string

MDM only (You can set the key only in an MDM profile or the local configuration file. Claude Desktop ignores it in a bootstrap server's response. Where a key's description says MDM profile only, you cannot set the key in the local configuration file either.)

Since 1.10628.0

**Bootstrap config URL.** HTTPS endpoint that returns a per-user JSON config overlay. Values from the response override local settings and become read-only.

***

### `bootstrapOidc`

object

MDM only (You can set the key only in an MDM profile or the local configuration file. Claude Desktop ignores it in a bootstrap server's response. Where a key's description says MDM profile only, you cannot set the key in the local configuration file either.)

Since 1.10628.0

**Bootstrap OIDC parameters.** Your organization’s OpenID Connect identity provider. The user’s token from a browser sign-in is sent as Bearer to the bootstrap server.

> [accordion] More detail
>
> When unset, the bootstrap sign-in uses a device code on the bootstrap server's own origin.
>
> In an MDM profile, write this key as one JSON string. Separate values such as `bootstrapOidc.clientId` do not work: the app silently uses the device-code sign-in instead.

> [accordion] Child attributes (8)
>
> **clientId** `string` *required*
>
> OAuth client ID of the desktop app registration at your identity provider (public client, PKCE).
>
> **issuer** `string`
>
> HTTPS issuer with OIDC discovery. Set this, or set the authorization and token URLs instead.
>
> > [accordion] More detail
> >
> > Enter your identity provider's discovery URL without `/.well-known/openid-configuration`. End it with a slash if the `issuer` value in the discovery document ends with a slash.
>
> **authorizationUrl** `string`
>
> HTTPS authorization endpoint. Used with the token URL when no issuer is set.
>
> **tokenUrl** `string`
>
> HTTPS token endpoint. Used with the authorization URL when no issuer is set.
>
> **scopes** `string`
>
> Space-separated; the token’s audience must match what your bootstrap server validates.
>
> **redirectPort** `integer`
>
> Fixed loopback port for the sign-in redirect. Leave unset to use a free port each time.
>
> > [accordion] More detail
> >
> > Leave unset for Entra ID, which accepts any loopback port. Set it for an identity provider that requires an exact port match, such as Okta. Register `http://127.0.0.1:<port>/callback` there, or `http://localhost:<port>/callback` if `redirectHost` is `localhost`.
>
> **redirectHost** `enum`
>
> Use localhost only if your IdP’s registered redirect URI specifies it.
>
> One of: `127.0.0.1`, `localhost`
>
> **additionalRedirectReferrerHosts** `string`
>
> Space-separated hostnames also accepted as the referrer of the sign-in callback, besides the authorization URL’s host.
>
> > [accordion] More detail
> >
> > If the app rejects the sign-in callback because of its referrer, the app log names the rejected host. Add that hostname here.

***

### `bootstrapHeaders`

object: name → value

MDM only (You can set the key only in an MDM profile or the local configuration file. Claude Desktop ignores it in a bootstrap server's response. Where a key's description says MDM profile only, you cannot set the key in the local configuration file either.)

Since 1.32885.1

**Bootstrap request headers.** HTTP headers sent on every bootstrap config fetch. Use this instead of embedding user:pass@ in the URL.

> [accordion] More detail
>
> If `bootstrapOidc` is unset, the app treats these headers as sufficient authentication and requires no per-user sign-in for the bootstrap fetch.
>
> These headers, and those of `bootstrapHeadersHelper`, also go to a plugin marketplace on this server's own origin, if its `allowedPluginMarketplaces` entry sets `credentialKind: "inferenceCredential"`.
>
> Header values are masked in diagnostics and telemetry.

***

### `bootstrapHeadersHelper`

string

MDM only (You can set the key only in an MDM profile or the local configuration file. Claude Desktop ignores it in a bootstrap server's response. Where a key's description says MDM profile only, you cannot set the key in the local configuration file either.)

Since 1.32885.1

**Bootstrap headers helper script.** Absolute path to an executable that prints a JSON object of bootstrap request headers. Merged over the static headers; the helper wins.

> [accordion] More detail
>
> Example output: `{"Authorization": "Bearer …"}`. The app runs the helper script with no arguments and reuses its output for a few minutes.
>
> If `bootstrapOidc` is unset, the app treats these headers as sufficient authentication and requires no per-user sign-in for the bootstrap fetch. If a per-user sign-in also runs, its token takes priority for the `Authorization` header.

***

### `trustBootstrapDelivery`

boolean

MDM only (You can set the key only in an MDM profile or the local configuration file. Claude Desktop ignores it in a bootstrap server's response. Where a key's description says MDM profile only, you cannot set the key in the local configuration file either.)

Since 1.26832.0

**Trust bootstrap-delivered settings.** Skip the consent prompt for what the bootstrap server delivers. Unset: skipped only if machine-wide device management set its URL.

> [accordion] More detail
>
> The prompt covers settings such as sign-in addresses, inference endpoints, helper scripts, and connectors.
>
> If a machine-wide device management profile sets `bootstrapUrl`, users are asked only if this key is `false`.

***

No `inferenceProvider` is needed in the MDM profile when using bootstrap; the response supplies it.

## Troubleshooting

| Symptom | Likely cause |
| - | - |
| Identity provider shows `AADSTS900144` (Entra) or `invalid_request: scope` | `bootstrapOidc.scopes` is empty. It is required. |
| Server logs `unexpected "iss"` or `unexpected "aud"` for a valid Entra token | The app registration's accepted-token-version is at its default. Set it to `2` in the Manifest, or accept both v1 (`sts.windows.net` / `api://CLIENT_ID`) and v2 forms in your server. |
| Sign-in succeeds in the browser but the app immediately re-prompts | Your server returned `401` or `403`. For `401`, check the `aud` match: the requested scope must produce a token whose audience your server validates. For `403`, the user authenticated but is not in the entitled group or role. |
| Entra returns `AADSTS500011` ("resource principal not found") | The app registration has no Application ID URI. Set one under **Expose an API**. |
| Silent refresh fails after \~1 hour with `AADSTS90009` | `scopes` uses the `api://CLIENT_ID/.default` form. Use the bare-GUID `CLIENT_ID/.default` form. |
| Some keys you returned are not applied | They failed schema validation, are structurally excluded, or were dropped by origin pinning. If the app instead shows an **Apply settings from your organization?** dialog, the whole response is waiting for [user consent](#keys-that-require-user-consent) and none of it has been applied yet. The desktop log (`~/Library/Logs/Claude-3p/main.log` on macOS, `%LOCALAPPDATA%\Claude-3p\logs\main.log` on Windows, `~/.config/Claude-3p/logs/main.log` on Linux) records which keys were dropped and why. |
| Browser opens to your identity provider's device page instead of yours | In device-code mode, `verification_uri` must share the `bootstrapUrl` origin. Federate behind your own page. |
| Changes on your server don't reach running apps, which show no restart prompt | A running app acts on a changed response once two [background re-checks](#how-it-works) in a row return the same values. A response that differs only in `expiresAt` counts as unchanged. If your server returns a different response to every request, for example a new credential each time, a running app applies none of the changes until it relaunches, and `main.log` records `served configuration changed again before it was confirmed`. |