# Built-in browser and Claude in Chrome
Source: https://claude.com/docs/third-party/claude-desktop/browser

Configuring Claude in Chrome and the built-in browser in the Claude and Code tabs for Claude Desktop 3P

In Claude Desktop on third-party (3P), Claude can work with web pages in [tasks](/docs/third-party/claude-desktop/unified-claude#what-users-see-with-unified-claude) and Code sessions through [Claude in Chrome](#claude-in-chrome) or through the [built-in browser](#built-in-browser). To learn how to use them, see [Use the built-in browser](https://support.claude.com/en/articles/16607400-use-the-built-in-browser-in-claude-cowork) and [Get started with Claude in Chrome](https://support.claude.com/en/articles/12012173-get-started-with-claude-in-chrome).

In Claude Desktop on 3P, Claude can [find sign-in codes](/docs/cowork/built-in-browser#sign-in-codes) only after you [turn that on](#let-claude-find-sign-in-codes). The [**Let Claude try** option for CAPTCHAs](/docs/cowork/built-in-browser#captchas-and-other-human-checks) isn't available.

## Claude in Chrome

[Claude in Chrome](https://claude.com/chrome) is Anthropic's browser extension. It lets Claude work in the user's own Google Chrome or Microsoft Edge, with the tabs and sign-ins the user already has there.

When Claude in Chrome is on, Claude can open and work in tabs in the user's browser during tasks and Code sessions. Model requests still go to your inference provider.

In Claude Desktop on 3P, Claude in Chrome is available only to organizations managed from the [Enterprise Admin Console](/docs/third-party/claude-desktop/admin-console), because it relies on the work-account sign-in to Claude Desktop that only those organizations use. When the configuration comes from MDM, a local file, or a bootstrap server, use the [built-in browser](#built-in-browser) instead.

### Turn on Claude in Chrome

1. In **Organization settings** on claude.ai, open the **Claude in Chrome** page and turn on the **Enable for your team** switch.
2. On the same page, choose whether Claude in Chrome works on every site except the ones you block, or only on the sites you allow. Then add sites with the **Add websites** button. These site permissions are the same ones the built-in browser uses for your organization.
3. If any device runs a version before Claude Desktop 20.24353.0, go to the **Connectors** page under **Desktop 3P** and keep the **Allow local MCP servers** switch on. While that switch is off, those versions don't connect to Claude in Chrome.

In Claude Desktop 20.24353.0 or later, **Allow local MCP servers** doesn't affect Claude in Chrome. If you rely on that switch to keep Claude in Chrome off, turn off **Enable for your team** before your devices update.

### Set up Claude in Chrome on a device

Users install [Claude in Chrome](https://claude.com/chrome) from the Chrome Web Store in Google Chrome or Microsoft Edge on macOS or Windows, or you deploy the extension to them with Chrome's management policies, as described under [Permissions required to install Claude in Chrome](https://support.claude.com/en/articles/12012173-get-started-with-claude-in-chrome).

Each user signs in to the extension with the same work account they use in Claude Desktop. Claude Desktop then connects to the extension automatically, and Claude can use that browser in the user's tasks and Code sessions.

On Windows, Claude Desktop connects to the extension through a native messaging host that it registers for each user. If the browser policy `NativeMessagingUserLevelHosts` is disabled, as it is in Microsoft's security baseline for Edge, the browser ignores that host, and Claude can't use the browser. To allow the connection, enable the policy, which also lets the browser use other programs' per-user hosts.

### Site approvals in Claude in Chrome

Outside **Auto mode** and bypass permissions mode, Claude asks the user to approve each site. In Claude Desktop 19.28495.1 or later, a task in **Auto mode** uses most sites without that question, as a Code session does. In every mode, Claude asks before each action on a site that Anthropic rates as high-risk, and can't use a site that you block.

In Claude Desktop 20.24353.0 or later, in a task in [**Skip all approvals**](/docs/third-party/claude-desktop/configuration#tasks-that-skip-all-approvals), Claude uses most sites without asking the user. Claude Desktop 20.10192.0 to 20.12914.0 does so if both of these are true:

* [`autoModeEnabled`](/docs/third-party/claude-desktop/configuration#automodeenabled) is `true`
* The task's model [supports Auto mode](https://code.claude.com/docs/en/permission-modes#eliminate-prompts-with-auto-mode)

Otherwise, Claude asks in such a task in those versions until February 16, 2027, when Claude Code's built-in safety check [ends for all organizations](/docs/third-party/claude-desktop/gateway-auto-mode#keep-auto-mode-working-after-the-built-in-safety-check-ends). After that date, Claude uses most sites without asking. In Claude Desktop 20.3155, Claude asks unless the user turns on **Skip all approvals in Chrome**.

To keep the question for every site, turn off **Allow Auto mode** and turn on **Disable bypass permissions mode** on the **Capabilities** page, and in any [permission policy](/docs/third-party/claude-desktop/admin-console#per-group-permission-policies) that sets them. The safety classifier then no longer reviews Claude's actions on a site.

## Built-in browser

When the built-in browser is on, tasks and Code sessions show a **Browser** pane where users can open and sign in to any site. Except in an [SSH remote session](/docs/third-party/claude-desktop/ssh-remote-sessions) or a Code session in Windows Subsystem for Linux (WSL), Claude can use the pane to open pages, read them, click, type, fill in forms, take screenshots, and run JavaScript on a page.

### Turn on the built-in browser

The built-in browser is off by default. If you manage the app from the Enterprise Admin Console, [turn the browser on from the console](#manage-the-built-in-browser-from-the-enterprise-admin-console) instead of with these steps.

**1. Set the key**

Set [`builtinBrowserEnabled`](/docs/third-party/claude-desktop/configuration#builtinbrowserenabled) to `true` in your managed configuration. In the [in-app configuration window](/docs/third-party/claude-desktop/in-app-configuration), the setting is under **Built-in browser** in the **Capabilities** section.

If your devices use a [bootstrap server](/docs/third-party/claude-desktop/bootstrap), set the key in the configuration the server returns, because a value set only on the device leaves the browser off.

**2. Allow the safety check host**

Allow `releases.claude.com` through your firewall for the [site safety check](#site-safety-check). If the app can't complete a check, users can keep browsing the site, but Claude can't read or act on it.

**3. Set limits, then restart the app**

Check [when Claude acts on a site without asking](#site-approvals-and-protections-in-the-built-in-browser), and [restrict sites](#restrict-which-sites-claude-can-open) if you need to. The browser turns on after Claude Desktop restarts.

### Site approvals and protections in the built-in browser

The session's permission mode decides whether Claude Desktop asks before Claude acts on a site:

* **Auto mode or bypass permissions mode, in a task or a Code session on the device**: Claude opens, reads, and acts on a site without a question, including pages behind the user's sign-in. [Turn Auto mode on or off](/docs/third-party/claude-desktop/auto-mode#turn-auto-mode-on-or-off) says when a new Code session starts in **Auto mode**. Before Claude Desktop 19.28495.1, Claude Desktop asks in these two modes too
* **Any other mode**: Claude Desktop asks the user to approve the site. After a user approves a site, Claude can read and interact with its pages as the user sees them, including pages behind the user's sign-in on that site.
  * **Allow once** covers that page
  * **Always allow** saves the site on the device until the user revokes it in **Settings**
  * **Allow for this session** covers the site in that session for up to 24 hours. In Claude Desktop 19.28495.1 or later, in a Code session on the device, the question about most sites offers this choice in place of **Allow once**. Where [`mcpPersistentAlwaysAllowEnabled`](/docs/third-party/claude-desktop/configuration#mcppersistentalwaysallowenabled) is `false`, the question about a site offers **Allow once**

In **Auto mode** and bypass permissions mode, Claude Desktop still asks about these sites:

* **Financial sites**: a site on Anthropic's list of financial sites
* **Flagged sites**: a site that the [site safety check](#site-safety-check) flags for confirmation, unless you list the site in `builtinBrowserAllowedDomains` under the `block` policy
* **Private network**: a site on your private network, with [some exceptions](#flagged-sites-and-private-networks)

To limit the sites that Claude opens without a question, [restrict which sites Claude can open](#restrict-which-sites-claude-can-open). To keep the question for every site, set [`autoModeEnabled`](/docs/third-party/claude-desktop/configuration#automodeenabled) to `false` and [`disableBypassPermissionsMode`](/docs/third-party/claude-desktop/configuration#disablebypasspermissionsmode) to `true`. With `autoModeEnabled` at `false`, the safety classifier no longer reviews Claude's actions on a site.

In tasks and Code sessions, Claude Desktop keeps the password, one-time code, card, and Social Security number fields that it recognizes out of Claude's screenshots and page reads. In a Code session, Claude still sees these fields on a `localhost` page and in a local file. Requires Claude Desktop 6.28899.2 or later in tasks. Requires Claude Desktop 18.35363.0 or later in Code sessions. A script that Claude runs on a page can still read such a field.

Where [**Auto mode**](/docs/third-party/claude-desktop/configuration#automodeenabled) is available, its safety classifier reviews actions such as clicks, drags, and typing on a site, and can block them. The permission mode changes this review:

* **In bypass permissions mode**: in Claude Desktop 20.24353.0 or later, Claude's actions on a site run without a review. Claude Desktop doesn't ask for the user's approval in place of the review, even where Auto mode is turned off. To remove bypass permissions mode, set [`disableBypassPermissionsMode`](/docs/third-party/claude-desktop/configuration#disablebypasspermissionsmode) to `true`. Earlier versions stop reviewing these actions when Claude Code's built-in safety check [ends](/docs/third-party/claude-desktop/gateway-auto-mode#keep-auto-mode-working-after-the-built-in-safety-check-ends).
* **In Manual, Accept edits, and Auto mode**: after the built-in safety check ends, where Auto mode is available, [your model provider does the review](/docs/third-party/claude-desktop/gateway-auto-mode). An action that doesn't get a review waits for the user's approval or doesn't run.

  If [`builtinBrowserDefaultDomainPolicy`](/docs/third-party/claude-desktop/configuration#builtinbrowserdefaultdomainpolicy) is `block`, some actions in **Manual** and **Accept edits** mode can run without a review on the sites listed in [`builtinBrowserAllowedDomains`](/docs/third-party/claude-desktop/configuration#builtinbrowseralloweddomains).

Pages load directly from the user's device, so your network's proxy, firewall, and DNS filtering apply to them. Sign-ins and cookies from the pane stay in the app's own browser storage on the device, separate from the user's other browsers. Tasks keep them until the user clicks **Clear browsing data** in the pane's menu.

In Claude Desktop 20.10192.0 or later, **Keep cookies** in the pane's menu is **Shared** by default for Code sessions. Code sessions then use the same saved sign-ins and cookies as tasks, and keep them after the app quits. A user who signed in to a website in a task is also signed in to that website in Code, and the other way round. Users can select another value:

* **Per session**: each Code session keeps its own sign-ins and cookies
* **Until quit**: the app clears the sign-ins and cookies of Code sessions when it quits. This value is the default in a [HIPAA-ready](https://support.claude.com/en/articles/13296973-hipaa-ready-enterprise-plans) organization on the [Enterprise Admin Console](/docs/third-party/claude-desktop/admin-console). Before Claude Desktop 20.10192.0, it is the default for every user.

In Claude Desktop 20.3155.0 or later, the app also keeps the following on the device, encrypted, except in a [HIPAA-ready](https://support.claude.com/en/articles/13296973-hipaa-ready-enterprise-plans) organization on the [Enterprise Admin Console](/docs/third-party/claude-desktop/admin-console):

* **Open tabs of a Code session**: the tabs come back when the user opens the session's pane again within 7 days. The app keeps them under the default **Keep cookies** setting, but not after the user selects **Until quit**.
* **Visited addresses**: while **Keep cookies** is **Shared**, the address box in **Code** suggests pages that the user visited in the last 30 days. If [`codeSessionRetentionDays`](/docs/third-party/claude-desktop/configuration#codesessionretentiondays) is shorter, the app deletes the addresses after that period.

The app deletes the saved tabs and addresses after you turn off the built-in browser. When a user signs out of Claude Desktop, and the app can't tell from the sign-in who the user is, for example with AWS SSO or an API key, the app deletes the saved tabs and addresses, and also the sign-ins and cookies from the pane.

### Secure sign-in form and CAPTCHA card

In Claude Desktop 20.3155.0 or later, Claude can show these in a task when a site needs the user:

* **[Secure sign-in form](/docs/cowork/built-in-browser#secure-sign-in-form)**: the user types a password or a one-time code for the site in the form, and Claude Desktop enters it on the site. The form is designed to keep what the user types out of the conversation with Claude, but it doesn't remove every risk: if a site shows what the user entered, Claude may be able to read it. Claude Desktop holds what the user types only in memory, and doesn't send it to Anthropic.
* **CAPTCHA card**: the card names the site that asks whether the user is human. The user selects **Go to the page** to complete the check, or **Dismiss** to have Claude leave the check alone.

The secure sign-in form needs Claude Desktop on macOS or Windows, and doesn't appear on every site. Where [`projectCoordinatorEnabled`](/docs/third-party/claude-desktop/configuration#projectcoordinatorenabled) is `true`, the form also doesn't appear in tasks that belong to a project. When the form doesn't appear, users sign in on the site in the **Browser** pane.

Neither the form nor the card has a setting of its own. Both come with the built-in browser. If Claude in Chrome is on too, Claude can also show the secure sign-in form for a site in the user's own browser, once the user's extension is a version that supports the form.

### Let Claude find sign-in codes

In Claude Desktop 20.10192.0 or later, you can let Claude look for a one-time sign-in code in the user's connected apps, such as email, and offer the code on the [secure sign-in form](#secure-sign-in-form-and-captcha-card). To turn this on, set [`builtinBrowserSignInCodesEnabled`](/docs/third-party/claude-desktop/configuration#builtinbrowsersignincodesenabled) to `true` beside `builtinBrowserEnabled`. Update your devices first, because an [earlier version doesn't recognize the key](/docs/third-party/claude-desktop/mdm#keys-that-an-earlier-version-does-not-recognize). If you use the Enterprise Admin Console, don't set the key. [Turn on the built-in browser](#manage-the-built-in-browser-from-the-enterprise-admin-console), and then turn on the **One-time sign-in codes** switch in the same section.

* **What the user does**: the form names where Claude found the code. The user selects **Fill in** to use the code, or **Type it instead**.
* **Where the code goes**: a code that Claude finds is part of the conversation, so the code goes to your inference provider and stays in the conversation's history on the device.
* **Where Claude offers no code**: on the sites of banks and payment services that Claude Desktop recognizes, on the sign-in pages of Google, Apple, Microsoft, Okta, Auth0, and GitHub, and in scheduled runs

### Let users import cookies from another browser

In Claude Desktop 20.12914.0 or later, you can let users copy cookies from Chrome, Edge, Brave, or Firefox into the built-in browser, so that websites open already signed in. To turn this on, set [`builtinBrowserDataImportEnabled`](/docs/third-party/claude-desktop/configuration#builtinbrowserdataimportenabled) to `true` beside `builtinBrowserEnabled`. The key is off until you set it, and isn't available in organizations managed from the [Enterprise Admin Console](/docs/third-party/claude-desktop/admin-console).

* **What the user does**: the user selects **Import cookies…** in the pane's menu, and chooses the browser and the websites. Every website is selected at first, also banks and email. From Chrome, Edge, and Brave, the websites' local storage is copied too, because some sites keep sign-ins there. On Windows, only Firefox's cookies can be imported.
* **What Claude can then do**: use those websites as the signed-in user, under your [site policy](#restrict-which-sites-claude-can-open) and the site safety check. A sign-in to your single sign-on can come along and open your other websites too. Sign-ins that would end when the other browser closes last 30 days here.
* **If you turn the key off later**: cookies that users imported stay until they expire or the user clicks **Clear browsing data**

### Restrict which sites Claude can open

[`builtinBrowserDefaultDomainPolicy`](/docs/third-party/claude-desktop/configuration#builtinbrowserdefaultdomainpolicy) decides whether Claude can open every site except the ones you block, or only the sites you allow. Under either value, a site that Anthropic's [site safety check](#site-safety-check) blocks stays blocked to Claude, even when `builtinBrowserAllowedDomains` lists it. The site policy and its lists don't apply to `localhost` or other loopback addresses.

| Value | Behavior |
| - | - |
| Unset or `allow` | Claude can open every site except the entries in [`builtinBrowserBlockedDomains`](/docs/third-party/claude-desktop/configuration#builtinbrowserblockeddomains) |
| `block` | Claude can open only the entries in [`builtinBrowserAllowedDomains`](/docs/third-party/claude-desktop/configuration#builtinbrowseralloweddomains), except the sites that `builtinBrowserBlockedDomains` lists |

This configuration lets Claude open only a documentation site and a wiki:

```json theme={null}
{
  "builtinBrowserEnabled": true,
  "builtinBrowserDefaultDomainPolicy": "block",
  "builtinBrowserAllowedDomains": ["docs.example.com", "wiki.example.com", "*.wiki.example.com"]
}
```

A [bootstrap server](/docs/third-party/claude-desktop/bootstrap) and the Linux managed file use this JSON. For a macOS profile or the Windows registry, see [Value types](/docs/third-party/claude-desktop/configuration-format#value-types).

To keep the default `allow` policy and block specific sites instead, list them in `builtinBrowserBlockedDomains`, for example `["example.com", "*.example.org"]`.

Write the lists by these rules:

* **Embedded pages**: if you use `block`, also list the sites that your allowed sites embed in a frame, such as a video player or a sign-in form, because a frame loads only from a site the policy allows
* **Images, styles, scripts, and data**: in Claude Desktop 20.3155.0 or later, a page in the pane loads these from any site that `builtinBrowserBlockedDomains` doesn't list, and the page's scripts can also send data to any such site. To limit both to hosts that you name, list the hosts in [`allowedEgressHosts`](/docs/third-party/claude-desktop/configuration#allowedegresshosts). Under `block` in Claude Desktop 20.12914.0 or later, the sites that you allow then also stay open for both. Under the `allow` policy, and in earlier versions under `block` too, that list also limits the sites that Claude can open. In every case, it opens each listed host to Claude's shell commands and Web Fetch. Before Claude Desktop 20.3155.0, `block` loads images, styles, scripts, and data only from sites the policy allows, so also list the hosts that serve them in `builtinBrowserAllowedDomains` until your devices update
* **A site on both lists**: in Claude Desktop 19.9903.0 and later, a site in `builtinBrowserBlockedDomains` also stays blocked under `block`, even when an entry in `builtinBrowserAllowedDomains` covers it
* **Subdomains**: a hostname entry also covers its `www.` form but no other subdomain, and a `*.` wildcard covers every subdomain but not the bare domain
* **Public suffixes**: in `builtinBrowserAllowedDomains`, the app ignores a wildcard on a public suffix, such as `*.co.uk` or `*.github.io`, so list each site by its own hostname. The [configuration reference](/docs/third-party/claude-desktop/configuration#builtinbrowseralloweddomains) lists the full entry format.

The site policy restricts Claude, not the user. A user can still type a blocked site's address and open the page. The pane then shows the banner "This site is blocked by your organization's policy" and Claude's tools stay off on that page. Under `block`, frames on that page load only from the page's own site and from sites the policy allows, so parts of the page can be missing.

If [`allowedEgressHosts`](/docs/third-party/claude-desktop/configuration#allowedegresshosts) lists specific hosts, it also limits the built-in browser. Under the default `allow` policy, Claude can open only sites on that list. Under `block`, in Claude Desktop 20.12914.0 or later, Claude can open every site in `builtinBrowserAllowedDomains`, even one that `allowedEgressHosts` leaves out. In earlier versions, a site must be on both lists. So before your devices update, remove each site that Claude must not open from `builtinBrowserAllowedDomains`, or add it to `builtinBrowserBlockedDomains`. The list also limits what pages load and send, as the rule on images, styles, scripts, and data above says. A link, button, form, or script on an allowed page can still reach a site you've blocked. That includes a site that `allowedEgressHosts` leaves out. Claude Desktop doesn't check some connections that a page's scripts open, so enforce the limit at your firewall or proxy too. Entries that are [objects](/docs/third-party/claude-desktop/web-tools#open-public-pages-or-package-sites) don't count here: if every entry is an object, the list doesn't limit the built-in browser. To have such a list allow no site, also add the entry `"none.invalid"`. Under `block` in Claude Desktop 20.12914.0 or later, that entry doesn't close the sites in `builtinBrowserAllowedDomains`, so also empty that list. On a [Claude apps gateway](https://code.claude.com/docs/en/claude-apps-gateway), and before Claude Desktop 19.28495.0, use the key's [earlier name](/docs/third-party/claude-desktop/configuration#earlier-names-of-six-keys), `coworkEgressAllowedHosts`, because an earlier version of Claude Desktop ignores the newer name and then doesn't limit the browser to your hosts.

#### Flagged sites and private networks

The site policy also governs sites that the site safety check flags for confirmation rather than blocks. Under the default `allow` policy, Claude asks the user before each of its actions on such a site. Under `block`, listing the site in `builtinBrowserAllowedDomains` lets Claude work with it without asking before each action.

For a site on your private network, Claude Desktop still asks before each action, with these exceptions:

* **Allowed sites**: unless [`mcpPersistentAlwaysAllowEnabled`](/docs/third-party/claude-desktop/configuration#mcppersistentalwaysallowenabled) is `false`, the user can stop these questions for that site, in Code sessions and in tasks that aren't threads of a project with a project chat, by adding the site under **Allowed sites** in **Settings > Desktop app** or **Settings > Code**.
* **Threads of a project with a [project chat](/docs/third-party/claude-desktop/data-storage#project-chats)**: in Claude Desktop 20.12914.0 or later, the user can choose **Allow for this session** for a site with a private IPv4 address, a single-label name, or a name that ends in `.local`, `.lan`, `.intranet`, or `.home.arpa`. Claude then uses that site in that thread without asking for up to 24 hours or until the app quits, also while nobody is there. Claude still asks before it runs a script that it wrote there, and on a page that embeds another site. This isn't offered where `mcpPersistentAlwaysAllowEnabled` is `false`.
* **Code sessions**: in Claude Desktop 19.28495.1 or later, a Code session on the device also stops asking about a site on your private network in two cases: after the user selects **Allow for this session**, and in bypass permissions mode. Both cases need an address that is a private IPv4 address, a single-label name such as `wiki`, or a name with an ending for local networks, such as `.local`, `.internal`, `.lan`, or `.intranet`. Neither case counts where `mcpPersistentAlwaysAllowEnabled` is `false`.
* **Always allow on the question**: in Claude Desktop 20.12914.0 or later, the question in a Code session on the device also offers **Always allow** for a site that has a public-looking name but leads only to private addresses, such as `staging.example.com`. After the user confirms the choice in a second window, Claude reads, clicks, and types on that site in Code sessions without asking, and in **Auto mode** also runs scripts there. The choice isn't offered, and an earlier choice doesn't count, where `mcpPersistentAlwaysAllowEnabled` or `autoModeEnabled` is `false`. It might not be available in organizations managed from the [Enterprise Admin Console](/docs/third-party/claude-desktop/admin-console).

In a scheduled task's run, only the exception for a Code session in bypass permissions mode applies, and only after the user starts the run with **Run now**, sends it a message, or answers any of its prompts.

### Manage the built-in browser from the Enterprise Admin Console

If you manage the app from the [Enterprise Admin Console](/docs/third-party/claude-desktop/admin-console), you control the built-in browser from the console instead of with configuration keys:

1. In **Organization settings** on claude.ai, open the **Capabilities** page in the **Desktop 3P** section.
2. Under **Built-in browser**, turn on the **Allow the built-in browser** switch. The change takes effect when users restart Claude Desktop.
3. Allow `releases.claude.com` through your firewall for the [site safety check](#site-safety-check).
4. Under **Browser site permissions**, click **Manage site permissions** to choose whether Claude can act on every site except the ones you block, or only on the sites you allow, and add those sites in the same dialog. These are the same site permissions [Claude in Chrome](#claude-in-chrome) uses, and changes to them apply without a restart.

If Claude can act only on the sites you allow, review those sites before your devices update to Claude Desktop 20.12914.0 or later. From that version on, Claude can open them in the built-in browser even if your allowed egress hosts leave them out.

### File uploads from Code sessions

In Claude Desktop 19.39161.0 or later, Claude can upload a file from the device to a page in the built-in browser during a local Code session. If you use the Enterprise Admin Console, uploads might not be available to your users.

> [!WARNING]
>
> In **Auto mode** and bypass permissions mode, most uploads from the session's folders go ahead without the user's approval. In these modes, an upload from outside those folders needs the user's approval unless the safety classifier reviewed and allowed it.
>
> In every permission mode, most uploads from the session's folders to a `localhost` page go ahead without the user's approval.

You can limit uploads in these ways:

* **Which files**: set [`allowedWorkspaceFolders`](/docs/third-party/claude-desktop/configuration#allowedworkspacefolders). Claude Desktop then refuses a file that is outside both the listed folders and the session's own folder, in every permission mode
* **Which sites**: [restrict which sites Claude can open](#restrict-which-sites-claude-can-open). The site lists don't limit uploads to `localhost`

## Site safety check

Claude in Chrome checks website addresses against Anthropic's site safety list, and the built-in browser checks public website addresses against that list. Anthropic retains basic Claude in Chrome safety check logs, containing the user's account ID, IP address, timestamp of the request, and their OS/Chrome version. These logs contain no URL, page content, or prompt content. For the built-in browser, the account ID is empty unless your organization uses the Enterprise Admin Console, because only a console-managed app sends the check as a signed-in user.

In Claude Desktop 20.24353.0 or later, the built-in browser doesn't send a site's address for the check if the site's name has no public domain, such as `wiki.acme.corp`, or if the device finds the site only at private IP addresses. The built-in browser does send the address of an internal site under a public domain, such as `wiki.example.com`, if the name has a public IP address or if the device can't look the name up, for example because the VPN is off or only your proxy knows the name.

When a checked site is on Anthropic's site safety list, Anthropic also records the site's host name, its category on the list, whether the check was sent as a signed-in user, and the time. That record contains no account ID, organization ID, or IP address.