# Built-in connectors
Source: https://claude.com/docs/third-party/claude-desktop/built-in-connectors

MCP servers bundled inside Claude Desktop on 3P: which servers ship in the app, how built-in entries work, and where each one is documented

Claude Desktop ships copies of some MCP servers inside the app itself. A built-in server runs as a local process on the user's device and calls the data provider from the device, so no data or tokens pass through Anthropic's infrastructure. There is nothing to install or host on your side: a [`managedMcpServers`](/docs/third-party/claude-desktop/configuration#managedmcpservers) entry activates the server, and the app runs it.

What Claude reads becomes part of the conversation, which goes to your inference provider. See [Data handling by provider](/docs/third-party/claude-desktop/overview#data-handling-by-provider).

A built-in entry names the bundled server in a `server` field, in place of the `url`, `transport`, or `command` fields that remote and stdio entries use. An entry that mixes `server` with any remote or stdio field is rejected.

## Available servers

| Server | `server` value | What Claude can reach | Setup guide |
| - | - | - | - |
| Microsoft 365 | `microsoft365` | Outlook mail and calendar, OneDrive, SharePoint, and Teams, through Microsoft Graph | [Connect to Microsoft 365, local connector](/docs/third-party/claude-desktop/connectors-m365-local) |
| Web search | `websearch` | Web search through Brave, Tavily, Exa, or a search endpoint you host | [Built-in web search](/docs/third-party/claude-desktop/web-tools#built-in-web-search) |
| GitHub | `github` | Repositories, issues, pull requests, and other GitHub data, on github.com or GitHub Enterprise Server | [Connect to GitHub, local connector](/docs/third-party/claude-desktop/connectors-github#local-connector) |

> [!NOTE]
>
> In the in-app configuration window, the **Add server** menu lists built-in servers separately from remote templates. A remote template (Box, or the Microsoft 365 remote connector) only pre-fills the form for a server that runs outside the app.

## How built-in servers behave

All built-in servers work the same way:

* **Managed configuration only.** A built-in server activates only from a `managedMcpServers` entry. Users cannot add one themselves and cannot remove one you deploy.
* **Sign-in on the device.** Where the server needs user credentials (Microsoft 365 and GitHub), the user signs in from the app, and tokens are stored encrypted on the device. If users sign in to GitHub with [GitHub CLI](/docs/third-party/claude-desktop/connectors-github#sign-in-with-github-cli), GitHub CLI keeps the token instead. **Disconnect** in connector settings signs the user out of the connector, but not out of GitHub CLI. The web search server has no user sign-in, so you [supply the search key with a helper script](/docs/third-party/claude-desktop/web-tools#built-in-web-search).
* **Versioned with the app.** Each built-in server requires a Claude Desktop version that includes it. On older versions, the server is missing from the **Add server** menu, **Test this connection** reports that it is not included, and a deployed entry is dropped. The fix is to upgrade Claude Desktop.

### Approvals for built-in tools

Each entry accepts the same per-tool [`toolPolicy`](/docs/third-party/claude-desktop/configuration#managedmcpservers) as any managed server:

* **No policy**: Claude asks the user before each call to a built-in write tool, except [in a task in Auto mode](#write-tools-in-auto-mode) and, for most Microsoft 365 write tools in Claude Desktop 20.12914.0 or later, in a Code session in Auto mode or bypass permissions mode. In Claude Desktop 19.28495.1 or later, the prompt in a task or a chat can also offer **Allow for this task**, which covers that tool until the user archives or deletes the task or quits Claude Desktop. In Claude Desktop 20.24353.0 or later, that approval can still apply after the user quits and reopens the app, for up to four hours after the user gave it, unless [`mcpPersistentAlwaysAllowEnabled`](/docs/third-party/claude-desktop/configuration#mcppersistentalwaysallowenabled) is `false`. In Claude Desktop 20.3155.0 or later, Claude uses the Microsoft 365 connector's read-only tools [without asking the user](/docs/third-party/claude-desktop/configuration#read-only-tools-that-run-without-a-prompt) in the Claude tab. In Claude Desktop 20.12914.0 or later, [approvals for most Microsoft 365 write tools can last longer](/docs/third-party/claude-desktop/connectors-m365-local-permissions#approvals-that-last-for-write-tools).
* **`"ask"`**: Claude asks before every call to the tool.
* **`"allow"` for `"*"` or a wildcard**: a wildcard such as `outlook_*` doesn't cover any write tool that asks by default. `"*"` covers those tools except a small set of irreversible GitHub actions, such as merging a pull request, and the Microsoft 365 tools that send mail, post in Teams, or create or change an event. To have Claude use one of those without asking, set `"allow"` under the tool's exact name, as the [GitHub](/docs/third-party/claude-desktop/connectors-github#approvals-for-github-write-tools) and [Microsoft 365](/docs/third-party/claude-desktop/connectors-m365-local-permissions#approvals-for-send-tools) pages describe.

### Write tools in Auto mode

In Claude Desktop 19.39161.1 or later, when a task runs in [Auto mode](/docs/third-party/claude-desktop/configuration#automodeenabled), the safety classifier decides whether each call to a built-in write tool goes ahead, and the user sees no prompt. In Claude Desktop 20.12914.0 or later, this also applies to most Microsoft 365 write tools in a Code session in Auto mode, which is the mode that new Code sessions start in by default. The classifier also decides in a scheduled task's run in the Claude tab, on calls that the task's subagents make, and on the irreversible GitHub actions, such as merging a pull request. Versions before 19.39161.0 ask the user before each call in Auto mode too.

To have Claude ask the user before every call to a tool in Auto mode, set that tool to `"ask"` in `toolPolicy` before devices update. If `toolPolicy` has no entry that covers the tool, Claude still asks the user in Auto mode in these cases:

* The call is to a GitHub tool in a Code session, including a scheduled task's run in the Code tab. Before Claude Desktop 20.12914.0, Claude also asks before calls to Microsoft 365 write tools in a Code session.
* In Claude Desktop 20.12914.0 or later, the user set the tool to [**Always ask**](/docs/third-party/claude-desktop/configuration#tools-with-no-policy-entry).
* The tool is one of the eleven [Microsoft 365 tools that ask in Auto mode](/docs/third-party/claude-desktop/connectors-m365-local-permissions#grant-write-scopes).

Claude Desktop [refuses a mod's own calls](/docs/third-party/claude-desktop/code-mods#tool-calls-that-a-mod-makes) to built-in write tools in Auto mode too, unless `toolPolicy` allows the tool.