# Chat in Claude Desktop on 3P
Source: https://claude.com/docs/third-party/claude-desktop/chat

What Chat can and cannot do in Claude Desktop on 3P, and how to configure it

> [!NOTE]
>
> [Unified Claude](/docs/third-party/claude-desktop/unified-claude) is [on by default](/docs/third-party/claude-desktop/unified-claude#enabling-unified-claude) in current versions of Claude Desktop, and tasks are on with it, even where `coworkTabEnabled` is `false`. With Unified Claude on, a message sent from the home screen starts a task. On [some devices with an earlier version](/docs/third-party/claude-desktop/unified-claude#what-users-see-with-unified-claude) of Claude Desktop, the message starts a Chat conversation instead.

Chat in Claude Desktop on third-party (3P) is a conversational surface for quick questions and drafting. Unlike [tasks](/docs/cowork/overview) and [Code](/docs/third-party/claude-desktop/code) sessions, which have access to folders you grant and a code-execution environment, a Chat conversation gives Claude a deliberately small set of tools. Claude can use what [What a Chat conversation can reach](#what-a-chat-conversation-can-reach) lists, and nothing else on the machine.

Chat conversations run against your configured inference provider, and their history is stored on the user's device. What Claude reads becomes part of the conversation, which goes to your inference provider. See [Data handling by provider](/docs/third-party/claude-desktop/overview#data-handling-by-provider). Nothing is synced to a server, and there is no server-side index of past conversations. See [User identity and local data](/docs/third-party/claude-desktop/data-storage#chat-conversations) for exactly what is written where and what can leave the device.

## What a Chat conversation can reach

| Capability | Scope |
| - | - |
| Web search | Same options as tasks and Code sessions, and the same approval rules as tasks; depends on your provider or a configured search server. See [Web search](/docs/third-party/claude-desktop/web-tools#web-search). |
| Web fetch | Runs in the app on the device, never inside a sandbox. Every fetch is checked against `allowedEgressHosts`; with no allowlist configured, fetch is disabled. If you [route Web Fetch through your own MCP server](/docs/third-party/claude-desktop/web-tools#route-web-fetch-through-your-own-mcp-server), that server fetches instead and the allowlist doesn't apply. See [Web fetch](/docs/third-party/claude-desktop/web-tools#web-fetch). |
| Attached files | Read-only access to files the user attaches to the conversation. |
| Memory | For a conversation inside a project, that project's [memory](/docs/third-party/claude-desktop/data-storage#memory): Claude can read, add to, and update the notes that chats and tasks in that project share. In Claude Desktop 20.3155.0 or later, Claude can also read, add to, and update the user's memory in a conversation outside a project, and tasks outside a project share those notes. In Claude Desktop 20.10192.0 or later, projects [share memory](/docs/third-party/claude-desktop/data-storage#project-memory) by default: Claude can also read, but not change, the user's memory in a conversation inside a project, and the projects' memory in a conversation outside a project. In Claude Desktop 20.12914.0 or later, Claude can also delete a note that it can update, when the user asks it to [forget something](/docs/third-party/claude-desktop/data-storage#memory-controls-for-users). Not used while memory is paused, though a conversation that is already open [doesn't always stop at once](/docs/third-party/claude-desktop/data-storage#memory-controls-for-users). In Claude Desktop 20.24353.0 or later, a conversation that begins during a pause uses memory once the user turns memory back on. Not used for conversations outside a project before Claude Desktop 20.3155.0 or in Claude for Government. |
| Project folders | For a conversation inside a project, read-only access to folders added to the project in Claude Desktop. Claude can list and read files in them. See [Project folders in Chat](#project-folders-in-chat). |
| Earlier chats and tasks | In Claude Desktop 19.56994.0 or later, Claude can search and read the user's other chats and tasks on the device without asking first. See [Access between chats and tasks](/docs/third-party/claude-desktop/data-storage#access-between-tasks), which also says how to turn this off. |
| Live artifacts, designs, and slide decks | Claude can make live artifacts (interactive pages) and, where you [turn on Design and Slides](/docs/third-party/claude-desktop/design-and-slides#turn-on-design-and-slides), designs and slide decks. In Claude Desktop 20.3155.0 or later, Claude can also list, read, and change those that other chats and tasks made on the device. See [Access between chats and tasks](/docs/third-party/claude-desktop/data-storage#access-between-tasks). |
| Scratch directory | A per-conversation working directory where Claude can create and edit files (documents, data files, HTML artifacts) and offer them to the user for download or preview. |
| Managed MCP servers | The servers you provision via [`managedMcpServers`](/docs/third-party/claude-desktop/configuration#managedmcpservers) are available in Chat with the same [tool permissions and approvals](/docs/third-party/claude-desktop/configuration#tool-permissions-for-managed-mcp-servers) as tasks. A plugin's [mod](/docs/third-party/claude-desktop/code-mods#what-a-mod-can-do-without-approval) can skip the prompt when it calls a tool that has no policy. The [built-in web search](/docs/third-party/claude-desktop/web-tools#built-in-web-search) runs without a prompt, and so do, in Claude Desktop 20.3155.0 or later, [some read-only tools](/docs/third-party/claude-desktop/configuration#read-only-tools-that-run-without-a-prompt). |
| Remote MCP servers in plugins | In a conversation that loads the plugin, Claude can use a remote MCP server that a marketplace plugin or a user-added plugin bundles. If the server requires OAuth sign-in, the user signs in first. See [Remote MCP servers in plugins](/docs/third-party/claude-desktop/plugin-mcp-servers). |
| Clarifying questions | Claude can present multiple-choice questions to the user (the `AskUserQuestion` tool). |
| Charts, diagrams, and question forms | Claude can draw them in the conversation. A drawing's frame can reach at most a few public library sites, each only if [`allowedEgressHosts`](/docs/third-party/claude-desktop/configuration#allowedegresshosts) allows the site. A click in a drawing can open a web link. See [Drawings and charts in conversations](/docs/third-party/claude-desktop/telemetry#drawings-and-charts-in-conversations). |
| Skills and plugin hooks | [User-created skills](/docs/third-party/claude-desktop/extensions#controlling-user-extensions) and skills from [organization plugins](/docs/third-party/claude-desktop/organization-plugins), [plugin marketplaces](/docs/third-party/claude-desktop/plugin-marketplaces), and [user-added plugins](/docs/third-party/claude-desktop/extensions#user-extensions) are available in Chat, including as slash commands. Hooks from those plugins also run in chats as they do in tasks, as described under [Plugin hooks](/docs/third-party/claude-desktop/hooks#plugin-hooks). Plugin sub-agents do not run in Chat, and a skill that runs scripts needs [advanced file analysis](#advanced-file-analysis). In Chat, skills require Claude Desktop 1.44121.4 or later, and plugin hooks require 1.52386.0 or later. |
| Code execution | When [advanced file analysis](#advanced-file-analysis) is on, Claude can additionally run code in a local sandbox against attached files and, inside a project, files in the project's folders. See [Sandbox network access](#sandbox-network-access). |

`disabledBuiltinTools` and `builtinToolPolicy` apply in Chat the same way they do in tasks and Code sessions, except that an entry for a web tool can [leave Code out, or cover Code alone](/docs/third-party/claude-desktop/web-tools#disabling-web-tools). For example, adding `"WebFetch"` removes web fetch from Chat conversations too, unless you [route Web Fetch through your own MCP server](/docs/third-party/claude-desktop/web-tools#route-web-fetch-through-your-own-mcp-server).

### Project folders in Chat

For a conversation inside a project, Claude can list and read files in folders added to the project in Claude Desktop, and can't change them.

* **Folders the user adds.** To have Claude read a folder, the user adds it to the project in Claude Desktop and starts a new conversation. For a folder that an [import](/docs/third-party/claude-desktop/import) put on the project, or that was on the project before Chat could read folders, the user adds it to the project again. For the steps, see [Make an imported project folder readable in Chat](/docs/third-party/claude-desktop/import#make-an-imported-project-folder-readable-in-chat).
* **Folders you allow.** If you set [`allowedWorkspaceFolders`](/docs/third-party/claude-desktop/configuration#allowedworkspacefolders), the list also limits which of a project's folders Claude reads.
* **Files the user adds.** In Claude Desktop 20.3155.0 or later, users can add files to a project on its page. The app keeps these files in a folder that it creates under `~/Claude/Projects/` and adds to the project. If you set `allowedWorkspaceFolders` and the list doesn't allow that folder, Claude Desktop 20.24353.0 or later keeps the files [in a folder on the list](/docs/third-party/claude-desktop/local-access#workspace-folder-allowlist).

## What a Chat conversation cannot do

Apart from reading [the folders added to a project](#project-folders-in-chat) and, in Claude Desktop 19.56994.0 or later, [the user's earlier chats and tasks](/docs/third-party/claude-desktop/data-storage#access-between-tasks), in a Chat conversation Claude cannot:

* **Read or write the filesystem** beyond the conversation's own uploads and scratch directories, its own transcript and saved tool results (read-only), the [memory](/docs/third-party/claude-desktop/data-storage#memory) that the conversation uses, and [live artifacts, designs, and slide decks](/docs/third-party/claude-desktop/data-storage#access-between-tasks), which Claude can change only with its artifact tools. The tool for requesting folder access is removed, and the app refuses folder grants to a Chat conversation even when requested through internal interfaces.
* **Run code on the host.** There is no shell access. With advanced file analysis off, the sandbox VM is never started for Chat; with it on, code runs only inside the sandbox described under [Advanced file analysis](#advanced-file-analysis), never on the host itself.
* **Run in auto mode.** Chat conversations always run in the default permission mode. Auto mode and other reduced-supervision modes are rejected for Chat regardless of `autoModeEnabled`.
* **Create or run scheduled tasks**, or list the ones that exist, before Claude Desktop 20.24353.0. In Claude Desktop 20.24353.0 or later, Claude can list them and, if the user approves each step, create, change, run, and delete them.
* **Escalate into an agentic session.** The tools that launch Code sessions or dispatch background agent tasks are removed. When a request needs capabilities Chat doesn't have, Claude says so and suggests starting a task instead.
* **Read Code sessions.** Claude can search and read the user's [earlier chats and tasks](/docs/third-party/claude-desktop/data-storage#access-between-tasks), but not Code sessions. Before Claude Desktop 19.56994.0, Claude can't read other chats and tasks either.

The app enforces these restrictions on Claude, not only in the UI. Some of them don't apply to a plugin that the conversation loads: its [hooks and mods](/docs/third-party/claude-desktop/data-storage#chat-conversations) run on the device as the user.

## Advanced file analysis

Without advanced file analysis, Chat can read attached files only in the formats Claude understands natively. With it, Claude can also run code against attachments and, inside a project, against files in [the project's folders](#project-folders-in-chat). This is useful for spreadsheets, PowerPoint files, and other formats that need parsing, and for inline data analysis on attached data.

On a device that can run Claude's virtual machine, [Unified Claude](/docs/third-party/claude-desktop/unified-claude) turns on advanced file analysis, even where [`chatAdvancedFileAnalysisEnabled`](#configuration) is `false`. Advanced file analysis uses the same shell tool as a task's sandbox, so adding `"Bash"` to `disabledBuiltinTools` disables it. Running it requires the sandbox VM bundle, which the app downloads from Anthropic unless you deployed the offline installer (see [Always required hosts](/docs/third-party/claude-desktop/firewall#always-required-hosts)).

The execution environment is intentionally narrower than a task's sandbox:

* Code runs in the same isolated local VM that tasks use, and each command runs independently. For Chat, the VM starts only on the first analysis call, or at the start of a turn with files attached.
* The only conversation data the sandbox sees is the conversation's attached files (read-only), its scratch directory (writable), its own transcript and saved tool results, such as connector results (read-only), and the memory that the conversation uses (read-only), plus read-only reference material bundled by the app. The sandbox sees no user folders except, for a conversation inside a project, [the project's folders](#project-folders-in-chat) (read-only), and no other sessions' working directories or transcripts. The conversation's own transcript and saved tool results can include text that Claude read from the user's [other chats and tasks](/docs/third-party/claude-desktop/data-storage#access-between-tasks).
* The sandbox doesn't see project folders in a conversation that starts while a rule for `"Read"`, `"Grep"`, or `"Glob"` is set in `disabledBuiltinTools`, in `builtinToolPolicy` with a value other than `"allow"`, or as a deny or ask rule in Claude Code's own managed settings on the device.

File content leaves the device by the same routes as the rest of the conversation, listed under [Chat conversations](/docs/third-party/claude-desktop/data-storage#chat-conversations).

### Sandbox network access

Commands that Claude runs in the advanced file analysis sandbox can reach the hosts in [`allowedEgressHosts`](/docs/third-party/claude-desktop/configuration#allowedegresshosts). A command-line tool that a [plugin](/docs/third-party/claude-desktop/extensions#controlling-user-extensions) adds to the sandbox can also reach the hosts that its plugin declares. Those hosts don't need to be in the list. If the list is unset or empty, no host is allowed for other commands.

* **Other hosts.** A web request to any other host gets a `403 Forbidden` response with the header `X-Proxy-Error: blocked-by-allowlist`. `pip install` reports this as `Tunnel connection failed: 403 Forbidden`.
* **Package installs.** Package managers contact their default index, so list its hosts. For pip, list `pypi.org` and `files.pythonhosted.org`. To open the sites of common package managers with one entry, see [Open public pages or package sites](/docs/third-party/claude-desktop/web-tools#open-public-pages-or-package-sites). To install from a private mirror, list its host. The command must name the mirror, for example with pip's `--index-url`.

> [!WARNING]
>
> By default, commands in the sandbox run without an approval prompt. A command can upload anything the sandbox can read to a listed host, and can run what it downloads from one. [Web fetch](/docs/third-party/claude-desktop/web-tools#web-fetch) in Chat uses the same list, so a host you list for web fetch is also open to sandbox commands, unless its entry [opens the host to web fetch alone](/docs/third-party/claude-desktop/web-tools#open-public-pages-or-package-sites). With `"*"` in the list, network filtering in the sandbox is off, so commands can reach any host.
>
> * **To have Claude ask before each command**, set `"Bash"` to `"ask"` in [`builtinToolPolicy`](/docs/third-party/claude-desktop/configuration#builtintoolpolicy). That policy also applies to tasks and Code sessions.
> * **To keep web fetch but turn off sandbox commands**, add `"Bash"` to [`disabledBuiltinTools`](/docs/third-party/claude-desktop/configuration#disabledbuiltintools). With that entry, Claude also can't run commands with its shell tool in tasks or Code sessions, including the tasks that users start from the [home screen](/docs/third-party/claude-desktop/unified-claude#what-users-see-with-unified-claude).

Sandbox network access requires Claude Desktop 2.42304.0 or later. After a device updates from an earlier version, commands can reach the listed hosts with no change to your configuration, in existing conversations too. If Claude says in an existing conversation that the sandbox has no network access, ask the user to start a new conversation.

## Configuration

[Unified Claude](/docs/third-party/claude-desktop/unified-claude) decides whether users have Chat:

* **Unified Claude is on** ([the default](/docs/third-party/claude-desktop/unified-claude#enabling-unified-claude)): chats and tasks are combined into one experience.
* **Unified Claude is off** ([`desktopHome`](/docs/third-party/claude-desktop/configuration#desktophome) is set to `off`): users don't have the Claude tab.

In both cases, Claude Desktop [ignores](/docs/third-party/claude-desktop/unified-claude#how-unified-claude-interacts-with-other-settings) `chatTabEnabled`, `chatAdvancedFileAnalysisEnabled`, and `coworkTabEnabled`.

Where `desktopHome` is unset and Unified Claude is off, for example in some earlier versions of Claude Desktop, these keys control Chat:

| Key | Default | Effect |
| - | - | - |
| [`chatTabEnabled`](/docs/third-party/claude-desktop/configuration#chattabenabled) | off | Makes Chat available. |
| `chatAdvancedFileAnalysisEnabled` | off | Allows code execution in the sandbox described under [Advanced file analysis](#advanced-file-analysis), on attached files and, inside a project, on files in the project's folders. Has no effect unless Chat is enabled. |

While `desktopHome` is unset and Unified Claude is off:

* The app refuses to start or continue a Chat conversation unless `chatTabEnabled` is `true`. This includes conversations created before an admin turned the key off.
* If a configuration leaves `chatTabEnabled`, `coworkTabEnabled`, and `isClaudeCodeForDesktopEnabled` all off, Claude Desktop ignores the `false` in `coworkTabEnabled` and shows a validation warning.