# Deploy Claude Desktop on 3P with the Claude API
Source: https://claude.com/docs/third-party/claude-desktop/claude-api

Configure Claude Desktop on 3P to send inference directly to Anthropic's Claude API instead of a cloud-provider-hosted Claude deployment

To use Anthropic's Claude API directly as the inference provider, set [`inferenceProvider`](/docs/third-party/claude-desktop/configuration#inferenceprovider) to `anthropic` and choose how users authenticate.

> [!NOTE]
>
> When `inferenceProvider` is `anthropic`, inference traffic goes to Anthropic's API endpoints rather than staying within your cloud provider. The data-residency and compliance statements on these pages do not apply to this option.

## Choose an authentication approach

Use one of these credentials:

* **Claude Console sign-in**: with neither a static key nor a credential helper configured, each user sees **Sign in with Claude Console** on first launch
* **Static API key**: set `inferenceAnthropicApiKey` in the managed configuration
* **[Credential helper](/docs/third-party/claude-desktop/credential-helper)**: where static keys aren't permitted, set [`inferenceCredentialHelper`](/docs/third-party/claude-desktop/configuration#inferencecredentialhelper) to an executable that fetches a short-lived credential at runtime

> [!WARNING]
>
> A static key is on every device, and any API key of a Console workspace can [access the files uploaded to that workspace](https://platform.claude.com/docs/en/build-with-claude/files). Create the key in a workspace that you use for nothing else.

[Code](/docs/third-party/claude-desktop/code) sessions also ask Anthropic for the Claude Code [server-managed settings](https://code.claude.com/docs/en/server-managed-settings) of the organization that owns the credential. See [Interaction with Claude Code's own managed settings](/docs/third-party/claude-desktop/code#interaction-with-claude-code%E2%80%99s-own-managed-settings) for how they combine with your Claude Desktop configuration.

In Claude Desktop 20.24353.0 or later, starting a task or chat in the Claude tab can also make the app ask Anthropic for the server-managed settings. The permission rules and hooks in those settings don't apply to tasks and chats. Once the app has the settings, new tasks and chats follow some variables in `env` that reduce Claude Code's telemetry to Anthropic. For example, with `DISABLE_TELEMETRY` set to `1`, your Claude Code metrics in Claude Console leave out those tasks and chats.

### Claude Console sign-in

The app opens the browser, and the user signs in and selects a Claude Console (API) organization. Usage is billed to that organization.

* **Hosts**: devices need to reach `api.anthropic.com`, `platform.claude.com`, `hcaptcha.com`, `*.hcaptcha.com`, and `challenges.cloudflare.com`. If users sign in to Claude Console with single sign-on, devices also need `api.workos.com`, `auth.workos.com`, and `sso.claude.com`.
* **Renewal**: the app keeps the sign-in encrypted on the device and renews it as needed, without creating an API key. About a month after a user signs in, the app asks them to sign in again.

Claude Desktop versions before 3.1623.0 created a personal API key in the Console organization when a user signed in with Claude Console, and the app doesn't delete those keys. A device that signed in that way and then updates to 3.1623.0 or later keeps using its key until you revoke the key in Claude Console or the user signs out. The device also stops using the key if you [set `enforceConsoleSignInOrgList` to `true`](#limit-claude-console-sign-in-to-your-organizations). The device's next sign-in creates no key.

## Configure the app

1. On an evaluation device, open the [in-app configuration window](/docs/third-party/claude-desktop/in-app-configuration#open-the-configuration-window) (**Developer > Configure Third-Party Inference…**).
2. In the **Connection** section, set **Inference provider** to **Claude API**.
3. Set **Credential kind** for the authentication approach that you chose:
   * **Claude Console sign-in**: select **Interactive sign-in**
   * **Static API key**: select **Static API key**, and enter the key in the **Claude API key** field
   * **Credential helper**: select **Helper script**, and enter the helper's full path
4. Click **Export** to produce a `.mobileconfig` (macOS) or `.reg` (Windows) file, and [deploy the file with MDM](/docs/third-party/claude-desktop/mdm).

### Configuration keys

[Entry labels](/docs/third-party/claude-desktop/configuration#entry-labels) says what each label means.

#### `inferenceAnthropicApiKey`

stringSince 1.8089.0

**Claude API key.** Key for the Claude API. To sign in with your browser or use a helper script instead, change Credential kind.

***

## Which devices offer the Claude API account sign-in

On a device with no Claude Desktop configuration, the standard sign-in screen in Claude Desktop 3.1623.1 or later also links to a screen titled **Use your Claude API account**. There a user can click **Sign in with Claude Console** or enter an API key, with no setup from you.

### Devices with a managed profile

Claude Desktop doesn't offer or accept the Claude API account sign-in on a device where an [MDM profile or registry policy](/docs/third-party/claude-desktop/mdm#4-deploy-the-configuration), or the [root-owned configuration file on Linux](/docs/third-party/claude-desktop/configuration-format#the-linux-configuration-file), manages the configuration. A profile takes effect at the app's next launch, and until then a running app can still offer and accept the sign-in.

To confirm that a profile manages a device's configuration, check that the [in-app configuration window](/docs/third-party/claude-desktop/in-app-configuration#open-the-configuration-window) (**Developer > Configure Third-Party Inference…**) opens read-only on that device. If the window is still editable, the profile doesn't manage the configuration, for example because it sets only [app-behavior keys](/docs/third-party/claude-desktop/mdm#update-keys-and-managed-precedence).

On Claude Desktop 4.16336.0 or later, to stop the Claude API account sign-in on devices that use standard Claude Desktop, set `deploymentMode` to `1p` in a managed profile, as described under [Restrict a device to one deployment mode](/docs/third-party/claude-desktop/mdm#restrict-a-device-to-one-deployment-mode).

### Earlier sign-ins under a profile

Under a profile that manages the configuration, the app ignores any configuration that an earlier Claude API account sign-in saved.

A profile can itself select the Claude API with no static key or credential helper. Users then [sign in with Claude Console](#claude-console-sign-in), and each selects the Console organization that their usage is billed to. A user who already signed in with Claude Console keeps that sign-in, and the Console organization they chose, until the app next asks them to sign in.

> [!NOTE]
>
> If the profile also sets `forceLoginOrgUUID`, [add the ID of each Console organization that you allow](#limit-claude-console-sign-in-to-your-organizations) to that key. To have the app refuse other Console organizations, also [set `enforceConsoleSignInOrgList`](#limit-claude-console-sign-in-to-your-organizations).

## Review of shell commands in Manual mode

In Claude Desktop 19.28495.1 or later, a session in the Claude tab in **Manual** mode asks the Claude API to review Claude's shell commands and the sub-agents that Claude starts, even where [`autoModeEnabled`](/docs/third-party/claude-desktop/configuration#automodeenabled) is `false`. That includes a scheduled task's runs, and a chat where [advanced file analysis](/docs/third-party/claude-desktop/chat#advanced-file-analysis) is on.

Each request of such a session describes the session, with details such as folder paths and a user name. A command that the review flags doesn't run, and nobody is asked. No Claude Desktop setting turns this review off.

## Limit Claude Console sign-in to your organizations

[`forceLoginOrgUUID`](/docs/third-party/claude-desktop/admin-console-sign-in#allow-only-your-organization-with-mdm) alone doesn't limit **Sign in with Claude Console**. If a user selects a Claude Console organization that the key leaves out, Claude Desktop 4.16336.0 or later records a warning in `main.log` and still uses the sign-in.

To have Claude Desktop 5.11492.0 or later refuse that sign-in:

1. Update each device. Earlier versions ignore `enforceConsoleSignInOrgList`, and on Linux they treat it as an error in [`managed-settings.json`](/docs/third-party/claude-desktop/configuration-format#the-linux-configuration-file).
2. For each Claude Console organization that you allow, go to [**Settings > Organization**](https://platform.claude.com/settings/organization) in Claude Console and copy the **Organization ID**.
3. Add those IDs to `forceLoginOrgUUID`, in a JSON array with your Claude organization's ID. Your Claude organization's ID doesn't cover a Claude Console organization. If `forceLoginOrgUUID` is unset or blank, `enforceConsoleSignInOrgList` limits nothing.
4. Tell users what changes. If a device still uses an API key that a version before 3.1623.0 created at sign-in, its user has to sign in again.
5. Set `enforceConsoleSignInOrgList` to `true` in the same managed profile. The app reads the key from that profile alone, not from the admin console or a bootstrap server. On Windows, a key with a [registry value type that the app skips](/docs/third-party/claude-desktop/configuration-format#value-types-in-a-profile-or-registry-policy) counts as unset, so the app doesn't enforce the list.
6. Deliver the whole profile as machine policy (`HKLM`) on Windows or as a [machine profile](/docs/third-party/claude-desktop/mdm#4-deploy-the-configuration) on macOS. A user who can write user policy (`HKCU`) can lift a limit that is delivered there.

A user who selects an unlisted organization then sees a message that begins "This computer only allows certain Claude Console organizations." Sessions in the Claude and Code tabs don't start on a saved sign-in from an unlisted organization. The app also renews each saved sign-in with Anthropic at each launch, and no session starts if that renewal fails.

> [accordion] An empty list or an unreadable value
>
> * **`forceLoginOrgUUID` is `[]` or unreadable**: with `enforceConsoleSignInOrgList` on, the app allows no Claude Console organization
> * **`enforceConsoleSignInOrgList` is unreadable**: it counts as `true`

> [accordion] Stop a warning or a refusal
>
> Add the organization's ID to `forceLoginOrgUUID`, have the user sign in to a listed organization, or lift the limit:
>
> * **Check a device:** search `main.log`, and any numbered copies beside it such as `main1.log`, in the [logs directory](/docs/third-party/claude-desktop/data-storage#where-data-lives) on the user's device for `forceLoginOrgUUID`. If a warning names the ID of a Claude Console organization that you allow, add that ID. For any other warning about Claude Console sign-in, have the user sign out and sign in again with a Claude Console organization that `forceLoginOrgUUID` lists.
> * **Lift the limit:** set `enforceConsoleSignInOrgList` to `false` or remove it. For Claude Console sign-in, the app applies a change to either key shortly after its next [configuration re-check](/docs/third-party/claude-desktop/configuration#configrecheckintervalminutes), with no update and no restart. A change to `forceLoginOrgUUID` still starts the [`relaunchEnforcementHours`](/docs/third-party/claude-desktop/configuration#relaunchenforcementhours) countdown, and removing the whole profile lifts nothing until the app restarts.
> * **Before a user signs in again:** unless [`deploymentOrganizationUuid`](/docs/third-party/claude-desktop/configuration#deploymentorganizationuuid) is set, the app stores sessions and other local data under the organization of the sign-in. After a sign-in to another organization, earlier data can stop appearing in the app. Setting that key now has the same effect. Neither deletes the earlier sessions.
>
> On Claude Desktop 4.23118.0 and later versions before 5.11492.0, a user who selected a Claude Console organization that `forceLoginOrgUUID` leaves out sees a notice that reads "Your Claude Console sign-in will stop working after a future update". An update doesn't stop the sign-in unless `enforceConsoleSignInOrgList` is `true`.

## Keep Auto mode working after the built-in safety check ends

In [**Auto mode**](/docs/third-party/claude-desktop/configuration#automodeenabled), a safety check reviews Claude's actions and blocks the ones it judges risky. Sessions ask your model provider for the review. Each request that asks for the review describes the session to the provider, with details such as folder paths and a user name.

Claude Code, which runs Claude Desktop's sessions, has a built-in safety check that reviews actions when your provider doesn't. The built-in safety check ends on February 16, 2027, at 10 AM Pacific Time (18:00 UTC), for all organizations. In announcements about this change, "client-side checks" means the built-in safety check, and "server-side checks" means the provider's review.

After the built-in safety check ends, sessions that get the provider's review work as before. An action that needs a review and doesn't get one [waits for a user's approval or doesn't run](/docs/third-party/claude-desktop/gateway-auto-mode#what-users-see-after-the-built-in-safety-check-ends). To keep Auto mode working, do the following before the check ends:

1. **Confirm that your provider reviews actions.** For each model that your users can select, follow [Test Auto mode checks on one device](/docs/third-party/claude-desktop/gateway-auto-mode#test-auto-mode-checks-on-one-device), starting at the step **Start a Code session in Auto mode**. Skip any instruction about the **Server-side Auto mode checks** setting, which has no effect with this provider. The test passes when the diagnostic report shows a `verdict` line and doesn't show a `no_verdict` line.

   Where the [results table](/docs/third-party/claude-desktop/gateway-auto-mode#auto-mode-check-results-in-the-diagnostic-report) tells you to check a gateway, check the proxy that you set with a base URL key, if you use one.

2. **Update Claude Desktop to 19.9903.1 or later on every device.** After the check ends, turns in Auto mode can fail on earlier versions. If you install Claude Code on SSH hosts yourself, [update those hosts first](/docs/third-party/claude-desktop/ssh-remote-sessions#install-new-versions-before-devices-update).

If, by the time the built-in safety check ends, your provider doesn't review actions for a model that your users need, turn off **Allow Auto mode** ([`autoModeEnabled`](/docs/third-party/claude-desktop/configuration#automodeenabled)). This removes Auto mode from the Claude tab and the Code tab once each user [quits and reopens Claude Desktop](/docs/third-party/claude-desktop/configuration-format#when-a-configuration-change-on-a-device-takes-effect).

After the built-in safety check ends, sessions ask your provider for the review even if the `CLAUDE_CODE_AUTO_MODE_SERVER` variable is `0`. If you rely on that variable to stop Code sessions from sending session details to your provider, turn off **Allow Auto mode** before the check ends.