# Deploy Claude Desktop on 3P with Claude Platform on AWS
Source: https://claude.com/docs/third-party/claude-desktop/claude-platform-on-aws

Connect Claude Desktop on 3P to Claude Platform on AWS with AWS sign-in, an AWS profile, an API key, or a helper script

Claude Platform on AWS is the Claude API, operated by Anthropic and billed through your AWS account. If your organization has a Claude Platform on AWS workspace, you can connect Claude Desktop on 3P to that workspace.

> [!NOTE]
>
> These cases are covered on other pages:
>
> * **You need AWS to be the sole data processor**: see [Deploy with Amazon Bedrock](/docs/third-party/claude-desktop/bedrock)
> * **You buy the Claude API from Anthropic directly**: see [Deploy with the Claude API](/docs/third-party/claude-desktop/claude-api)

## Data handling on Claude Platform on AWS

Your users' conversations are sent to Anthropic and governed by Anthropic's [Commercial Terms of Service](https://www.anthropic.com/legal/commercial-terms).

Anthropic's [BAA](/docs/third-party/claude-desktop/overview#hipaa) doesn't cover Claude Desktop on Claude Platform on AWS or Claude Models on Google Cloud (Anthropic managed), even with HIPAA readiness enabled. Keep PHI out of sessions that use these providers.

Your workspace's AWS region sets the address that Claude Desktop calls, not where inference runs. To keep inference in the United States on Claude 4.6 and later models, set the workspace's [default inference geography](https://platform.claude.com/docs/en/manage-claude/data-residency#workspace-level-restrictions) to `us` and allow only `us`. If you need AWS to be the sole data processor, use [Amazon Bedrock](/docs/third-party/claude-desktop/bedrock).

## Before you begin

You need:

* **Claude Desktop 19.9903.0 or later** on each device.&#x20;
* **A Claude Platform on AWS workspace.** Note the workspace's ID and region, which are in the AWS Console under **Claude Platform on AWS > Workspaces**.
* **Outbound web identity federation**, turned on once for your AWS account. See [Enable outbound web identity federation](https://platform.claude.com/docs/en/build-with-claude/claude-platform-on-aws#enable-outbound-web-identity-federation).

Configure this provider in the app, with MDM, with a bootstrap server, or in the [Enterprise Admin Console](#configure-the-provider-in-the-enterprise-admin-console).

## Choose how Claude Desktop authenticates

| Method | When to use it | What you provide |
| - | - | - |
| [AWS sign-in](#set-up-aws-sign-in) | Each person signs in as themselves, with no AWS tools on their device | Your IAM Identity Center details |
| [AWS profile](#use-an-aws-profile) | Your developers already use the AWS CLI | A named profile on each device |
| [API key](#use-an-api-key-or-a-helper-script) | You're trying the connection. Everyone shares one long-lived key, so requests aren't tied to individual people. | A key in the configuration |
| [Helper script](#use-an-api-key-or-a-helper-script) | A key can't be stored in the configuration | A script on each device that prints the key |

With an API key or a helper script, Claude Desktop finds the models that your workspace offers. With AWS sign-in or an AWS profile, you list the models yourself. Model IDs are the same as on the Claude API, such as `claude-sonnet-5-5`.

## Use an API key or a helper script

**1. Get a key**

In the AWS Console, go to **Claude Platform on AWS > API keys** and generate a key. Keys from the Claude Console don't work with this provider. The key's IAM principal needs `aws-external-anthropic:CallWithBearerToken` and the permissions under [IAM policies](https://platform.claude.com/docs/en/build-with-claude/claude-platform-on-aws#iam-policies).

To supply the key from a script instead, see [Write a credential helper](/docs/third-party/claude-desktop/credential-helper).

**2. Enter the connection**

Open the [in-app configuration window](/docs/third-party/claude-desktop/in-app-configuration#open-the-configuration-window) (**Developer > Configure Third-Party Inference…**). In the **Connection** section, set **Inference provider** to **Claude Platform on AWS**, set **Credential kind** to **Static API key** or **Helper script**, and fill in the [connection fields](#connection-fields-and-configuration-keys).

**3. Test and apply**

Click **Test connection**. When the test passes, the app shows how many models it found. Then click **Apply Changes** and **Save & Restart**.

> [!WARNING]
>
> With **Static API key**, an exported configuration file holds the key in plain text, and deploying the file puts the key on every device. To deploy to many devices, use [AWS sign-in](#set-up-aws-sign-in) or a helper script that prints a [short-term key](https://platform.claude.com/docs/en/build-with-claude/claude-platform-on-aws#short-term-api-keys).

To set up other devices, [open the configuration window](/docs/third-party/claude-desktop/in-app-configuration#open-the-configuration-window) again, click **Export**, and deploy the file as described in [Deploy with MDM](/docs/third-party/claude-desktop/mdm).

## Set up AWS sign-in

With AWS sign-in, people sign in through your organization's IAM Identity Center. Their own AWS credentials sign each request, so you don't share a key.

**1. Create a permission set**

In the [IAM Identity Center console](https://console.aws.amazon.com/singlesignon/), create a permission set with this inline policy. Replace the workspace ARN with your own:

```json theme={null}
{
  "Version": "2012-10-17",
  "Statement": [
    {
      "Effect": "Allow",
      "Action": [
        "aws-external-anthropic:CreateInference",
        "aws-external-anthropic:CountTokens"
      ],
      "Resource": "arn:aws:aws-external-anthropic:us-west-2:123456789012:workspace/wrkspc_01AbCdEf23GhIj"
    },
    {
      "Effect": "Allow",
      "Action": "sts:TagGetWebIdentityToken",
      "Resource": "*"
    },
    {
      "Effect": "Allow",
      "Action": "sts:GetWebIdentityToken",
      "Resource": "*",
      "Condition": {
        "ForAnyValue:StringEquals": {
          "sts:IdentityTokenAudience": [
            "https://api.anthropic.com",
            "https://platform.claude.com"
          ]
        },
        "StringEquals": {
          "aws:CalledViaLast": "aws-external-anthropic.amazonaws.com"
        }
      }
    }
  ]
}
```

Assign the permission set, and the people who need access, to the AWS account that has your workspace.

**2. Enter the connection**

Open the [in-app configuration window](/docs/third-party/claude-desktop/in-app-configuration#open-the-configuration-window) (**Developer > Configure Third-Party Inference…**). In the **Connection** section, set **Inference provider** to **Claude Platform on AWS** and **Credential kind** to **Interactive sign-in**. Fill in the [connection fields](#connection-fields-and-configuration-keys), then add at least one model under **Models**.

**3. Test and apply**

Click **Test connection**, and sign in when the browser opens. Then click **Apply Changes** and **Save & Restart**. If the app asks you to sign in again, click **Sign in with AWS**.

To set up other devices, [open the configuration window](/docs/third-party/claude-desktop/in-app-configuration#open-the-configuration-window) again, click **Export**, and deploy the file as described in [Deploy with MDM](/docs/third-party/claude-desktop/mdm). People on those devices click **Sign in with AWS** when they first open the app. The **AWS access portal session duration** setting in IAM Identity Center controls how long they stay signed in.

## Use an AWS profile

1. Prepare the profile on each device, as described under [Named profile](/docs/third-party/claude-desktop/bedrock#named-profile) on the Amazon Bedrock page. For SSH sessions, see [Code sessions over SSH](#code-sessions-over-ssh).
2. Give the profile's role the permissions in [the policy for AWS sign-in](#set-up-aws-sign-in).
3. Open the [in-app configuration window](/docs/third-party/claude-desktop/in-app-configuration#open-the-configuration-window) (**Developer > Configure Third-Party Inference…**). In the **Connection** section, set **Inference provider** to **Claude Platform on AWS** and **Credential kind** to **Cloud vendor profile**.
4. Fill in the [connection fields](#connection-fields-and-configuration-keys), and add at least one model under **Models**.
5. Click **Test connection**. When the test passes, click **Apply Changes** and **Save & Restart**.

To set up other devices, [open the configuration window](/docs/third-party/claude-desktop/in-app-configuration#open-the-configuration-window) again, click **Export**, and deploy the file as described in [Deploy with MDM](/docs/third-party/claude-desktop/mdm).

## Configure the provider in the Enterprise Admin Console

If you use the [Enterprise Admin Console](/docs/third-party/claude-desktop/admin-console), enter the connection in the console instead of exporting a file from the app.

> [!WARNING]
>
> Before you save Claude Platform on AWS as the provider, check whether your organization manages these products from the console:
>
> * **Claude Code outside Claude Desktop**: Claude Code doesn't use this connection. It uses the provider and credentials that the computer sets, and doesn't start if the computer sets no provider.
> * **Claude for Microsoft 365**: the add-in can't connect through this connection.

1. Update every device to Claude Desktop 19.9903.0 or later.&#x20;
2. [Allow network access](#allow-network-access-to-claude-platform-on-aws) from your devices.
3. Prepare [AWS sign-in](#set-up-aws-sign-in), [an AWS profile](#use-an-aws-profile), or [a helper script](#use-an-api-key-or-a-helper-script), and test the connection in the app on a device that the console doesn't manage. The console doesn't store API keys.
4. On claude.ai, switch to your deployment's organization. Go to **Organization settings > Desktop 3P > Connection** and set **Inference provider** to **Claude Platform on AWS**.
5. Fill in **Workspace region** and **Workspace ID**.
6. Set **Credential kind** to **Interactive sign-in** for AWS sign-in, **Cloud vendor profile** for an AWS profile, or **Helper script**. Fill in the [connection fields](#connection-fields-and-configuration-keys) for that method. For a helper script on both macOS and Windows devices, put the Windows path in **Helper script (Windows)**.
7. Unless you use a helper script, add at least one full model ID under **Models**, such as `claude-sonnet-5-5`. Changing the provider clears the **Models** settings, so with any method, enter the settings that you still want and update any permission policy that selects models.
8. Click **Save changes**, then [onboard your users](/docs/third-party/claude-desktop/admin-console#set-up-the-admin-console).

## Connection fields and configuration keys

These are the main connection fields and the keys that they set. For other optional fields, see the [configuration reference](/docs/third-party/claude-desktop/configuration).

| Field | Needed for | Value | Configuration key |
| - | - | - | - |
| **Workspace region** | All methods | The workspace's AWS region, such as `us-west-2` | `inferenceAnthropicAwsRegion` |
| **Workspace ID** | All methods | The ID that starts with `wrkspc_` | `inferenceAnthropicAwsWorkspaceId` |
| **AWS API key** | API key | The key from the AWS Console | `inferenceAnthropicAwsApiKey` |
| **Helper script** | Helper script | The script's absolute path | `inferenceCredentialHelper` |
| **Helper script (Windows)** | Helper script (optional) | The script's absolute path on Windows devices | `inferenceCredentialHelperWindows` |
| **AWS SSO start URL** | AWS sign-in | Your AWS access portal's address, such as `https://d-xxxxxxxxxx.awsapps.com/start` | `inferenceBedrockSsoStartUrl` |
| **AWS SSO region** | AWS sign-in | The region where IAM Identity Center is turned on, which can differ from **Workspace region** | `inferenceBedrockSsoRegion` |
| **AWS SSO account ID** | AWS sign-in | The 12-digit ID of the AWS account | `inferenceBedrockSsoAccountId` |
| **AWS SSO role name** | AWS sign-in | The permission set's name, such as `ClaudeInference` | `inferenceBedrockSsoRoleName` |
| **AWS profile name** | AWS profile | The profile's name | `inferenceBedrockProfile` |
| **AWS config directory** | AWS profile (optional) | The folder with the AWS config and credentials files, if it isn't `~/.aws` | `inferenceBedrockAwsDir` |
| **AWS CLI path** | AWS profile (optional) | The absolute path of the `aws` executable | `inferenceBedrockAwsCliPath` |

Some key names contain `Bedrock` because the Amazon Bedrock provider uses the same keys. If you move from Amazon Bedrock, replace each Bedrock model ID in your configuration with a Claude API model ID, such as `claude-sonnet-5-5`. Also give the role that you reuse [this provider's policy](#set-up-aws-sign-in).

If you write the configuration yourself instead of exporting it from the app, also set `inferenceProvider` to `anthropicAws`. Set `inferenceCredentialKind` to `interactive` for AWS sign-in, `vendor-profile` for an AWS profile, `static` for an API key, or `helper-script` for a helper script. AWS sign-in and AWS profiles also need `inferenceModels`.

If you use a bootstrap server, the [keys that require user consent](/docs/third-party/claude-desktop/bootstrap#keys-that-require-user-consent) include those for **Workspace ID**, the **AWS SSO** fields, **AWS profile name**, **AWS config directory**, **AWS CLI path**, and both **Helper script** paths.

## Allow network access to Claude Platform on AWS

Your firewall needs to allow the hosts on the **Claude Platform on AWS** tab under [Inference provider hosts](/docs/third-party/claude-desktop/firewall#inference-provider-hosts).

If you use AWS PrivateLink, turn on private DNS for the endpoint. Claude Desktop then reaches the endpoint at the same address.

## Review of shell commands in Manual mode

In Claude Desktop 19.39161.1 or later, a session in the Claude tab in **Manual** mode asks your inference provider to review Claude's shell commands and the sub-agents that Claude starts, even where [`autoModeEnabled`](/docs/third-party/claude-desktop/configuration#automodeenabled) is `false`. That includes a scheduled task's runs, and a chat where [advanced file analysis](/docs/third-party/claude-desktop/chat#advanced-file-analysis) is on. No Claude Desktop setting turns this review off.

* **What the provider receives**: each request of such a session describes the session, with details such as folder paths and a user name.
* **If the review flags a command**: the command doesn't run, and Claude doesn't ask the user.
* **If a command gets no verdict**: your [`builtinToolPolicy`](/docs/third-party/claude-desktop/configuration#builtintoolpolicy) decides. By default, the command runs, but Claude can refuse it if the request's content prevented the review, for example because the request was too long. With `Bash` set to `"ask"`, Claude asks the user first.
* **If you send requests through your own proxy**: have the proxy pass each request through unchanged. If the proxy refuses requests that ask for the review, turns in the Claude tab can fail.

Your inference provider is Claude Platform on AWS, which Anthropic operates. Your users' conversations are [sent to Anthropic](#data-handling-on-claude-platform-on-aws).

## Code sessions in WSL

In Claude Desktop 20.10192.0 or later, Code sessions in Windows Subsystem for Linux (WSL) work with AWS sign-in. The WSL distribution must mount the Windows drive, as it does by default. An earlier version can refuse to start these sessions. With an AWS profile, Claude Desktop refuses them, so use an API key or a helper script instead.

## Code sessions over SSH

In Claude Desktop 20.12914.0 or later, with AWS sign-in or an AWS profile, users [sign in to AWS on each macOS or Linux host](/docs/third-party/claude-desktop/ssh-remote-sessions#sign-in-on-the-host-with-aws-or-google). In an earlier version, these hosts need [a launcher](/docs/third-party/claude-desktop/code-launcher) that supplies the credential. For Code sessions on a Windows host, use an API key or a helper script.

> [!WARNING]
>
> Without a launcher, Claude Desktop passes the API key, or the key that the helper script prints, to the SSH host. The same user account on the host, or a root user, can get that key, so prefer a helper script that prints a [short-term key](https://platform.claude.com/docs/en/build-with-claude/claude-platform-on-aws#short-term-api-keys). List only hosts that you trust in `sshHostAllowlist`, as described under [Inference credentials on the remote host](/docs/third-party/claude-desktop/ssh-remote-sessions#inference-credentials-on-the-remote-host).

## Troubleshoot a failed connection test

| What you see | What to check |
| - | - |
| HTTP 400 | The workspace ID is complete |
| HTTP 401 | The key is current, and the region is the workspace's own region |
| HTTP 404 that names the model | The model ID is a Claude API model ID, not an Amazon Bedrock ID |
| The host isn't found | The region is spelled correctly |
| HTTP 403, or a message that outbound web identity federation is disabled | [Federation is turned on](#before-you-begin) for your AWS account, and the IAM principal has the permissions under [IAM policies](https://platform.claude.com/docs/en/build-with-claude/claude-platform-on-aws#iam-policies) |