# Code in Claude Desktop on 3P
Source: https://claude.com/docs/third-party/claude-desktop/code

Set up Code in Claude Desktop on 3P, keep your policy in effect beside Claude Code managed settings, and look up how each key applies

Code in Claude Desktop on third-party (3P) is the embedded [Claude Code](https://code.claude.com/docs/en/overview) interface. It runs the same Claude Code engine as the standalone CLI, with a graphical session manager, and it inherits your Claude Desktop on 3P configuration automatically.

## Set up Code

Set each key where your devices [get their configuration](/docs/third-party/claude-desktop/configuration-format#which-configuration-source-applies-on-a-device).

**1. Choose who gets Code**

Code is on by default. To keep it off some devices, [turn off Code](#turn-off-code) in the configuration that you deploy to them.

**2. Set the limits for sessions**

Choose the limits that you need:

* **Folders**: list the folders that Claude works in with [`allowedWorkspaceFolders`](/docs/third-party/claude-desktop/code-sandbox#allowed-workspace-folders), and limit reads with [`blockReadsOutsideWorkingDirectories`](/docs/third-party/claude-desktop/code-sandbox#reads-outside-the-working-directories)
* **Network**: list the hosts that shell commands can reach with [`allowedEgressHosts`](/docs/third-party/claude-desktop/code-sandbox#allowed-network-hosts). On a [Claude apps gateway](https://code.claude.com/docs/en/claude-apps-gateway), and before Claude Desktop 19.28495.0, use the key's [earlier name](/docs/third-party/claude-desktop/configuration#earlier-names-of-six-keys), `coworkEgressAllowedHosts`. The list doesn't block Web Fetch to other hosts. Before you skip the key, see [what an unset key does](/docs/third-party/claude-desktop/web-tools#unset-allowlist-in-code-sessions).
* **Tools**: remove tools with [`disabledBuiltinTools`](/docs/third-party/claude-desktop/configuration#disabledbuiltintools), or require approval with [`builtinToolPolicy`](/docs/third-party/claude-desktop/configuration#builtintoolpolicy)
* **Hooks, local MCP servers, and mods**: these run outside the sandbox, so [limit which of them run](/docs/third-party/claude-desktop/code-sandbox#what-runs-outside-the-sandbox)
* **Permission modes**: [configure Auto mode](/docs/third-party/claude-desktop/auto-mode), and remove bypass permissions mode with [`disableBypassPermissionsMode`](/docs/third-party/claude-desktop/configuration#disablebypasspermissionsmode)

**3. Prepare devices for the sandbox**

The folder and network limits reach shell commands through a sandbox. Check [where the sandbox runs](/docs/third-party/claude-desktop/code-sandbox#where-the-sandbox-runs), because shell commands run unsandboxed on Windows devices, and on some other machines and configurations. On Linux devices and Linux SSH hosts, [check and install two packages](/docs/third-party/claude-desktop/code-sandbox#prepare-linux-devices-and-ssh-hosts).

**4. Keep your policy beside Claude Code managed settings**

If a session has [Claude Code's own managed settings](#interaction-with-claude-code%E2%80%99s-own-managed-settings), Claude Code by default ignores Claude Desktop's [managed policy](#how-configuration-reaches-a-code-session), such as the sandbox. To keep the policy, [merge the two policies](#merge-the-two-policies).

**5. Check that your policy applies**

Start a new Code session on a test device that runs Claude Desktop 5.1231.0 or later. If the session shows `Your organization's policy isn't fully applied on this computer`, follow [Policy status on the device](/docs/third-party/claude-desktop/code-policy-status). Even with no message, Claude Code can still leave out part of your policy.

## How configuration reaches a Code session

When the app starts a Code session, it translates your Claude Desktop on 3P [configuration keys](/docs/third-party/claude-desktop/configuration) into the equivalent Claude Code settings and passes them to the session. You configure one profile, and the Claude and Code tabs both honor it. Each key reaches Claude Code in one of these ways:

* **[Always applied](/docs/third-party/claude-desktop/code-keys#always-applied)**: Claude Desktop passes keys such as your inference provider and models directly to the Claude Code process
* **[Applied as managed policy](/docs/third-party/claude-desktop/code-keys#applied-as-managed-policy)**: Claude Desktop supplies keys such as the sandbox's folder and network limits as policy, which [Claude Code's own managed settings](#interaction-with-claude-code%E2%80%99s-own-managed-settings) can replace. The limits on shell commands also depend on [where the sandbox runs](/docs/third-party/claude-desktop/code-sandbox#where-the-sandbox-runs) and [what runs outside the sandbox](/docs/third-party/claude-desktop/code-sandbox#what-runs-outside-the-sandbox). The sandbox can hide [saved logins](/docs/third-party/claude-desktop/code-sandbox#saved-ssh-and-cloud-logins).

![Diagram of the common cases, on two paths, from your Claude Desktop configuration to a Code session. Always applied keys, such as the provider and models, go directly to the session. Managed policy keys, such as the sandbox limits, depend on Claude Code managed settings. With no such settings, the policy applies. With parentSettingsBehavior set to merge, the policy is layered under those settings. Otherwise, Claude Code ignores the policy by default.](https://mintcdn.com/claude-ai/a6BdppoXz6Wm4vdx/images/third-party/diagrams/code-configuration-paths.svg?fit=max\&auto=format\&n=a6BdppoXz6Wm4vdx\&q=85\&s=17d5840d4536142b60fbe0ad7de1a932)

Server-managed settings, a Claude apps gateway, and a `policyHelper` [work differently](#merge-the-two-policies) from these common cases, and [some always-applied keys](/docs/third-party/claude-desktop/code-keys#always-applied) have exceptions.

## Interaction with Claude Code's own managed settings

> [!NOTE]
>
> For `claudeCodeProcessWrapperEnabled`, see [Start Code sessions through a corporate launcher](/docs/third-party/claude-desktop/code-launcher).

You can also configure Claude Code directly, in any of these ways:

* A [`managed-settings.json` file](https://code.claude.com/docs/en/settings#settings-files)
* An OS configuration profile for Claude Code
* A Windows registry policy under `HKLM\SOFTWARE\Policies\ClaudeCode`
* With the Claude API as the inference provider, [server-managed settings](https://code.claude.com/docs/en/server-managed-settings)

If a Code session has any of these, Claude Code treats it as the administrator policy. By default, Claude Code then ignores the [managed policy](/docs/third-party/claude-desktop/code-keys#applied-as-managed-policy) values that Claude Desktop supplies, except in a Code session that gets [`code` settings from a Claude apps gateway](https://code.claude.com/docs/en/claude-apps-gateway-config#apply-code-settings-in-the-code-tab). The [Always applied](/docs/third-party/claude-desktop/code-keys#always-applied) keys are unaffected.

Without any of those four sources, Claude Desktop's policy applies automatically and you don't need to set `parentSettingsBehavior`. When a guide has you set a key in Claude Code managed settings, follow [Add a key to Claude Code managed settings](/docs/third-party/claude-desktop/code-managed-settings).

### Merge the two policies

To have Claude Desktop's restrictions apply in addition to your Claude Code policy, set `parentSettingsBehavior` to `"merge"` in the Claude Code managed settings you deploy:

```json managed-settings.json theme={null}
{
  "parentSettingsBehavior": "merge"
}
```

With `"merge"`, Claude Desktop's policy values are layered under your Claude Code policy. For how Claude Code combines the two policies, see [Let an embedding host add policy](https://code.claude.com/docs/en/managed-settings#let-an-embedding-host-add-policy) in the Claude Code documentation. Requires Claude Code v2.1.133 or later, which Claude Desktop on 3P includes.

If `managedMcpServers` lists a server or `allowedPluginMcpServers` is set, `"merge"` also stops Code sessions from loading the MCP servers that users add to Claude Code. Before you deploy `"merge"`, check [which MCP servers load in Code sessions](/docs/third-party/claude-desktop/code-keys#mcp-servers-that-load-in-code-sessions).

Where you set `parentSettingsBehavior` differs for [server-managed settings](#server-managed-settings-with-the-claude-api) and for [a Claude apps gateway's `code` settings](#code-settings-from-a-claude-apps-gateway). For several sources on one device, or a `policyHelper`, whose output Claude Code never merges with Claude Desktop's values, see [Apply your policy on the device](/docs/third-party/claude-desktop/code-policy-status#apply-your-policy-on-the-device).

> [!WARNING]
>
> With `"merge"`, two Claude Code policy keys weaken [`blockReadsOutsideWorkingDirectories`](/docs/third-party/claude-desktop/code-sandbox#reads-outside-the-working-directories). Leave both out of your Claude Code policy if you rely on the block.
>
> * **`sandbox.filesystem.allowManagedReadPathsOnly`**: limits the block to Claude's file tools, so a shell command that Claude Code recognizes as reading outside the working directories [needs approval](/docs/third-party/claude-desktop/code-sandbox#reads-outside-the-working-directories) instead of failing
> * **`allowManagedPermissionRulesOnly`**: removes the session's read access to its plugin and attachment folders, so skills that read their own files stop working

To check the result, see [Policy status on the device](/docs/third-party/claude-desktop/code-policy-status).

### Server-managed settings with the Claude API

With the [Claude API](/docs/third-party/claude-desktop/claude-api) as the inference provider, Code sessions ask Anthropic for the server-managed settings of [the organization that owns the credential](https://code.claude.com/docs/en/server-managed-settings#platform-availability). This holds for an API key in your configuration, an API key from a credential helper, and **Sign in with Claude Console**.

If that organization has server-managed settings, set [`parentSettingsBehavior`](https://code.claude.com/docs/en/managed-settings#let-an-embedding-host-add-policy) to `"merge"` in them to keep Claude Desktop's [policy values](/docs/third-party/claude-desktop/code-keys#applied-as-managed-policy). While server-managed settings apply, Claude Code by default [ignores most keys](https://code.claude.com/docs/en/managed-settings#how-claude-code-combines-managed-sources) in Claude Code's file, OS profile, or `HKLM` registry policy on the device, and a `"merge"` set there has no effect.

### Code settings from a Claude apps gateway

In a session that gets [a Claude apps gateway's `code` settings](https://code.claude.com/docs/en/claude-apps-gateway-config#apply-code-settings-in-the-code-tab), those settings are the administrator policy, and `parentSettingsBehavior` defaults to `"merge"`. Set it in those `code` settings rather than rely on the default: `"merge"` to keep Claude Desktop's policy values, `"first-wins"` to drop them.

To keep Claude Desktop's policy values, also set `"merge"` in the Claude Code managed settings on each device, because a session that starts without the gateway's `code` settings follows the device's settings instead.

## Turn Code features on or off

Remote sessions over SSH and the iOS Simulator are off by default.

### Remote sessions over SSH

To let users run Code sessions on another machine, [set up SSH remote sessions](/docs/third-party/claude-desktop/ssh-remote-sessions). They're off until you allow hosts, because a session can [send your inference credential to the host](/docs/third-party/claude-desktop/ssh-remote-sessions#inference-credentials-on-the-remote-host).

### iOS Simulator

Set [`iosSimulatorEnabled`](/docs/third-party/claude-desktop/configuration#iossimulatorenabled) to `true` to show the **iOS Simulator** pane in Code and to give Claude tools that build iOS apps, launch them in the simulator, and tap and type in them. The key is off by default. It works on Macs that run macOS 15 or later and have Xcode.

> [!WARNING]
>
> Claude's simulator tools run outside [the sandbox that Claude Desktop turns on](/docs/third-party/claude-desktop/code-sandbox), so `allowedEgressHosts`, `allowedWorkspaceFolders`, and `blockReadsOutsideWorkingDirectories` don't limit them. A build runs the project's own scripts, and the simulator uses the Mac's network and can open files in the user's home folder.

### Mods

Users can load their own mods, code that runs outside the sandbox. See [what a mod can do without approval](/docs/third-party/claude-desktop/code-mods#what-a-mod-can-do-without-approval) and how to [stop user-installed mods from loading](/docs/third-party/claude-desktop/code-mods#stop-user-installed-mods-from-loading).

### Code Mode

[Code Mode](https://code.claude.com/docs/en/code-mode) is an experimental Claude Code feature in which Claude writes scripts that call its tools. It's off until a user turns it on in their own Claude Code `settings.json` file.

Users can turn it on where Claude Desktop connects directly to Amazon Bedrock, Amazon Bedrock Mantle, Google Cloud's Agent Platform, or Microsoft Foundry and isn't managed from the [Enterprise Admin Console](/docs/third-party/claude-desktop/admin-console). Code sessions on the device and on Linux and macOS [SSH hosts](/docs/third-party/claude-desktop/ssh-remote-sessions) can then run in Code Mode.

To keep Code Mode off, add `REPL` to [`disabledBuiltinTools`](/docs/third-party/claude-desktop/configuration#disabledbuiltintools). On a device that gets its configuration from a bootstrap server or from a [managed source](/docs/third-party/claude-desktop/configuration-format#where-claude-desktop-reads-configuration-on-a-device) such as an MDM profile, Code Mode also stays off while any of these is true:

* [`allowedEgressHosts`](/docs/third-party/claude-desktop/configuration#allowedegresshosts) doesn't contain `*`, unless you [allow Code Mode where you require the sandbox](#allow-code-mode-where-you-require-the-sandbox)
* [`allowedWorkspaceFolders`](/docs/third-party/claude-desktop/configuration#allowedworkspacefolders) is set
* `disabledBuiltinTools` removes a tool from Code sessions
* [`builtinToolPolicy`](/docs/third-party/claude-desktop/configuration#builtintoolpolicy) sets a tool or a rule to `"ask"`

Whichever of these settings you use, a session that already runs in Code Mode on an SSH host can stay in Code Mode until the user archives or deletes the session.

#### Allow Code Mode where you require the sandbox

In Claude Desktop 19.39161.0 or later, you can let users turn on Code Mode in sessions that use [the sandbox](/docs/third-party/claude-desktop/code-sandbox). Code Mode still stays off under `allowedWorkspaceFolders` and the [limits on built-in tools](#code-mode).

> [!WARNING]
>
> Claude's scripts run outside the sandbox. If a web page or a file misleads Claude, a script can act with the user's full access and reach hosts outside `allowedEgressHosts`.

1. In Claude Desktop's configuration, set [`codeModeWithSandboxEnabled`](/docs/third-party/claude-desktop/configuration#codemodewithsandboxenabled) to `true`.
2. If [Claude Code managed settings](https://code.claude.com/docs/en/managed-settings) on the device or on an SSH host also require the sandbox, set `sandbox.allowCodeMode` to `true` in each file or profile that requires it.

### Nested sessions

To stop Claude from starting nested sessions (separate sessions for a task), add `mcp__ccd_session__start_session` and `mcp__ccd_session__hand_off_to_session` to [`disabledBuiltinTools`](/docs/third-party/claude-desktop/configuration#disabledbuiltintools). Claude then can't start a nested session, even at a user's request or from inside one. Add the names where your devices get their configuration:

* **[In-app configuration window](/docs/third-party/claude-desktop/in-app-configuration#set-up-a-device-without-mdm) or [Enterprise Admin Console](/docs/third-party/claude-desktop/admin-console-migration#start-from-an-existing-configuration-file)**: the tool picker doesn't list these names, so import your full configuration as JSON with the names added. In the console, the import replaces your configuration, so start from [the current configuration](/docs/third-party/claude-desktop/admin-console-api#read-the-configuration).
* **MDM profile or bootstrap server**: add the names to your profile or to the server's response

## Turn off Code

To turn off Code, set [`isClaudeCodeForDesktopEnabled`](/docs/third-party/claude-desktop/configuration#isclaudecodefordesktopenabled) to `false` in your Claude Desktop on 3P configuration. Users can no longer open Code. The Claude tab is unaffected.

To give users only Code, set `desktopHome` to `off` and keep Code on. For what `desktopHome` does, see [Unified Claude](/docs/third-party/claude-desktop/unified-claude).

Turning off Code doesn't delete Code sessions or their conversations on users' devices. The app still deletes them after a period without activity if you set [`codeSessionRetentionDays`](/docs/third-party/claude-desktop/data-storage#automatic-deletion-of-idle-sessions).

## Next steps

* [Prepare Linux devices and SSH hosts](/docs/third-party/claude-desktop/code-sandbox#prepare-linux-devices-and-ssh-hosts) for the sandbox
* See how Claude reads [plugin files](/docs/third-party/claude-desktop/code-sandbox#plugin-files-under-allowedworkspacefolders), and how [file path rules](/docs/third-party/claude-desktop/code-sandbox#file-path-rules-and-shell-commands) apply to shell commands
* [Tune the Auto mode classifier](/docs/third-party/claude-desktop/auto-mode#tune-the-auto-mode-classifier), or [set Auto mode rules in Claude Code managed settings](/docs/third-party/claude-desktop/auto-mode#set-auto-mode-rules-in-claude-code-managed-settings)
* [Choose the Auto mode classifier model](/docs/third-party/claude-desktop/auto-mode#choose-the-auto-mode-classifier-model)
* [Run vetted connector tools without classifier review](/docs/third-party/claude-desktop/auto-mode#run-vetted-connector-tools-without-classifier-review)
* [Start Code sessions through a corporate launcher](/docs/third-party/claude-desktop/code-launcher), and check for [devices that skip it](/docs/third-party/claude-desktop/code-launcher#devices-that-skip-the-corporate-launcher)
* On macOS, [renew a launcher's gateway token](/docs/third-party/claude-desktop/code-launcher#renew-the-gateway-token-that-a-launcher-sets-on-macos), or use [a launcher with its own sandbox](/docs/third-party/claude-desktop/code-launcher#a-launcher-with-its-own-sandbox-on-macos)