# How configuration keys apply in Code sessions
Source: https://claude.com/docs/third-party/claude-desktop/code-keys

Look up what each Claude Desktop on 3P configuration key does in Code sessions, and whether Claude Code managed settings can replace it

Claude Desktop passes its configuration keys to each [Code](/docs/third-party/claude-desktop/code) session either directly, as [always applied](#always-applied) keys, or as [managed policy](#applied-as-managed-policy). For each key's values and defaults, see the [configuration reference](/docs/third-party/claude-desktop/configuration).

## Always applied

These keys are passed directly to the Claude Code process as environment variables or launch options. They take effect on every Code session and, except where a row below says otherwise, cannot be overridden by user-level Claude Code settings or by a separately deployed `managed-settings.json`.

| Claude Desktop on 3P key | Effect in Code sessions |
| - | - |
| `inferenceProvider` and all provider credential keys (`inferenceGateway*`, `inferenceAnthropicApiKey`, `inferenceAnthropicAws*`, `inferenceAnthropicGoogleCloud*`, `inferenceVertex*`, `inferenceBedrock*`, `inferenceFoundry*`, `inferenceCredentialHelper*`) | Selects the inference backend and supplies credentials. Code sessions use the same provider and endpoint as tasks, and the same credentials unless [your organization's launcher](/docs/third-party/claude-desktop/code-launcher) starts them or an SSH session uses [an AWS or Google sign-in on the host](/docs/third-party/claude-desktop/ssh-remote-sessions#sign-in-on-the-host-with-aws-or-google). |
| `inferenceModels` | Populates the model picker. The first entry is the default for new Code sessions. |
| `autoModeEnabled` | Controls **Auto mode**. A separately deployed Claude Code managed-settings file can also turn the mode off. See [Turn Auto mode on or off](/docs/third-party/claude-desktop/auto-mode#turn-auto-mode-on-or-off). |
| `autoModeClassifierModel` | Sets the model for Claude Code's built-in safety check in **Auto mode**, until that check ends. Claude Code managed settings that set `CLAUDE_CODE_AUTO_MODE_MODEL` can take priority. See [Choose the Auto mode classifier model](/docs/third-party/claude-desktop/auto-mode#choose-the-auto-mode-classifier-model). |
| `scheduledTasksEnabled` | When `false`, no scheduled task starts in either tab, and Code hides its list of scheduled tasks, except that tasks saved on the device stay listed until the user deletes them. Code sessions start without Claude Code's in-session scheduling tools, so the `/loop` command cannot schedule recurring work. |
| `disabledBuiltinTools` | Removes the listed tools from Code sessions, except a web tool that you [remove only outside Code](/docs/third-party/claude-desktop/web-tools#disabling-web-tools). A `Read(…)` rule applies to Claude's file tools, and [only in part to shell commands](/docs/third-party/claude-desktop/code-sandbox#file-path-rules-and-shell-commands). Tools your provider doesn't support, such as WebSearch on Amazon Bedrock, are removed automatically in addition to your list. To stop nested sessions, see [Nested sessions](/docs/third-party/claude-desktop/code#nested-sessions). |
| `builtinToolPolicy` | Tools set to `"ask"` require approval on each call in Code sessions. Argument-scoped rules such as `Bash(curl *)` are [applied as managed policy](#applied-as-managed-policy) instead. |
| [`disableBypassPermissionsMode`](/docs/third-party/claude-desktop/configuration#disablebypasspermissionsmode) | Removes bypass permissions mode. The app stops offering the mode and starts a session that requests it in a stricter permission mode instead, independent of Claude Code managed-settings precedence. The key requires Claude Desktop 1.46388.1 or later. A separately deployed Claude Code managed-settings file that sets `permissions.disableBypassPermissionsMode` to `"disable"` removes the mode as well. |
| `skipWebFetchPreflight` | Turns off Claude Code's Web Fetch [domain check](/docs/third-party/claude-desktop/web-tools#web-fetch) against `api.anthropic.com`. A separately deployed Claude Code managed-settings file that sets `skipWebFetchPreflight` takes precedence. |
| `managedMcpServers` | Makes the same managed MCP servers available in Code sessions. The app handles the connection and authentication; the Code session sees only the resulting tool list. |
| `mcpToolTimeoutSec` | Applies your per-call MCP tool timeout to Code sessions as well, taking precedence over a user-set `MCP_TOOL_TIMEOUT`. |
| `organizationInstructions` | Appended to the Code session's system prompt after Claude Code's own. `CLAUDE.md` instructions still apply. |
| `otlpEndpoint`, `otlpProtocol`, `otlpHeaders`, `otlpResourceAttributes` | Routes Claude Code's OpenTelemetry metrics and logs to your collector. See [Export telemetry to your collector](/docs/third-party/claude-desktop/telemetry-export). |
| `disableEssentialTelemetry`, `disableNonessentialTelemetry` | Disables Claude Code's crash reporting and usage telemetry to Anthropic, as in the Claude tab. `disableNonessentialTelemetry` also stops [automatic plugin updates](/docs/third-party/claude-desktop/extensions#automatic-plugin-updates-in-local-code-sessions) in local Code sessions, unless a user sets Claude Code's `FORCE_AUTOUPDATE_PLUGINS` variable. |
| `disableAutoUpdates` | Stops [automatic plugin updates](/docs/third-party/claude-desktop/extensions#automatic-plugin-updates-in-local-code-sessions) in local Code sessions, unless a user sets Claude Code's `FORCE_AUTOUPDATE_PLUGINS` variable. The embedded Claude Code engine never self-updates regardless of this key; its version is managed by the app's own updater. |
| `inferenceMaxTokensPerWindow`, `inferenceTokenWindowHours` | The token budget is shared across chats, tasks, and Code sessions, and enforced before each turn and while a turn runs. See [Token budget in Code sessions](#token-budget-in-code-sessions). |

### Saved approvals for MCP tools

[`mcpPersistentAlwaysAllowEnabled`](/docs/third-party/claude-desktop/configuration#mcppersistentalwaysallowenabled) also applies to Code sessions. When it's `false`, the approval prompt for an MCP tool offers **Allow for this session** in place of **Always allow**, and the approval isn't saved to Claude Code's settings files. Allow rules already in those files, and hooks, keep allowing the tool until someone removes them. Only for the [built-in Microsoft 365 connector's write tools](/docs/third-party/claude-desktop/connectors-m365-local-permissions#approvals-that-last-for-write-tools) does Claude Desktop then ignore the allow rules that users saved. A hook can still allow them.

[`mcpWriteToolsAlwaysAllowEnabled`](/docs/third-party/claude-desktop/configuration#mcpwritetoolsalwaysallowenabled) doesn't apply to most tools in local Code sessions. In Claude Desktop 20.12914.0 or later, it applies there to the [built-in Microsoft 365 connector's write tools](/docs/third-party/claude-desktop/connectors-m365-local-permissions#approvals-that-last-for-write-tools). For scheduled tasks, see [Tool approvals on scheduled tasks](/docs/third-party/claude-desktop/configuration#tool-approvals-on-scheduled-tasks).

In Claude Desktop 20.10192.0 or later, when a user chooses **Always allow** in a Code session on an SSH host for a tool of one of your `managedMcpServers`, other than a built-in connector's write tool, Claude Desktop keeps the approval for later sessions on that host if the connection uses the device's OpenSSH client. Over the app's [built-in SSH client](/docs/third-party/claude-desktop/ssh-clients#choose-the-ssh-client), the approval lasts only for the session. Claude asks again if you change how the server's entry connects, such as its address. Users can remove these approvals in **Settings > Code**, under **Allowed connector tools for SSH**. If you set `mcpPersistentAlwaysAllowEnabled` or `mcpWriteToolsAlwaysAllowEnabled` to `false`, Claude Desktop neither keeps nor uses these approvals. In Claude Desktop 20.12914.0 or later, `mcpWriteToolsAlwaysAllowEnabled` no longer affects tools that the server marks as read-only. Setting `mcpPersistentAlwaysAllowEnabled` to `false` still ends the approvals for all tools.

In Claude Desktop 20.24353.0 or later, Claude Desktop also keeps **Always allow** on an SSH host for the [built-in Microsoft 365 connector's write tools](/docs/third-party/claude-desktop/connectors-m365-local-permissions#approvals-that-last-for-write-tools) that offer that choice.

### Claude's control of your MCP servers

In Claude Desktop 20.24353.0 or later, in a Code session Claude can check which of your `managedMcpServers` work, reconnect a server that failed, and turn a server on or off for the user. Outside **Auto mode** and bypass permissions mode, Claude asks the user before it turns a server on or off.

### Token budget in Code sessions

These tokens also count toward the budget from [`inferenceMaxTokensPerWindow`](/docs/third-party/claude-desktop/configuration#inferencemaxtokensperwindow):

* **Claude Desktop 5.1231.0 or later**: tokens from [subagents](https://code.claude.com/docs/en/sub-agents) and [conversation compaction](/docs/third-party/claude-desktop/gateway-context-window)
* **Claude Desktop 6.6395.0 or later**: tokens from Claude Code's [built-in safety check](/docs/third-party/claude-desktop/auto-mode#choose-the-auto-mode-classifier-model) in **Auto mode**, and from responses that users stop partway

In Claude Desktop 20.12914.0 or later, when a user reaches the budget, Claude finishes its current answer and the steps in it, and stops before its next request to the model. Usage can therefore go over the budget. Claude stops at once in the user's other chats and sessions, in sessions over SSH or in WSL, while another message of the user's waits, and while Claude has work running in the background.

In Claude Desktop 20.10192.0 or later, a local Code session, or one on an SSH host, that the budget stopped can continue by itself when the next window starts. Claude Desktop sends the session a message that asks Claude to continue, even while nobody is at the device, and the session keeps its permission mode. The new tokens count toward the new window. Claude Desktop doesn't continue the session if the next window starts more than 24 hours later.

A user can prevent this by clearing **Auto-continue when limits reset** on the card that reports the limit. The choice applies to all of the user's Code sessions on the device, until the user selects the checkbox again. To have the checkbox start out cleared for everyone, set `autoContinueAtUsageLimit` to `false` in Claude Code managed settings on users' devices, as described in [Add a key to Claude Code managed settings](/docs/third-party/claude-desktop/code-managed-settings).

## Applied as managed policy

These keys are translated into Claude Code [managed settings](https://code.claude.com/docs/en/settings#settings-files) and supplied to the session as policy. They take precedence over user and project settings, but a [separate Claude Code policy](/docs/third-party/claude-desktop/code#interaction-with-claude-code%E2%80%99s-own-managed-settings), if you have deployed one, can replace them. For the MCP keys, also see [MCP servers that load in Code sessions](#mcp-servers-that-load-in-code-sessions).

| Claude Desktop on 3P key | Claude Code policy it produces |
| - | - |
| `allowedEgressHosts` | A network sandbox restricted to your hosts, `allowManagedDomainsOnly`, and `WebFetch` allow rules for the same hosts, which [don't block other hosts](/docs/third-party/claude-desktop/web-tools#how-the-egress-allowlist-applies-in-code-sessions). Entries that are [objects](/docs/third-party/claude-desktop/web-tools#open-public-pages-or-package-sites) can apply differently. See [Allowed network hosts](/docs/third-party/claude-desktop/code-sandbox#allowed-network-hosts). |
| `allowedWorkspaceFolders` | A filesystem sandbox for shell commands. The roots are also passed as `additionalDirectories` at launch, which is always applied independent of managed-settings precedence. See [Allowed workspace folders](/docs/third-party/claude-desktop/code-sandbox#allowed-workspace-folders). |
| `blockReadsOutsideWorkingDirectories` | Claude Code's `permissions.blockReadsOutsideWorkingDirectories` for Code sessions. See [Reads outside the working directories](/docs/third-party/claude-desktop/code-sandbox#reads-outside-the-working-directories). |
| `managedMcpServers` | `strictPluginOnlyCustomization` set to `["mcp"]`, if at least one entry isn't `policy-only`. Per-tool [`toolPolicy`](/docs/third-party/claude-desktop/configuration#tool-permissions-for-managed-mcp-servers) values on each server become `permissions.deny` (for `blocked`) or `permissions.ask` (for `ask`) rules against the corresponding `mcp__<server>__<tool>` names. In local Code sessions and Code sessions on an SSH host, `allow` doesn't pre-approve the tool. |
| [`strictPluginOnlyCustomization`](/docs/third-party/claude-desktop/configuration#strictpluginonlycustomization) | When the list holds `"mcp"`, `strictPluginOnlyCustomization` set to `["mcp"]`. Requires Claude Desktop 19.56994.0 or later. |
| `isLocalDevMcpEnabled` | When `false` and `allowedPluginMcpServers` is unset, an `allowedMcpServers` list that admits remote servers and [some of your plugins' local servers](/docs/third-party/claude-desktop/extensions#restrict-mcp-servers), with `allowManagedMcpServersOnly`, whether or not `managedMcpServers` is set. |
| `allowedPluginMcpServers` | `strictPluginOnlyCustomization` set to `["mcp"]` together with an `allowedMcpServers` list holding your entries and `allowManagedMcpServersOnly`, whether or not `managedMcpServers` is set. |
| `deniedPluginMcpServers` | The app sets a `deniedMcpServers` list holding your entries, whether or not `allowedPluginMcpServers` is set. |
| `userPluginMarketplacesEnabled` | When `false`, a `strictKnownMarketplaces` allowlist. See [Controlling user extensions](/docs/third-party/claude-desktop/extensions#controlling-user-extensions) for what the key does. |
| `builtinToolPolicy`, argument-scoped rules such as `Bash(curl *)` | A `permissions.ask` rule for each rule set to `"ask"`. |

If you use the Enterprise Admin Console, also see [which of its Claude Code settings apply in Code sessions](/docs/third-party/claude-desktop/admin-console-claude-code#add-claude-code-settings-as-json).

> [!WARNING]
>
> The network and filesystem sandboxes [don't run on every device](/docs/third-party/claude-desktop/code-sandbox#where-the-sandbox-runs). Even where they run, [hooks, local MCP servers, mods, and other processes run outside them](/docs/third-party/claude-desktop/code-sandbox#what-runs-outside-the-sandbox).

### MCP servers that load in Code sessions

A user can define MCP servers on Claude Code's side, in `~/.claude.json`, in a project's `.mcp.json`, or with `claude mcp add`. The policy from each key decides which servers load:

* **`managedMcpServers`, with at least one entry that isn't `policy-only`**: the Code session doesn't load MCP servers that users define on Claude Code's side. Your managed servers, which the app connects and supplies to the session itself, and MCP servers bundled in plugins still load.
* **[`strictPluginOnlyCustomization`](/docs/third-party/claude-desktop/configuration#strictpluginonlycustomization) set to `["mcp"]`**: the Code session doesn't load MCP servers that users define on Claude Code's side, even if `managedMcpServers` lists no server. Update all your devices to Claude Desktop 19.56994.0 or later first, because on an earlier version the key [can turn off other settings](/docs/third-party/claude-desktop/mdm#keys-that-an-earlier-version-does-not-recognize).
* **`isLocalDevMcpEnabled` set to `false`, with `allowedPluginMcpServers` unset**: apart from the [servers of plugins that you require or install automatically](/docs/third-party/claude-desktop/extensions#restrict-mcp-servers), the Code session refuses local (stdio) servers bundled in plugins from marketplaces, or in plugins users install themselves, and local servers that users define on Claude Code's side. Those plugins' remote servers still connect. Your managed servers and the servers from the organization plugins directory aren't subject to this limit, except that directory's `.mcpb` and `.dxt` files.
* **`isDesktopExtensionEnabled` set to `false`, or `isDesktopExtensionSignatureRequired` set to `true`**: in Claude Desktop 20.10192.0 or later, the Code session doesn't start the servers that plugins bundle as `.mcpb` or `.dxt` files. See [Restrict MCP servers](/docs/third-party/claude-desktop/extensions#restrict-mcp-servers).
* **`allowedPluginMcpServers`**: the Code session doesn't load MCP servers that users define on Claude Code's side. MCP servers bundled in plugins from marketplaces, or in plugins users install themselves, connect only when their URL matches an entry. No such plugin's local (stdio) server is admitted, and an empty list admits none. Your managed servers and the servers from the organization plugins directory still load. If `isLocalDevMcpEnabled` is also `false`, that directory's `.mcpb` and `.dxt` files don't start.
* **`deniedPluginMcpServers`**: when the key is unset or its list is empty, the app sets no `deniedMcpServers` list. When the value is not a list, or holds an entry that the app can't read, the app sets a list whose one entry is `*`, a pattern that matches every URL. See the [`deniedPluginMcpServers` reference](/docs/third-party/claude-desktop/configuration#deniedpluginmcpservers) for what the setting does and what an entry matches.