# Start Code sessions through a corporate launcher
Source: https://claude.com/docs/third-party/claude-desktop/code-launcher

Have Claude Desktop on 3P start Code sessions through your organization's launcher, on devices and SSH hosts, and fix sessions that don't start

If your organization starts Claude Code through a [corporate launcher](https://code.claude.com/docs/en/corporate-launcher), [Code](/docs/third-party/claude-desktop/code) sessions in Claude Desktop can go through it too. Sessions on a Windows device itself, in WSL, and on a Windows host over SSH start without a launcher.

## Set up the launcher

**1. Turn on the launcher in Claude Desktop**

In Claude Desktop's configuration, set [`claudeCodeProcessWrapperEnabled`](/docs/third-party/claude-desktop/configuration#claudecodeprocesswrapperenabled) to `true`. Without it, Claude Desktop starts Claude Code directly.

If the device's managed profile sets `bootstrapUrl`, also return `claudeCodeProcessWrapperEnabled` from your [bootstrap server](/docs/third-party/claude-desktop/bootstrap), because a response that leaves out that key turns the launcher off. You can also [keep users from turning the launcher off](#keep-users-from-turning-the-launcher-off).

**2. Name the launcher in Claude Code managed settings**

In Claude Code's managed settings, name the launcher with `processWrapper`, or with `CLAUDE_CODE_PROCESS_WRAPPER` in the `env` block. Name the launcher where the session runs:

* **On a macOS or Linux device**: in that device's Claude Code managed settings, not in server-managed settings or the user's own settings
* **On a macOS or Linux host over SSH**, from any device, Windows included: in the host's Claude Code `managed-settings.json` file or `managed-settings.d` folder, not in a configuration profile

New managed settings can replace Claude Desktop's policy, including the sandbox, so follow [Add a key to Claude Code managed settings](/docs/third-party/claude-desktop/code-managed-settings).

**3. Have the launcher supply what Claude Code needs**

Code sessions still use the provider and endpoint in Claude Desktop's configuration, but Claude Desktop passes no inference credential and no [`inferenceCustomHeaders`](/docs/third-party/claude-desktop/configuration#inferencecustomheaders) to Claude Code when the launcher starts it. Have the launcher do the following:

* **Set a credential** in Claude Code's environment, such as `ANTHROPIC_AUTH_TOKEN` for a gateway or the variable that your provider's credential uses
* **Pass on the `ANTHROPIC_BASE_URL`** that it receives, or set your gateway's address in its place
* **Pass on the other environment variables** that it receives. Without those variables, Claude Code doesn't receive some [Always applied](/docs/third-party/claude-desktop/code-keys#always-applied) keys, and some Claude Code features that those variables turn off stay on.
* **Run the Claude Code engine at the path that Claude Desktop passes**, as the [launcher contract](https://code.claude.com/docs/en/corporate-launcher#the-launcher-contract) says, and not another copy of Claude Code
* **On an SSH host**, pass [the version check](#the-version-check-on-an-ssh-host)

**4. Check the credential in a Code session**

Start a Code session and send a message. With no credential, the session still starts, and each reply fails with a message that Claude Code has no working credentials.

The Claude tab, the connection test, and session titles don't go through the launcher. They use the credential in Claude Desktop's configuration, so a passing connection test doesn't show that the launcher supplies one.

## Devices that skip the corporate launcher

An SSH host's managed settings alone can't make Claude Desktop's sessions use the launcher. Any device where `claudeCodeProcessWrapperEnabled` is `false` or missing, managed by you or not, doesn't use a launcher that the host's settings name.

* **The inference credential in that device's configuration is a [kind that is refused on a remote host](/docs/third-party/claude-desktop/ssh-remote-sessions#inference-credentials-on-the-remote-host)**: Claude Desktop refuses the SSH session at the start
* **The credential is any other kind**: Claude Desktop starts the Claude Code engine on the host directly, with that credential or with [the user's AWS or Google sign-in on the host](/docs/third-party/claude-desktop/ssh-remote-sessions#sign-in-on-the-host-with-aws-or-google)

### Keep users from turning the launcher off

Set `claudeCodeProcessWrapperEnabled` in the device's [managed profile](/docs/third-party/claude-desktop/admin-console-migration#devices-with-a-managed-profile), which users can't change. Put the key in the same profile as the other app-behavior keys that you use. If the profile sets any key that isn't an [app-behavior key](/docs/third-party/claude-desktop/mdm#update-keys-and-managed-precedence), also [keep the device on its managed profile](/docs/third-party/claude-desktop/admin-console-sign-in#keep-a-device-on-its-managed-profile).

## The version check on an SSH host

Claude Desktop's [remote server](/docs/third-party/claude-desktop/ssh-remote-sessions#how-a-remote-session-works) on the host runs the launcher with the Claude Code engine's path and `--version`. It does so, with a time limit, when Claude Desktop places the engine on the host or checks the one that is there.

Have the launcher run that path with `--version` and exit with Claude Code's status. Claude Desktop passes this run none of the variables that it sets for a session, such as `ANTHROPIC_BASE_URL`, so the launcher must not fail this run because they are missing.

If the run doesn't end with status 0 within the limit, the session doesn't start. If the run failed before the limit, Claude Desktop shows the card `Your organization's launcher on <host> didn't start Claude Code during setup`.

## A launcher that runs its own copy of Claude Code

Where a launcher on an SSH host has to run its own copy of Claude Code, such as one built into a container image, Claude Desktop accepts the version that it passed and up to 30 patch releases after it. Claude Desktop doesn't accept a pre-release build or a release that needs a newer Claude Desktop.

These versions of Claude Desktop also accept earlier releases of Claude Code:

* **20.3155.0 to 20.12914.0**: up to 13 patch releases earlier. These versions pass 2.1.358, so they accept 2.1.345 to 2.1.388. A later version of Claude Desktop can go back to 10.
* **From 19.28495.1 and before 20.3155.0**: up to 10 patch releases earlier, but none before 2.1.341. For example, a version that passes 2.1.355 accepts 2.1.345 to 2.1.385.

Claude Desktop still accepts only the version that it passed in these cases:

* A launcher on the device itself
* A device where [`sshHostProgramsPreinstalled`](/docs/third-party/claude-desktop/configuration#sshhostprogramspreinstalled) is `true`
* A device that gets its configuration from the [Enterprise Admin Console](/docs/third-party/claude-desktop/admin-console)
* A device that runs a Claude Desktop version before 18.35363.0

Where the launcher runs its own copy, do the following:

* **Update the launcher's copy before devices update.** Each Claude Desktop update can raise the version that it passes. Under each release, the [Claude Desktop release notes](/docs/cowork/changelog) give the `Bundled Claude Code version`.
* **Have the launcher pass on every option and every environment variable that it receives.** Before Claude Desktop sends the first message to a release other than the one it passed, it checks that Claude Code received the `--settings` and `--managed-settings` options and that Claude Code's usage analytics are off.

If one of these checks fails, Claude Desktop stops the process and shows the card `Your organization's launcher started a different Claude Code version`, and the card's details say which check failed.

## Renew the gateway token that a launcher sets on macOS

Requires Claude Desktop 18.35363.0 or later.

When the gateway token that the launcher set expires, replies fail until the user selects **Try again**. Claude Code can renew the token itself if the gateway's address uses HTTPS:

1. In the launcher, export `CLAUDE_CODE_LAUNCHER_RUNS_API_KEY_HELPER=1`.
2. In the device's Claude Code managed settings, set [`apiKeyHelper`](https://code.claude.com/docs/en/settings-reference#apikeyhelper) to the full path of a command that prints a fresh token and nothing else, and never prompts.
3. Set permissions so that only root can change the command's file, the settings file, and the folders that hold them.

## A launcher with its own sandbox on macOS

If your launcher starts Claude Code inside your own sandbox, such as a `sandbox-exec` profile, also complete each of these tasks.

### Turn off the Claude Code sandbox

If your launcher starts Claude Code inside your own sandbox, set [`"sandbox": { "enabled": false }`](https://code.claude.com/docs/en/settings-reference#sandbox-enabled) in the device's Claude Code managed settings. Without the setting, shell commands can fail with `sandbox_apply: Operation not permitted`.

> [!WARNING]
>
> With `sandbox.enabled` set to `false`, only your sandbox confines shell commands. The setting applies to every Claude Code session on the device, so a session that starts without the launcher has no sandbox.

### Pass certificates as files

In a launcher with its own sandbox, export these variables where they apply:

* **`CLAUDE_CODE_CLIENT_CERT` and `CLAUDE_CODE_CLIENT_KEY`**: if your gateway asks for a [client certificate](https://code.claude.com/docs/en/network-config#mtls-authentication)
* **`NODE_EXTRA_CA_CERTS`**: if your gateway's certificate authority is your organization's own

### Allow what Claude Code needs

In your launcher's sandbox, allow at least the following, on top of Apple's `bsd.sb` profile and `process-fork`:

* **Run and read**: the engine that Claude Desktop passes to the launcher (a path under `~/Library/Application Support/Claude-3p/claude-code/`), `/bin/sh`, `/bin/bash` (`/bin/sh` runs it), `/usr/bin/plutil`, the user's login shell, your `apiKeyHelper` command, and the programs that users' commands need, such as `git`, each by its resolved path
* **Read**: the certificate files, `/etc/hosts`, `/Library/Application Support/ClaudeCode/`, `~/Library/Application Support/Claude-3p/local-agent-mode-sessions/`, `com.anthropic.claudecode.plist` under `/Library/Managed Preferences/`, `~/Library/Caches/claude-hostloop-plugins/`, and the owner and permissions of `/`, `/Library`, `/Library/Application Support`, and `/Library/Managed Preferences`
* **Write**: the project folder, `~/.claude`, `~/.claude.json` with its `.lock` and `.tmp.*` files, `$TMPDIR`, `/private/tmp/claude-<uid>/`, and `/private/tmp/claude-*-cwd`
* **Connect**: your gateway, and `/private/var/run/mDNSResponder` to look up its name

### Protect Claude Desktop's temporary files

Claude Desktop and macOS's developer tools also use files in the user's temporary folder, outside your sandbox. To keep Claude's commands from changing those files, add this rule to a `sandbox-exec` profile, after the rules that allow writes:

```text theme={null}
(deny file-write* (regex #"^/private/var/folders/[^/]+/[^/]+/T/(\.?com\.anthropic\.|android-setup\.|ccd-|claude-|dxt-|hlsp-|mcpb-|xcrun_db)"))
```

### Plan for what commands can reach

A launcher's `sandbox-exec` profile gives the commands that Claude runs the same access as Claude Code:

* **The certificate files**: commands can read them, so use a client certificate for that device or user alone
* **The user's Claude Code settings**: commands can change them, in `~/.claude` and `~/.claude.json`
* **The user's temporary folder**: commands can change the files that other programs keep there
* **The repository's Git configuration**: keep commands from writing `.git/config` and `.git/hooks`, and from moving `.git`, as [Claude Code's own sandbox does](https://code.claude.com/docs/en/sandbox-environments#what-the-runtime-blocks-on-its-own), which denies other paths there too. Match these by pattern, not by one full path. Commands that run `git init`, `git clone`, `git remote add`, or `git worktree add` then fail
* **The repository's Claude Code settings**: a command can add a worktree hook there, and Claude Desktop runs that hook outside your sandbox unless you set `allowManagedHooksOnly` to `true` in Claude Code's managed settings

### Turn off tools that run outside your sandbox

Claude Desktop itself runs some of Claude's tools, outside the launcher and your sandbox. These are among them:

* **The development server for the Browser pane, and the Terminal pane's tools**: add `mcp__Claude_Browser__preview_start` and `mcp__terminal` to [`disabledBuiltinTools`](/docs/third-party/claude-desktop/configuration#disabledbuiltintools)
* **The pull request tools, and the tools that act on the Mac, such as showing a file in Finder**: add `mcp__ccd_pr` and `mcp__ccd_host` to `disabledBuiltinTools`
* **Worktree hooks of a repository or a user's plugin**: set `allowManagedHooksOnly` in Claude Code's managed settings. See [Turn off user hooks](/docs/third-party/claude-desktop/hooks#turn-off-user-hooks) for what else it stops
* **Users' local MCP servers**: set [`isLocalDevMcpEnabled`](/docs/third-party/claude-desktop/configuration#islocaldevmcpenabled) to `false`, which also stops local servers inside your sandbox

## Troubleshoot the launcher

A session doesn't start if Claude Desktop can't use the launcher you named. Check these causes, among others:

* **The launcher file or value**: the file is missing or isn't executable, or the value doesn't follow Claude Code's [launcher value format](https://code.claude.com/docs/en/corporate-launcher#format-of-the-launcher-value)
* **The version that the launcher runs**: if the launcher runs a version that Claude Desktop doesn't accept, Claude Desktop shows a card, such as one of these:

  * **A version that starts**: Claude Desktop stops that process and shows the card `Your organization's launcher started a different Claude Code version`. The card's details name the version or versions that Claude Desktop accepts.
  * **A much older version**: that version can exit at once because it doesn't know an option that Claude Desktop passes. Claude Desktop then shows the card `Your organization's launcher didn't start Claude Code`.

  Sending another message brings the same card. Over SSH, the card's title also names the host.
* **The checks on an SSH host**: see [The version check on an SSH host](#the-version-check-on-an-ssh-host) and [A launcher that runs its own copy of Claude Code](#a-launcher-that-runs-its-own-copy-of-claude-code)