# Add a key to Claude Code managed settings
Source: https://claude.com/docs/third-party/claude-desktop/code-managed-settings

Deploy a Claude Code setting to devices or SSH hosts, keep your Claude Desktop policy in effect, and check the side effects before you deploy.

Claude Code managed settings are an administrator policy for Claude Code, separate from your Claude Desktop configuration. Follow these steps when a guide for Claude Desktop on third-party (3P) has you put a key or an environment variable in those settings.

## Deploy the key

Deploy the key to the device, SSH host, or Windows Subsystem for Linux (WSL) distribution that the guide names.

**1. Look for existing managed settings**

Check [Claude Code's policy locations](https://code.claude.com/docs/en/managed-settings#where-each-mechanism-stores-the-policy), which differ from [Claude Desktop's](/docs/third-party/claude-desktop/configuration-format#where-claude-desktop-reads-configuration-on-a-device):

* **macOS**: `/Library/Application Support/ClaudeCode/managed-settings.json`, or a configuration profile for Claude Code
* **Windows**: `C:\Program Files\ClaudeCode\managed-settings.json`, or the `Settings` registry value under `HKLM\SOFTWARE\Policies\ClaudeCode`
* **Linux and WSL**: `/etc/claude-code/managed-settings.json`

Files in a `managed-settings.d` folder in the same directory also count. If the machine also has the profile or the registry value, Claude Code by default [ignores most keys](https://code.claude.com/docs/en/managed-settings#how-claude-code-combines-managed-sources) in the files. In that case, use the profile or the registry value, unless the guide rules those out.

**2. Add the key**

* **If the machine had managed settings before this change**: add the key to them. Leave `parentSettingsBehavior` as it is (set or unset). Changing it changes [how the two policies combine](/docs/third-party/claude-desktop/code#merge-the-two-policies).
* **If these are the machine's first managed settings**: put your key in them, and also set `parentSettingsBehavior` to `"merge"`

For a machine's first settings, start from this example. Put your variable in place of the `HTTPS_PROXY` line, or your key in place of the `env` block:

```json managed-settings.json theme={null}
{
  "parentSettingsBehavior": "merge",
  "env": {
    "HTTPS_PROXY": "http://proxy.example.com:8080"
  }
}
```

> [!WARNING]
>
> If you create managed settings without `"merge"`, Claude Code by default ignores the [managed policy](/docs/third-party/claude-desktop/code-keys#applied-as-managed-policy) values that Claude Desktop supplies, such as the sandbox limits and the allowed MCP servers. This happens even if the settings hold only one unrelated key.

**3. Check the side effects**

Before you deploy new managed settings, check for these cases:

* **Developers sign in to the Enterprise Admin Console from Claude Code**: also [name your organization in the managed settings](/docs/third-party/claude-desktop/admin-console-claude-code-reference#keep-managed-settings-beside-the-console), or Claude Code in the terminal and in VS Code ignores your console settings
* **You create `managed-settings.json` on a Windows device where users run WSL sessions**: the file blocks those sessions until you [allow them](https://code.claude.com/docs/en/admin-setup#wsl-sessions-in-claude-code-desktop) by setting Claude Desktop's [`disableWslSessions`](/docs/third-party/claude-desktop/configuration#disablewslsessions), an [app-behavior key](/docs/third-party/claude-desktop/mdm#update-keys-and-managed-precedence), to `false` in machine policy (`HKLM`). By default, the Windows file doesn't apply inside WSL, so your key doesn't apply to the sessions that you allow.
* **You deploy a per-user policy under `HKCU\SOFTWARE\Policies\ClaudeCode` on Windows**: copy the keys that you still need into the new settings, which take the place of that policy
* **Users applied their Claude Desktop configuration locally**: new settings on the device can [limit file downloads from SSH and WSL sessions](/docs/third-party/claude-desktop/ssh-access#downloads-when-remotefiledownloads-is-unset)

**4. Deploy the settings and check your policy**

Deploy the settings to a test machine first, and start a new Code session there. If the session shows a message that begins `Your organization's policy isn't fully applied`, see [Policy status on the device](/docs/third-party/claude-desktop/code-policy-status) or [Policy status on the remote host](/docs/third-party/claude-desktop/ssh-policy#policy-status-on-the-remote-host). Even with no message, Claude Code can still leave out part of your policy.

## Server-managed and gateway settings

By default, a Code session that gets server-managed settings or a Claude apps gateway's `code` settings ignores most keys in the device's managed settings. Add your key to the server-managed or gateway settings too, unless the guide rules those out. Those settings also apply to Claude Code outside Claude Desktop, such as in the terminal.

Where you set `parentSettingsBehavior` also differs for these sessions:

* **The Claude API is your provider**: see [Server-managed settings with the Claude API](/docs/third-party/claude-desktop/code#server-managed-settings-with-the-claude-api)
* **A Claude apps gateway sends `code` settings**: see [Code settings from a Claude apps gateway](/docs/third-party/claude-desktop/code#code-settings-from-a-claude-apps-gateway)