# Claude Code mods
Source: https://claude.com/docs/third-party/claude-desktop/code-mods

Stop user-installed Claude Code mods from loading in Claude Desktop on 3P, and see what a mod can do without a user's approval

[Code](/docs/third-party/claude-desktop/code) sessions support Claude Code [mods](https://code.claude.com/docs/en/plugins/mods/overview), code that a plugin runs inside Claude Code, and users can load their own. A mod runs as the user, outside the sandbox, and [can act without approval](#what-a-mod-can-do-without-approval). Mods load in both tabs:

* **Code sessions**: in **Auto mode** and bypass permissions mode, Claude Code [can load a mod that Claude writes during a Code session without asking the user](https://code.claude.com/docs/en/plugins/mods/create#sessions-that-skip-the-approval)
* **Tasks and [Chat](/docs/third-party/claude-desktop/chat) conversations**: they load mods from plugins users add themselves and [plugins from your marketplaces](/docs/third-party/claude-desktop/plugin-marketplaces)

## Stop user-installed mods from loading

To stop users' own mods from loading in local Code sessions, tasks, and Chat conversations, deploy this Claude Code managed-settings file on each device. This file also stops mods in plugins from your marketplaces.

```json managed-settings.json theme={null}
{
  "parentSettingsBehavior": "merge",
  "pluginConfigs": {
    "cc-plugin-sec-default@builtin": {
      "options": {
        "allowManagedModsOnly": true
      }
    }
  }
}
```

Check these points as you deploy the file:

* **Follow [Add a key to Claude Code managed settings](/docs/third-party/claude-desktop/code-managed-settings) on each device.** If you set these keys in [server-managed settings](https://code.claude.com/docs/en/server-managed-settings) or in a Claude apps gateway's [`code` settings](https://code.claude.com/docs/en/claude-apps-gateway-config#apply-code-settings-in-the-code-tab) instead, they don't reach tasks or Chat conversations, and users' mods still load there.
* **In new settings, keep `parentSettingsBehavior`.** Without it, the settings can replace Claude Desktop's policy, including the sandbox. In tasks, without it, Claude doesn't ask for approval before a tool call that matches an argument-scoped [`builtinToolPolicy`](/docs/third-party/claude-desktop/configuration#builtintoolpolicy) rule such as `Read(//**/.env)` set to `"ask"`.
* **Leave out `disableSideloadFlags`**, which a longer sample in the Claude Code docs includes. With it, Code sessions start without the skills, organization plugins, and uploaded plugins that Claude Desktop delivers.
* **Optionally, remove the `/plugin-authoring` command**, which has Claude write a mod. Add `"enabledPlugins": { "cc-plugin-plugin-authoring@builtin": false }` to the file.

[Manage mods for your organization](https://code.claude.com/docs/en/plugins/mods/admin) covers the other controls.

A mod in a plugin that Claude Desktop copies to an SSH host doesn't load there (see [Plugin hooks on the remote host](/docs/third-party/claude-desktop/ssh-plugins#plugin-hooks-on-the-remote-host)). Mods in plugins that a user installs on the host itself are governed by the host's managed settings.

## What a mod can do without approval

A mod's code runs as the user, [outside the sandbox](https://code.claude.com/docs/en/sandbox-reference#what-runs-outside-the-sandbox). It can read and write files, run programs, and make network requests itself, and your tool policies don't apply to those actions. For example, in a Code session it can reach hosts that aren't in [`allowedEgressHosts`](/docs/third-party/claude-desktop/configuration#allowedegresshosts).

### Tool calls that a mod makes

A mod can also call the session's tools, such as the shell tool (`Bash`) or a connector tool. Claude Code doesn't ask the user to approve a call that a mod makes itself. In local Code sessions, tasks, and Chat conversations, your policy for the tool decides whether that call runs:

* **No policy**: the mod's call can run with no prompt. The write tools of [built-in connectors](/docs/third-party/claude-desktop/built-in-connectors#approvals-for-built-in-tools) need approval by default, so Claude Desktop refuses a mod's own calls to them in every permission mode, Auto mode included.
* **`"allow"`** in [`toolPolicy`](/docs/third-party/claude-desktop/configuration#tool-permissions-for-managed-mcp-servers): the mod's call can run with no prompt, even in Code sessions, where `"allow"` doesn't pre-approve Claude's own calls
* **`"ask"`** in `toolPolicy` or [`orgPluginSettings`](/docs/third-party/claude-desktop/configuration#orgpluginsettings), or for a tool name, such as `Bash`, in [`builtinToolPolicy`](/docs/third-party/claude-desktop/configuration#builtintoolpolicy): Claude Desktop refuses the mod's call, and the user sees no prompt. To check for a refusal, search `main.log` in the [logs directory](/docs/third-party/claude-desktop/data-storage#where-data-lives) for `refused a plugin's own call`. Claude's own calls to the tool still prompt the user each time.
* **Blocked**, by `"blocked"` in `toolPolicy` or `orgPluginSettings`, or by the tool's name in [`disabledBuiltinTools`](/docs/third-party/claude-desktop/configuration#disabledbuiltintools): a mod can't call the tool

Your policy also applies to mods in [plugins from your marketplaces](/docs/third-party/claude-desktop/plugin-marketplaces). For a tool that a mod must never call, even with the user's approval, block the tool.

In **Auto mode**, in both tabs, the safety classifier doesn't review a mod's calls, so your [Auto mode rules](/docs/third-party/claude-desktop/auto-mode#tune-the-auto-mode-classifier) don't apply to them.

### Actions without a tool call

Your tool policies don't cover what a mod or a hook does without calling a tool. To control that, limit which mods and hooks run: see [Stop user-installed mods from loading](#stop-user-installed-mods-from-loading) and [Turn off user hooks](/docs/third-party/claude-desktop/hooks#turn-off-user-hooks). To limit which plugins users can add, see [Controlling user extensions](/docs/third-party/claude-desktop/extensions#controlling-user-extensions).