# Policy status on the device
Source: https://claude.com/docs/third-party/claude-desktop/code-policy-status

Find out when Claude Code managed settings replace your Claude Desktop policy on a device, fix the cause, and monitor it from your collector

Claude Desktop checks whether Claude Code managed settings replace your policy on the device. Each time it starts Claude Code on the device for a session in the Claude or Code tab, it asks Claude Code whether Claude Code applies the [managed policy](/docs/third-party/claude-desktop/code-keys#applied-as-managed-policy) values that Claude Desktop sent. Requires Claude Desktop 5.1231.0 or later.

> [!NOTE]
>
> These sessions have their own check:
>
> * **A session over SSH**: see [Policy status on the remote host](/docs/third-party/claude-desktop/ssh-policy#policy-status-on-the-remote-host)
> * **A Code session in WSL**: see [Policy status in WSL](#policy-status-in-wsl)

## How Claude Desktop reports a replaced policy

If Claude Code answers that it doesn't apply the values, Claude Desktop compares your policy with the managed settings that Claude Code applies instead. If those settings hold every limit from your policy, you get no message, warning, or event.

If a limit is missing, the session continues, and Claude Desktop reports the problem in these places:

* **In a Code session**: a message begins `Your organization's policy isn't fully applied on this computer` and names the missing limits, for example `sandbox.enabled: true`. The message leaves out some values, such as folders, commands, and addresses, so look those up in your configuration. Sessions in the Claude tab show no message.
* **On the device**: Claude Desktop writes a warning to `main.log` in the [logs directory](/docs/third-party/claude-desktop/data-storage#where-data-lives) and to the [diagnostic report](/docs/third-party/claude-desktop/installation-troubleshooting#generate-a-diagnostic-report). The warning names the affected session types, the limits that are missing, and the fix.
* **On your collector**: if you set [`otlpEndpoint`](/docs/third-party/claude-desktop/configuration#otlpendpoint), you receive a `desktop_local_policy_check_failed` event under the `service.name` value `claude-desktop`, unless you set [`otlpDesktopLogLevel`](/docs/third-party/claude-desktop/configuration#otlpdesktoploglevel) to `off`.

If Claude Code answers that it doesn't apply the values, Claude Desktop 19.56994.0 or later checks again after each turn, so the message can also appear later in a session. Once no limit is missing, a session that showed the message adds "Your organization's policy applies on this computer again."

> [!WARNING]
>
> The check passes when Claude Code applies at least one of the sent values, not necessarily all of them. Even with no message and no event, Claude Code can still leave out part of your policy.

## Apply your policy on the device

To have your Claude Desktop policy apply on the device, make a change in whichever of these supplies the device's Claude Code managed settings:

* **A `managed-settings.json` file, a configuration profile, a registry policy, or server-managed settings**: set `parentSettingsBehavior` to `"merge"` in each one that holds your Claude Code policy. Claude Code reads the key only from [the highest-priority one](https://code.claude.com/docs/en/managed-settings#how-claude-code-combines-managed-sources) that the session uses. See [Interaction with Claude Code's own managed settings](/docs/third-party/claude-desktop/code#interaction-with-claude-code%E2%80%99s-own-managed-settings).
* **A [`policyHelper`](https://code.claude.com/docs/en/settings-reference#policyhelper)**: add the limits that the message or the warning names to what the helper returns. Claude Code never merges Claude Desktop's values with a helper's output. For the settings that each of your keys produces, see [Applied as managed policy](/docs/third-party/claude-desktop/code-keys#applied-as-managed-policy). Everything that the helper returns also applies to Claude Code in the terminal and in IDEs on the device.

To check the fix, have the user start a new session of each type that the warning in `main.log` names, and then generate a [diagnostic report](/docs/third-party/claude-desktop/installation-troubleshooting#generate-a-diagnostic-report). Once no limit is missing, `managed-config.txt` in the report no longer lists the warning. `main.log` and your collector don't show the recovery.

If a policy helper returns every limit and the message still appears, update to Claude Desktop 19.56994.0 or later. Earlier versions report a replaced policy whenever a helper supplies the managed settings, including in sessions over SSH and in WSL.

## Policy check event on your collector

The `desktop_local_policy_check_failed` event carries these attributes:

* **`tab`**: `code` for a Code session, or `cowork` for a session in the Claude tab
* **`session_id`**: Claude Desktop's ID for the session that got the answer
* **`why`**: one word for the first kind of limit that is missing, such as `sent_sandbox` for the sandbox settings or `sent_rules` for permission rules, or `settings_unanswered` if Claude Code didn't say which settings it applies. Requires Claude Desktop 19.28495.1 or later

Claude Desktop sends the event when it first [finds a limit missing](#how-claude-desktop-reports-a-replaced-policy), once for Code sessions and once for sessions in the Claude tab. It sends the event again if other limits are missing later, or if a limit is missing after a restart of Claude Desktop or after the check had passed.

The event doesn't name the device. To find the device, identify the user from the event's [user attribution](/docs/third-party/claude-desktop/telemetry-export#user-attribution) attributes, and ask that user.

## Policy status in WSL

In Claude Desktop 18.19841.0 or later, Claude Desktop asks Claude Code whether it applies your policy values in a Code session in WSL each time Claude Code starts there. If Claude Code answers no, Claude Desktop 19.56994.0 or later asks again after each turn.

If Claude Code answers no and [a limit from your policy is missing](#how-claude-desktop-reports-a-replaced-policy), the session continues and shows the message under [Policy status on the remote host](/docs/third-party/claude-desktop/ssh-policy#policy-status-on-the-remote-host), with `wsl:<distribution>` in place of the host. Your collector receives the [`desktop_ssh_policy_check_failed` event](/docs/third-party/claude-desktop/ssh-policy#policy-events-in-your-collector), with `backend_kind` set to `wsl`.

To fix a distribution, set `parentSettingsBehavior` to `"merge"` in the Claude Code managed settings that the distribution uses. To check the fix, have the user start a new session.