# Sandbox and file access in Code sessions
Source: https://claude.com/docs/third-party/claude-desktop/code-sandbox

Prepare devices for the sandbox that limits shell commands in Code sessions, and see what runs outside it and which files Claude can read

In [Code](/docs/third-party/claude-desktop/code) sessions, Claude Desktop limits shell commands with two sandboxes. [`allowedEgressHosts`](/docs/third-party/claude-desktop/configuration#allowedegresshosts) produces a network sandbox, and [`allowedWorkspaceFolders`](/docs/third-party/claude-desktop/configuration#allowedworkspacefolders) produces a filesystem sandbox.

> [!NOTE]
>
> Claude Code managed settings can replace the sandbox and other policy values that Claude Desktop supplies. See [Interaction with Claude Code's own managed settings](/docs/third-party/claude-desktop/code#interaction-with-claude-code%E2%80%99s-own-managed-settings).

## Where the sandbox runs

Check each kind of machine that runs Code sessions:

* **macOS**: the network and filesystem sandboxes apply
* **Linux devices and Linux [SSH hosts](/docs/third-party/claude-desktop/ssh-policy#managed-configuration-on-the-remote-host)**: the sandboxes need [the `bubblewrap` and `socat` packages](#prepare-linux-devices-and-ssh-hosts). Without them, commands run unsandboxed.
* **Windows devices**: Claude Code doesn't sandbox shell commands. For WSL, see [WSL sessions under `allowedWorkspaceFolders`](#wsl-sessions-under-allowedworkspacefolders).

Your configuration can also leave both sandboxes off:

* **`allowedEgressHosts` contains `*` and `allowedWorkspaceFolders` is unset**: Claude Desktop turns on neither sandbox
* **The local configuration file is the device's only configuration**: an unset `allowedEgressHosts`, or one in which every entry is [an object](/docs/third-party/claude-desktop/web-tools#open-public-pages-or-package-sites), can leave both sandboxes off. See [Unset allowlist in Code sessions](/docs/third-party/claude-desktop/web-tools#unset-allowlist-in-code-sessions).

On Windows, on Linux without the packages, and with the `*` configuration, [`blockReadsOutsideWorkingDirectories`](#reads-outside-the-working-directories) still confines Claude's file tools. The key hides no files from shell commands there, and [only some commands need approval](#reads-outside-the-working-directories).

> [!WARNING]
>
> Shell commands that run unsandboxed can reach hosts outside `allowedEgressHosts`, change files outside `allowedWorkspaceFolders`, and read files outside the working directories. To keep Code off devices where the sandbox can't run, [turn off Code](/docs/third-party/claude-desktop/code#turn-off-code) in the configuration you deploy to them.
>
> On SSH hosts, you can [refuse sessions](/docs/third-party/claude-desktop/ssh-policy#refuse-sessions-on-a-host-without-a-working-sandbox) where the sandbox from your policy can't start. For what a remote session shows when it runs without the sandbox, see [Sandbox status on the remote host](/docs/third-party/claude-desktop/ssh-policy#sandbox-status-on-the-remote-host).

## Prepare Linux devices and SSH hosts

The sandbox needs Claude Code's [sandbox dependencies](https://code.claude.com/docs/en/sandbox-setup#set-up-linux-and-wsl2), the `bubblewrap` and `socat` packages. Once both are installed on the machine, every sandboxed shell command fails for a user for whom `bubblewrap` can't start.

**1. Install bubblewrap alone**

Install `bubblewrap` on the machine, and don't install `socat` yet.

**2. Sign in as a user who runs sessions**

Don't sign in as root, and don't switch to that user with `su` or `sudo`.

**3. Check that bubblewrap starts**

Run these commands in a terminal. The second command prints the exit status of the first.

```bash theme={null}
bwrap --unshare-user --unshare-net --dev-bind / / /bin/true
echo $?
```

Where your users' logins are mapped to different SELinux users, run the check as one login of each mapping.

**4. Install socat if every check passes**

Act on the exit status:

* **Every run exits with status 0**: install `socat`. On Ubuntu 24.04 and later, read [AppArmor on Ubuntu](#apparmor-on-ubuntu) first.
* **Any run exits with another status**: don't install `socat` on that machine. See [Causes that keep bubblewrap from starting](#causes-that-keep-bubblewrap-from-starting).

Without `socat`, shell commands run unsandboxed unless a setting requires the sandbox.

### Causes that keep bubblewrap from starting

You can remove the first two causes and then run the check again:

* **User namespaces aren't allowed**, for example where `user.max_user_namespaces` is `0`: you can allow them
* **AppArmor, on Ubuntu 24.04 and later**: see [AppArmor on Ubuntu](#apparmor-on-ubuntu)
* **SELinux**: even where user namespaces are allowed, SELinux can keep `bubblewrap` from starting for a login that is mapped to a confined SELinux user, such as `user_u` or `staff_u`. Where SELinux is the cause, don't install `socat`.

### AppArmor on Ubuntu

On Ubuntu 24.04 and later, AppArmor can block the sandbox even when `bubblewrap` and `socat` are installed, and shell commands then fail or run unsandboxed.

* **Ubuntu 24.04**: to allow the sandbox, see [Add an AppArmor profile for bubblewrap](https://code.claude.com/docs/en/sandbox-troubleshooting#add-an-apparmor-profile-for-bubblewrap)
* **Ubuntu 26.04**: if you add that profile, Ubuntu's own AppArmor profile for bubblewrap can replace it after any reboot or AppArmor reload, and shell commands then fail again

### WSL sessions under `allowedWorkspaceFolders`

In WSL, a Code session under `allowedWorkspaceFolders` has these requirements:

* **Folder**: the session starts only in or below a folder that an entry names inside the distribution. Such an entry starts with `/` or `~`, and `~` there means the distribution user's home.
* **Packages**: the session needs `bubblewrap` and `socat` in the distribution
* **Machine policy**: if a bootstrap server or the [Enterprise Admin Console](/docs/third-party/claude-desktop/admin-console) sent the list, machine policy (`HKLM`) must set [`disableWslSessions`](/docs/third-party/claude-desktop/configuration#disablewslsessions) to `false`, as on [a device with a profile or policy](/docs/third-party/claude-desktop/mdm#what-a-profile-or-policy-changes-on-a-device)

The entry for [`allowedWorkspaceFolders`](/docs/third-party/claude-desktop/configuration#allowedworkspacefolders) says what the sandbox covers there. Before Claude Desktop 19.28495.1, Claude Desktop refuses every WSL session while `allowedWorkspaceFolders` is set.

## Sandbox warning in local Code sessions

In Claude Desktop 18.19841.1 and later, a local Code session shows a **Claude Code notice** when the sandbox is on but doesn't start on a macOS or Linux device. Shell commands then run without the sandbox's limits, and your [collector](/docs/third-party/claude-desktop/telemetry-export#sending-telemetry-to-your-own-collector) gets no event for it.

* **The notice ends with `Cause:`**: fix that cause on the device. For missing packages, follow [Prepare Linux devices and SSH hosts](#prepare-linux-devices-and-ssh-hosts).
* **The notice has no `Cause:`**: have the user start a new session. If the notice comes back, have them send you the error from the failed command above it.

A session without the notice can still run commands unsandboxed, for example on Windows. The notice also doesn't appear where every shell command fails because `bubblewrap` can't start. For SSH hosts, see [Sandbox status on the remote host](/docs/third-party/claude-desktop/ssh-policy#sandbox-status-on-the-remote-host).

## What runs outside the sandbox

Even where the sandbox runs, these run outside it:

* [Hooks that run a command](https://code.claude.com/docs/en/hooks#hook-handler-fields)
* Local (stdio) MCP servers
* [Claude Code mods](/docs/third-party/claude-desktop/code-mods)
* [Other processes that Claude Code starts](https://code.claude.com/docs/en/sandbox-reference#what-runs-outside-the-sandbox)

> [!WARNING]
>
> All of these can reach hosts outside `allowedEgressHosts`, change files outside `allowedWorkspaceFolders`, and read files that `blockReadsOutsideWorkingDirectories` hides from shell commands.
>
> Where the sandbox runs, a command that matches [`sandbox.excludedCommands`](https://code.claude.com/docs/en/sandbox-setup#run-commands-outside-the-sandbox-with-excludedcommands) in the user's own Claude Code settings also runs [unsandboxed](#where-the-sandbox-runs), after Claude Code's regular permission flow.

If you [allow Code Mode where you require the sandbox](/docs/third-party/claude-desktop/code#allow-code-mode-where-you-require-the-sandbox), Claude's scripts also run outside the sandbox.

Claude Code's own inference, telemetry, and plugin update connections run outside the sandbox. If you turn on the [iOS Simulator](/docs/third-party/claude-desktop/code#ios-simulator), Claude's simulator tools do too.

![Diagram of a Code session where the sandbox runs. Shell commands run inside the sandbox, which limits the hosts they reach and the files they change. Outside the sandbox are hooks that run a command, local MCP servers, mods, other processes that Claude Code starts, excluded commands, and Claude Code's own connections.](https://mintcdn.com/claude-ai/a6BdppoXz6Wm4vdx/images/third-party/diagrams/code-sandbox-boundary.svg?fit=max\&auto=format\&n=a6BdppoXz6Wm4vdx\&q=85\&s=67fb364b98d6ac42e607cc1aa8a1152b)

Take these steps to limit which hooks, local MCP servers, and mods run:

* Follow [Turn off user hooks](/docs/third-party/claude-desktop/hooks#turn-off-user-hooks)
* Follow [Stop user-installed mods from loading](/docs/third-party/claude-desktop/code-mods#stop-user-installed-mods-from-loading)
* Set [`isLocalDevMcpEnabled`](/docs/third-party/claude-desktop/configuration#islocaldevmcpenabled) to `false`

## Network and file limits

The limits on shell commands need a [running sandbox](#where-the-sandbox-runs), except where a section says otherwise.

### Allowed network hosts

The network sandbox is restricted to the hosts that you list in [`allowedEgressHosts`](/docs/third-party/claude-desktop/configuration#allowedegresshosts). On a [Claude apps gateway](https://code.claude.com/docs/en/claude-apps-gateway), and before Claude Desktop 19.28495.0, use the key's [earlier name](/docs/third-party/claude-desktop/configuration#earlier-names-of-six-keys), `coworkEgressAllowedHosts`, because an earlier version of Claude Desktop ignores the newer name. A shell command or [HTTP hook](https://code.claude.com/docs/en/hooks#http-hook-fields) that calls your inference provider, `api.anthropic.com`, or your OTLP collector needs that host in the list.

The key also produces `WebFetch` allow rules for the same hosts, except for entries that [open a host to Web Fetch alone](/docs/third-party/claude-desktop/web-tools#open-public-pages-or-package-sites). These rules [don't block other hosts](/docs/third-party/claude-desktop/web-tools#how-the-egress-allowlist-applies-in-code-sessions).

### Allowed workspace folders

The folders that you list in [`allowedWorkspaceFolders`](/docs/third-party/claude-desktop/configuration#allowedworkspacefolders) are the allowed roots.

* **Session start**: the app refuses to start a Code session outside an allowed root
* **Shell commands**: commands can't create or change most files outside your allowed roots. Those commands can still read files outside the roots, except where [`blockReadsOutsideWorkingDirectories`](#reads-outside-the-working-directories) or a [`Read(…)` rule](#file-path-rules-and-shell-commands) hides them.
* **Claude's file tools**: the app keeps them inside the roots, apart from reads of [plugin files](#plugin-files-under-allowedworkspacefolders) and, in a local session, of Claude Code's own plan files. In **Plan** mode, Claude's file tools can also write those plan files.

### Reads outside the working directories

[`blockReadsOutsideWorkingDirectories`](/docs/third-party/claude-desktop/configuration#blockreadsoutsideworkingdirectories) limits reads outside the working directories, which are the session's folder plus your allowed roots, if any. A session can read content that steers Claude into the user's files, and the block guards against that. It doesn't guard against the user.

The key requires Claude Desktop 1.46388.1 or later. The block takes effect only in sessions that run Claude Code v2.1.257 or later. If the app cannot install its current Claude Code engine, and a session runs an engine older than v2.1.257 that is still on the device, that session runs without the block and the app logs a warning.

* **Claude's file tools**: they refuse to read outside the working directories in every permission mode. In a local session Claude also cannot read a file attached or `@`-mentioned from outside the working directories, so users should move such files into the session's folder or an allowed folder first.
* **Shell commands where the sandbox from `allowedWorkspaceFolders` or `allowedEgressHosts` is running**: the key also hides the user's home directory and similar locations, such as other users' home folders and mounted volumes. A sandboxed command can't read a hidden location, even after the user approves the command.
* **Shell commands without a running sandbox**: a shell command needs approval if Claude Code recognizes it as reading outside the working directories, or can't analyze its command line.
  * **In Auto mode with the [Claude API](/docs/third-party/claude-desktop/claude-api) as your provider**: in Claude Desktop 19.39161.0 or later, the safety classifier can approve the command without asking the user. The classifier can also do so in **Plan** mode. To have Claude Code ask the user, [turn off Auto mode](/docs/third-party/claude-desktop/auto-mode#turn-auto-mode-on-or-off).
  * **Otherwise**: Claude Code asks the user first, even in bypass permissions mode.

> [!WARNING]
>
> Claude Code can't see what a running script or other program reads. Without a running sandbox, a command such as `python3 report.py` can read outside the working directories with no prompt when the session's permission mode or permission rules allow the command.
>
> An allowed root that is or contains the home directory, such as `~` or `/Users`, leaves the home directory readable, so list folders below it.

#### What sandboxed commands can still read

Under `blockReadsOutsideWorkingDirectories`, sandboxed shell commands can still read these locations:

* System locations such as `/usr`
* The session's plugin and attachment folders, which become read-only
* The user's git configuration files (`~/.gitconfig` and the `config`, `ignore`, and `attributes` files under `~/.config/git`), which can themselves hold credentials such as tokens in remote URLs

Other files under the home folder outside the working directories are hidden from those commands, including `~/.ssh`, stored git credentials, included git configuration files, signing keys, and the target of a symlinked git configuration file. Git operations that need those files therefore fail in the session until the user re-opens the paths in their own Claude Code settings.

#### What can weaken the block

In their own Claude Code settings, the user can re-open any path, up to their whole home folder, with `sandbox.filesystem.allowRead` (shell commands) or `permissions.additionalDirectories` (file tools and shell commands). A settings file tracked in a git repository can't re-open a path.

Two Claude Code policy keys can also [weaken the block](/docs/third-party/claude-desktop/code#merge-the-two-policies).

### File path rules and shell commands

A `Read(…)` rule in [`disabledBuiltinTools`](/docs/third-party/claude-desktop/configuration#disabledbuiltintools) applies to Claude's file tools, and only in part to shell commands. Where [the sandbox that Claude Desktop turns on](#where-the-sandbox-runs) runs, it hides a folder that the rule lists by its full path, such as `Read(//srv/keys/**)`. Elsewhere, some commands read a denied file without a prompt.

> [!WARNING]
>
> Don't rely on a `Read(…)` rule, `blockReadsOutsideWorkingDirectories`, or [the sandbox](https://code.claude.com/docs/en/sandbox-reference#what-runs-outside-the-sandbox) alone, and keep files that must stay secret where the user's OS account can't read them.

## Plugin files under `allowedWorkspaceFolders`

A skill can tell Claude to read reference files from its plugin's install folder. When that folder is outside the folders that [`allowedWorkspaceFolders`](/docs/third-party/claude-desktop/configuration#allowedworkspacefolders) lists, Claude's Read, Grep, and Glob tools can still read it for these plugins:

* **Local session, [`disableSideloadFlags`](https://code.claude.com/docs/en/settings-reference#disablesideloadflags) unset or `false`**: plugins and skills that Claude Desktop delivers, plugins that users install from marketplaces, and plugins that the Claude Code managed settings on the device turn on
* **Local session, `disableSideloadFlags` set to `true`**: plugins that the Claude Code managed settings on the device set to `true` under [`enabledPlugins`](https://code.claude.com/docs/en/settings-reference#enabledplugins), and plugins that users install from marketplaces, other than marketplaces in [`allowedPluginMarketplaces`](/docs/third-party/claude-desktop/configuration#allowedpluginmarketplaces) and marketplaces added from a local folder or file
* **Session over SSH**: plugins that Claude Desktop copies to the host

Claude's Write and Edit tools are still refused in these folders. For shell commands, see [Network and file limits](#network-and-file-limits).

For some plugins, these reads require a minimum version of Claude Desktop:

* **Turned on by a Claude Code managed-settings file**: 4.23118.0
* **Turned on by a macOS configuration profile for Claude Code or an `HKLM` registry policy**: 5.1231.0
* **Installed by a user from a marketplace, where `disableSideloadFlags` is `true`**: 7.37095.0

Keep plugin folders out of `allowedWorkspaceFolders`, which is for the folders that Claude works in. A plugin's folder holds hooks and commands that Claude Code runs.

### Allow reads of plugin files

Claude can report `Path is outside the workspace folders allowed by your administrator` in a local session when it tries to read a plugin's files under `~/.claude/plugins/cache`. If the Claude Code managed settings on the device set `disableSideloadFlags` to `true`, update the device to Claude Desktop 7.37095.0 or later. If Claude still reports the message, turn that plugin on for the device:

1. In the managed-settings file, profile, or `HKLM` registry policy that sets `disableSideloadFlags`, add the plugin under `enabledPlugins` as `plugin-name@marketplace-name`, set to `true`. The marketplace's name is the `name` in its `marketplace.json` file. Claude Code then installs the plugin and keeps it on for everyone who receives those settings. Review the plugin first, because its hooks then run for those users even where [`allowManagedHooksOnly`](https://code.claude.com/docs/en/settings-reference#what-runs-under-allowmanagedhooksonly) is `true`.
2. If those settings don't register the plugin's marketplace yet, add it under [`extraKnownMarketplaces`](https://code.claude.com/docs/en/settings-reference#extraknownmarketplaces). For an example of both keys, and for what to add if you restrict marketplaces, see [Turn off user hooks](/docs/third-party/claude-desktop/hooks#turn-off-user-hooks). The example also sets `allowManagedHooksOnly`, which stops users' own hooks; these steps don't need it.
3. After the settings reach a device, ask the user to restart Claude Desktop and start a new session. If the first session still shows the message, start another.

## Saved SSH and cloud logins

In Claude Desktop 18.57950.2 and later, sandboxed commands can't read saved SSH and cloud logins, such as `~/.ssh` (apart from `known_hosts`, `allowed_signers`, and public keys), `~/.aws`, and `~/.config/gcloud`, in these cases:

* **Claude Code's own settings turn on the sandbox**: those settings can be the user's, a repository's, or your Claude Code managed settings
* **Your Claude Code managed settings tighten the sandbox**: they set `sandbox.failIfUnavailable`, `sandbox.network.allowManagedDomainsOnly`, or `sandbox.filesystem.allowManagedReadPathsOnly` to `true`, or `sandbox.allowUnsandboxedCommands` to `false`

A command such as `git push` over SSH then fails with an error that doesn't name the sandbox, such as `Permission denied (publickey)`. Where only Claude Desktop's own policy turns on the sandbox, sandboxed commands can still read these logins, unless `blockReadsOutsideWorkingDirectories` hides them.

To keep access, change the [Claude Code managed settings](/docs/third-party/claude-desktop/code#interaction-with-claude-code%E2%80%99s-own-managed-settings) where the session runs, on the device or on the SSH host. Set `parentSettingsBehavior` to `"merge"`, and add one of these:

* **The preset**: set `sandbox.credentials.preset` to `"none"`. The preset also opens Claude Code's own sign-in file, `~/.claude/.credentials.json`. While `blockReadsOutsideWorkingDirectories` is on, the preset opens nothing.
* **A list of paths**: in place of the preset, list the paths, such as `~/.ssh`, in `sandbox.filesystem.allowRead`

## Approval prompts for sandboxed commands

In **Manual** and **Accept edits** modes, many sandboxed shell commands ask the user first, because they go through Claude Code's regular permission flow. Claude Code's [`sandbox.autoAllowBashIfSandboxed`](https://code.claude.com/docs/en/settings-reference#sandbox-autoallowbashifsandboxed) setting is off by default. When it's `true`, most sandboxed commands run without asking.

While `blockReadsOutsideWorkingDirectories` is on and `sandbox.autoAllowBashIfSandboxed` is off, a sandboxed command that reads outside the working directories can ask for approval first, [even in bypass permissions mode](https://code.claude.com/docs/en/permission-modes#actions-no-mode-auto-approves).

Before you set `sandbox.autoAllowBashIfSandboxed` in Claude Code managed settings, read [Interaction with Claude Code's own managed settings](/docs/third-party/claude-desktop/code#interaction-with-claude-code%E2%80%99s-own-managed-settings), because those settings can replace the sandbox that Claude Desktop supplies.