# Configuration reference
Source: https://claude.com/docs/third-party/claude-desktop/configuration

Every managed-configuration key Claude Desktop on 3P supports, and what each key controls

| Key | Name in the app | Category | Works with (Unless a label in its entry says otherwise, a key can be set in an MDM profile or the local configuration file, or returned from a bootstrap server. A badge marks another kind of deployment that the key also works with.) |
| - | - | - | - |
| [`inferenceProvider`](#inferenceprovider) | Inference provider | Connection | Admin Console |
| [`inferenceCredentialKind`](#inferencecredentialkind) | Credential kind | Connection | Admin Console |
| [`inferenceSessionLifetimeSec`](#inferencesessionlifetimesec) | Sign-in session lifetime | Connection | Admin Console |
| [`userContentRendererUrl`](#usercontentrendererurl) | Artifact preview iframe origin | Connection | Admin Console |
| [`inferenceCustomHeaders`](#inferencecustomheaders) | Custom inference headers | Connection | Admin Console |
| [`inferenceCredentialHelper`](#inferencecredentialhelper) | Helper script | Connection | Admin Console |
| [`inferenceCredentialHelperWindows`](#inferencecredentialhelperwindows) | Helper script (Windows) | Connection | Admin Console |
| [`inferenceCredentialHelperArgs`](#inferencecredentialhelperargs) | Helper script arguments | Connection | Admin Console |
| [`inferenceCredentialHelperTtlSec`](#inferencecredentialhelperttlsec) | Helper script TTL | Connection | Admin Console |
| [`inferenceCredentialHelperTimeoutSec`](#inferencecredentialhelpertimeoutsec) | Credential helper timeout | Connection | Admin Console |
| [`inferenceCredentialHelperSilentRefreshEnabled`](#inferencecredentialhelpersilentrefreshenabled) | Re-run helper for silent refresh | Connection | Admin Console |
| [`egressProxyUrl`](#egressproxyurl) | Proxy server URL | Connection | |
| [`egressProxyPacUrl`](#egressproxypacurl) | Proxy auto-config (PAC) URL | Connection | |
| [`workspaceVmIpv6Enabled`](#workspacevmipv6enabled) Before 19.28495.0: `coworkVmIpv6Enabled` | Enable IPv6 in the workspace VM | Connection | Admin Console |
| [`inferenceGatewayBaseUrl`](#inferencegatewaybaseurl) | Gateway base URL | Connection | Admin Console |
| [`inferenceGatewayApiKey`](#inferencegatewayapikey) | Gateway API key | Connection | |
| [`inferenceGatewayAuthScheme`](#inferencegatewayauthscheme) | Gateway auth scheme | Connection | Admin Console |
| [`inferenceGatewayOidcAuthFlow`](#inferencegatewayoidcauthflow) | Gateway sign-in flow | Connection | Admin Console |
| [`inferenceGatewayOidc`](#inferencegatewayoidc) | Gateway SSO IdP (OIDC) | Connection | Admin Console |
| [`inferenceIdpAuthFlow`](#inferenceidpauthflow) | Identity provider sign-in flow | Connection | Admin Console |
| [`inferenceIdpOidc`](#inferenceidpoidc) | Identity provider (OIDC) | Connection | Admin Console |
| [`inferenceStreamIdleTimeoutSec`](#inferencestreamidletimeoutsec) | Stream idle timeout | Connection | Admin Console |
| [`inferenceGatewayAutoModeServerChecks`](#inferencegatewayautomodeserverchecks) | Server-side Auto mode checks | Connection | Admin Console |
| [`inferenceAnthropicApiKey`](#inferenceanthropicapikey) | Claude API key | Connection | |
| [`inferenceBedrockRegion`](#inferencebedrockregion) | AWS region | Connection | Admin Console |
| [`inferenceBedrockBaseUrl`](#inferencebedrockbaseurl) | Bedrock base URL | Connection | Admin Console |
| [`inferenceBedrockServiceTier`](#inferencebedrockservicetier) | Bedrock service tier | Connection | Admin Console |
| [`inferenceBedrockBearerToken`](#inferencebedrockbearertoken) | AWS bearer token | Connection | |
| [`inferenceBedrockSsoStartUrl`](#inferencebedrockssostarturl) | AWS SSO start URL | Connection | Admin Console |
| [`inferenceBedrockSsoRegion`](#inferencebedrockssoregion) | AWS SSO region | Connection | Admin Console |
| [`inferenceBedrockSsoAccountId`](#inferencebedrockssoaccountid) | AWS SSO account ID | Connection | Admin Console |
| [`inferenceBedrockSsoRoleName`](#inferencebedrockssorolename) | AWS SSO role name | Connection | Admin Console |
| [`inferenceBedrockProfile`](#inferencebedrockprofile) | AWS profile name | Connection | Admin Console |
| [`inferenceBedrockAwsDir`](#inferencebedrockawsdir) | AWS config directory | Connection | Admin Console |
| [`inferenceBedrockAwsCliPath`](#inferencebedrockawsclipath) | AWS CLI path | Connection | Admin Console |
| [`inferenceAnthropicAwsRegion`](#inferenceanthropicawsregion) | Workspace region | Connection | Admin Console |
| [`inferenceAnthropicAwsWorkspaceId`](#inferenceanthropicawsworkspaceid) | Workspace ID | Connection | Admin Console |
| [`inferenceAnthropicAwsApiKey`](#inferenceanthropicawsapikey) | AWS API key | Connection | |
| [`inferenceVertexProjectId`](#inferencevertexprojectid) | GCP project ID | Connection | Admin Console |
| [`inferenceVertexRegion`](#inferencevertexregion) | GCP region | Connection | Admin Console |
| [`inferenceVertexBaseUrl`](#inferencevertexbaseurl) | Vertex AI base URL | Connection | Admin Console |
| [`inferenceVertexOAuthClientId`](#inferencevertexoauthclientid) | Google OAuth client ID | Connection | Admin Console |
| [`inferenceVertexOAuthClientSecret`](#inferencevertexoauthclientsecret) | Google OAuth client secret | Connection | Admin Console |
| [`inferenceVertexOAuthScopes`](#inferencevertexoauthscopes) | Google OAuth scopes | Connection | Admin Console |
| [`inferenceVertexOAuthLoginHint`](#inferencevertexoauthloginhint) | Google OAuth login hint | Connection | Admin Console |
| [`inferenceVertexWorkforceAudience`](#inferencevertexworkforceaudience) | Workforce Identity audience | Connection | Admin Console |
| [`inferenceVertexWorkforceUserProject`](#inferencevertexworkforceuserproject) | Workforce Identity billing project | Connection | Admin Console |
| [`inferenceVertexWorkforceAuthFlow`](#inferencevertexworkforceauthflow) | Workforce Identity sign-in flow | Connection | Admin Console |
| [`inferenceVertexWorkforceOidc`](#inferencevertexworkforceoidc) | Workforce Identity IdP (OIDC) | Connection | Admin Console |
| [`inferenceVertexCredentialsFile`](#inferencevertexcredentialsfile) | GCP credentials file path | Connection | Admin Console |
| [`inferenceAnthropicGoogleCloudProjectId`](#inferenceanthropicgooglecloudprojectid) | Google Cloud project ID | Connection | Admin Console |
| [`inferenceAnthropicGoogleCloudWorkspaceId`](#inferenceanthropicgooglecloudworkspaceid) | Claude workspace ID | Connection | Admin Console |
| [`inferenceFoundryResource`](#inferencefoundryresource) | Azure AI Foundry resource name | Connection | Admin Console |
| [`inferenceFoundryBaseUrl`](#inferencefoundrybaseurl) | Azure AI Foundry base URL | Connection | Admin Console |
| [`inferenceFoundryApiKey`](#inferencefoundryapikey) | Azure AI Foundry API key | Connection | |
| [`inferenceFoundryTenantId`](#inferencefoundrytenantid) | Entra ID tenant ID | Connection | Admin Console |
| [`inferenceFoundryClientId`](#inferencefoundryclientid) | Entra ID client ID | Connection | Admin Console |
| [`inferenceFoundryAuthFlow`](#inferencefoundryauthflow) | Entra ID sign-in flow | Connection | Admin Console |
| [`enforceConsoleSignInOrgList`](#enforceconsolesigninorglist) | Enforce Required organization for Claude Console sign-in | Connection | |
| [`modelDiscoveryEnabled`](#modeldiscoveryenabled) | Model discovery | Connection | Admin Console |
| [`modelPrefer1mContext`](#modelprefer1mcontext) | Use 1M wherever it’s available | Connection | Admin Console |
| [`inferenceModels`](#inferencemodels) | Model list | Connection | Admin Console |
| [`deniedModels`](#deniedmodels) | Disabled models | Connection | Admin Console |
| [`defaultModelEffort`](#defaultmodeleffort) | Default model effort | Connection | Admin Console |
| [`alwaysStartWithDefaultModel`](#alwaysstartwithdefaultmodel) | Always start with the default model | Connection | Admin Console |
| [`inferenceModelPricingEnabled`](#inferencemodelpricingenabled) | Show estimated cost | Connection | Admin Console |
| [`inferenceModelPricingMultiplier`](#inferencemodelpricingmultiplier) | Price multiplier | Connection | Admin Console |
| [`inferenceModelPricing`](#inferencemodelpricing) | Model pricing | Connection | Admin Console |
| [`modelCatalogEnabled`](#modelcatalogenabled) | Model catalog metadata | Connection | |
| [`modelCatalogUrl`](#modelcatalogurl) | Model catalog URL | Connection | |
| [`coworkTabEnabled`](#coworktabenabled) | Allow tasks | Capabilities | Admin Console |
| [`isClaudeCodeForDesktopEnabled`](#isclaudecodefordesktopenabled) | Allow Code | Capabilities | Admin Console |
| [`disableDesktopLocalSessions`](#disabledesktoplocalsessions) | Disable local Code sessions | Capabilities | Admin Console |
| [`iosSimulatorEnabled`](#iossimulatorenabled) | Allow the iOS Simulator | Capabilities | Admin Console |
| [`sshHostAllowlist`](#sshhostallowlist) | SSH host allowlist | Capabilities | Admin Console |
| [`sshConfigs`](#sshconfigs) | SSH connections | Capabilities | Admin Console |
| [`sshClientPath`](#sshclientpath) | SSH client program | Capabilities | Admin Console |
| [`sshTransport`](#sshtransport) | SSH connection engine | Capabilities | Admin Console |
| [`sshHostSandboxUnavailable`](#sshhostsandboxunavailable) | When the sandbox cannot start on an SSH host | Capabilities | Admin Console |
| [`codeModeWithSandboxEnabled`](#codemodewithsandboxenabled) | Allow Code Mode where the sandbox is required | Capabilities | |
| [`remoteFileDownloads`](#remotefiledownloads) | SSH and WSL file downloads | Capabilities | Admin Console |
| [`sshHostProgramsPreinstalled`](#sshhostprogramspreinstalled) | Use preinstalled programs on SSH hosts | Capabilities | |
| [`chatTabEnabled`](#chattabenabled) | Allow Chat | Capabilities | Admin Console |
| [`desktopHome`](#desktophome) | Desktop home | Capabilities | Admin Console |
| [`disableWslSessions`](#disablewslsessions) | Block WSL sessions | Capabilities | |
| [`claudeCodeProcessWrapperEnabled`](#claudecodeprocesswrapperenabled) | Use Claude Code’s corporate launcher | Capabilities | Admin Console |
| [`allowedEgressHosts`](#allowedegresshosts) Before 19.28495.0: `coworkEgressAllowedHosts` | Allowed egress hosts | Capabilities | Admin Console |
| [`allowedWorkspaceFolders`](#allowedworkspacefolders) | Allowed workspace folders | Capabilities | Admin Console |
| [`blockReadsOutsideWorkingDirectories`](#blockreadsoutsideworkingdirectories) | Block reads outside working directories | Capabilities | Admin Console |
| [`autoModeEnabled`](#automodeenabled) | Allow Auto mode | Capabilities | Admin Console |
| [`autoModeClassifierModel`](#automodeclassifiermodel) | Auto mode classifier model | Capabilities | Admin Console |
| [`autoModeRules`](#automoderules) | Auto mode rules | Capabilities | Admin Console |
| [`disableBypassPermissionsMode`](#disablebypasspermissionsmode) | Disable bypass permissions mode | Capabilities | Admin Console |
| [`skipApprovalsEnabled`](#skipapprovalsenabled) | Allow “Skip all approvals” mode | Capabilities | Admin Console |
| [`disableBundledSkills`](#disablebundledskills) | Disable bundled skills and workflows | Capabilities | Admin Console |
| [`skillCreationEnabled`](#skillcreationenabled) | Allow user-created skills | Capabilities | Admin Console |
| [`skillScanningEnabled`](#skillscanningenabled) | Skill and plugin security scanning | Capabilities | Admin Console |
| [`userPluginMarketplacesEnabled`](#userpluginmarketplacesenabled) | Allow user-added plugin marketplaces | Capabilities | Admin Console |
| [`userPluginUploadsEnabled`](#userpluginuploadsenabled) | Allow user-added plugins | Capabilities | Admin Console |
| [`locationMetadataEnabled`](#locationmetadataenabled) | Location metadata | Capabilities | Admin Console |
| [`scheduledTasksEnabled`](#scheduledtasksenabled) | Allow scheduled tasks | Capabilities | Admin Console |
| [`projectsEnabled`](#projectsenabled) | Allow projects | Capabilities | Admin Console |
| [`managedProjects`](#managedprojects) | Managed projects | Capabilities | Admin Console |
| [`projectCoordinatorEnabled`](#projectcoordinatorenabled) | Project coordinator | Capabilities | Admin Console |
| [`incognitoChatsEnabled`](#incognitochatsenabled) | Allow incognito chats | Capabilities | Admin Console |
| [`keepAwakeEnabled`](#keepawakeenabled) | Allow keep awake | Capabilities | Admin Console |
| [`developerModeEnabled`](#developermodeenabled) | Allow Developer Mode | Capabilities | Admin Console |
| [`quickEntryDefaultShortcut`](#quickentrydefaultshortcut) | Default Quick Entry shortcut | Capabilities | Admin Console |
| [`quickEntryScreenshotsEnabled`](#quickentryscreenshotsenabled) | Allow screenshots of the screen and other apps | Capabilities | Admin Console |
| [`quickEntryFileSharingEnabled`](#quickentryfilesharingenabled) | Allow sharing files open in other apps | Capabilities | Admin Console |
| [`workspaceVmDiskSizeGB`](#workspacevmdisksizegb) Before 19.28495.0: `coworkVmDiskSizeGB` | Workspace VM disk size | Capabilities | Admin Console |
| [`skipWebFetchPreflight`](#skipwebfetchpreflight) | Skip WebFetch domain check | Capabilities | Admin Console |
| [`builtinToolPolicy`](#builtintoolpolicy) | Built-in tool policy | Capabilities | Admin Console |
| [`disabledBuiltinTools`](#disabledbuiltintools) | Disabled built-in tools | Capabilities | Admin Console |
| [`toolSearchEnabled`](#toolsearchenabled) | Enable tool search | Capabilities | Admin Console |
| [`organizationInstructions`](#organizationinstructions) | Organization instructions | Capabilities | Admin Console |
| [`requireCoworkFullVmSandbox`](#requirecoworkfullvmsandbox) | Require full VM sandbox | Capabilities | |
| [`disableDeploymentModeChooser`](#disabledeploymentmodechooser) | Disable Claude.ai sign-in | Capabilities | |
| [`deploymentMode`](#deploymentmode) | Deployment mode | Capabilities | |
| [`disableDeepLinkRegistration`](#disabledeeplinkregistration) | Disable claude:// deep-link handling | Capabilities | Admin Console |
| [`builtinBrowserEnabled`](#builtinbrowserenabled) | Allow the built-in browser | Capabilities | Admin Console |
| [`builtinBrowserDefaultDomainPolicy`](#builtinbrowserdefaultdomainpolicy) | Default site policy in the built-in browser | Capabilities | Admin Console |
| [`builtinBrowserAllowedDomains`](#builtinbrowseralloweddomains) | Allowed sites in the built-in browser | Capabilities | Admin Console |
| [`builtinBrowserBlockedDomains`](#builtinbrowserblockeddomains) | Blocked sites in the built-in browser | Capabilities | Admin Console |
| [`builtinBrowserDataImportEnabled`](#builtinbrowserdataimportenabled) | Import cookies from other browsers | Capabilities | |
| [`builtinBrowserSignInCodesEnabled`](#builtinbrowsersignincodesenabled) | One-time sign-in codes | Capabilities | |
| [`builtinBrowserClientCertificateHosts`](#builtinbrowserclientcertificatehosts) | Sites allowed a client certificate in the built-in browser and preview panes | Capabilities | |
| [`claudeAiImport`](#claudeaiimport) | Claude.ai data import | Capabilities | Admin Console |
| [`artifactsEnabled`](#artifactsenabled) | Allow Artifacts | Capabilities | Admin Console |
| [`artifactsDesignSystemPlugins`](#artifactsdesignsystemplugins) | Design systems | Capabilities | Admin Console |
| [`artifactsDesignSystemsEnabled`](#artifactsdesignsystemsenabled) | Allow design systems | Capabilities | Admin Console |
| [`artifactsDesignEnabled`](#artifactsdesignenabled) | Allow Design | Capabilities | Admin Console |
| [`artifactsSlidesEnabled`](#artifactsslidesenabled) | Allow Slides | Capabilities | Admin Console |
| [`liveArtifactsEnabled`](#liveartifactsenabled) | Allow Live Artifacts | Capabilities | Admin Console |
| [`artifactsClaudeEnabled`](#artifactsclaudeenabled) | Allow Claude in artifacts | Capabilities | Admin Console |
| [`artifactsConnectorsEnabled`](#artifactsconnectorsenabled) | Allow artifact connectors | Capabilities | Admin Console |
| [`artifactsDeviceAccessEnabled`](#artifactsdeviceaccessenabled) | Allow artifacts to use devices | Capabilities | Admin Console |
| [`artifactsEmbeddedVideosEnabled`](#artifactsembeddedvideosenabled) | Allow embedded videos in artifacts | Capabilities | Admin Console |
| [`managedMcpServers`](#managedmcpservers) | Managed MCP servers | Connectors | Admin Console |
| [`mcpPersistentAlwaysAllowEnabled`](#mcppersistentalwaysallowenabled) | Allow persistent tool approvals | Connectors | Admin Console |
| [`mcpWriteToolsAlwaysAllowEnabled`](#mcpwritetoolsalwaysallowenabled) | Allow persistent approvals for write tools | Connectors | Admin Console |
| [`mcpScheduledTaskApprovalLifetimeDays`](#mcpscheduledtaskapprovallifetimedays) | Scheduled-task tool approval lifetime | Connectors | Admin Console |
| [`mcpAppWidgetsEnabled`](#mcpappwidgetsenabled) | Interactive content | Connectors | Admin Console |
| [`mcpFileUploadsEnabled`](#mcpfileuploadsenabled) | Allow file uploads to managed MCP servers | Connectors | Admin Console |
| [`mcpFileDownloadsEnabled`](#mcpfiledownloadsenabled) | Allow file downloads from managed MCP servers | Connectors | Admin Console |
| [`mcpFileMentionsEnabled`](#mcpfilementionsenabled) | Let members add files with @ | Connectors | Admin Console |
| [`isLocalDevMcpEnabled`](#islocaldevmcpenabled) | Allow local MCP servers | Connectors | Admin Console |
| [`allowedPluginMcpServers`](#allowedpluginmcpservers) | Allowed plugin MCP servers | Connectors | Admin Console |
| [`deniedPluginMcpServers`](#deniedpluginmcpservers) | Blocked plugin MCP servers | Connectors | Admin Console |
| [`mcpToolTimeoutSec`](#mcptooltimeoutsec) | MCP tool call timeout | Connectors | Admin Console |
| [`microsoftAuthBroker`](#microsoftauthbroker) | Microsoft 365 native sign-in broker | Connectors | Admin Console |
| [`microsoftAuthDefaultAccount`](#microsoftauthdefaultaccount) | Microsoft 365 sign-in with the Windows account | Connectors | Admin Console |
| [`strictPluginOnlyCustomization`](#strictpluginonlycustomization) | Block MCP servers from users’ and repositories’ Claude Code files | Connectors | Admin Console |
| [`isDesktopExtensionEnabled`](#isdesktopextensionenabled) | Allow desktop extensions | Connectors | Admin Console |
| [`isDesktopExtensionSignatureRequired`](#isdesktopextensionsignaturerequired) | Require signed extensions | Connectors | Admin Console |
| [`deploymentOrganizationUuid`](#deploymentorganizationuuid) | Organization UUID | Telemetry & updates | Admin Console |
| [`disableEssentialTelemetry`](#disableessentialtelemetry) | Block essential telemetry | Telemetry & updates | Admin Console |
| [`disableNonessentialTelemetry`](#disablenonessentialtelemetry) | Block nonessential telemetry | Telemetry & updates | Admin Console |
| [`disableNonessentialServices`](#disablenonessentialservices) | Block nonessential services | Telemetry & updates | Admin Console |
| [`otlpEndpoint`](#otlpendpoint) | OTLP endpoint | Telemetry & updates | Admin Console |
| [`otlpProtocol`](#otlpprotocol) | OTLP protocol | Telemetry & updates | Admin Console |
| [`otlpHeaders`](#otlpheaders) | OTLP headers | Telemetry & updates | Admin Console |
| [`otlpAuthMode`](#otlpauthmode) | Collector authentication | Telemetry & updates | Admin Console |
| [`otlpHeadersHelper`](#otlpheadershelper) | OTLP headers helper script | Telemetry & updates | Admin Console |
| [`otlpResourceAttributes`](#otlpresourceattributes) | Resource attributes | Telemetry & updates | Admin Console |
| [`usageTags`](#usagetags) | Tags | Telemetry & updates | Admin Console |
| [`otlpDesktopLogLevel`](#otlpdesktoploglevel) | Desktop telemetry export level | Telemetry & updates | Admin Console |
| [`rateChatsEnabled`](#ratechatsenabled) | Rate chats | Telemetry & updates | Admin Console |
| [`otlpContentCapture`](#otlpcontentcapture) | Content capture | Telemetry & updates | Admin Console |
| [`otlpTracesEnabled`](#otlptracesenabled) | Export traces | Telemetry & updates | Admin Console |
| [`otlpAttrMaxChars`](#otlpattrmaxchars) | Telemetry attribute length limit | Telemetry & updates | Admin Console |
| [`disableAutoUpdates`](#disableautoupdates) | Block auto-updates | Telemetry & updates | Admin Console |
| [`installedUpdateEnforcementEnabled`](#installedupdateenforcementenabled) | Restart to apply installed updates | Telemetry & updates | Admin Console |
| [`installedUpdateEnforcementHours`](#installedupdateenforcementhours) | Installed-update enforcement window | Telemetry & updates | Admin Console |
| [`autoUpdaterEnforcementHours`](#autoupdaterenforcementhours) | Auto-update enforcement window | Telemetry & updates | Admin Console |
| [`autoUpdaterIdleRestartHours`](#autoupdateridlerestarthours) | Auto-update hold while Claude is in front | Telemetry & updates | Admin Console |
| [`updateViaUpdatesHost`](#updateviaupdateshost) | Check for updates on releases.claude.com | Telemetry & updates | Admin Console |
| [`releaseChannel`](#releasechannel) | Release channel | Telemetry & updates | Admin Console |
| [`relaunchEnforcementHours`](#relaunchenforcementhours) | Configuration relaunch window | Telemetry & updates | Admin Console |
| [`configRecheckIntervalMinutes`](#configrecheckintervalminutes) | Configuration re-check interval | Telemetry & updates | Admin Console |
| [`disableLocalConfigCache`](#disablelocalconfigcache) | Keep only your organization ID and restrictions on disk | Telemetry & updates | Admin Console |
| [`chatSessionRetentionDays`](#chatsessionretentiondays) | Chat retention period | Limits | Admin Console |
| [`taskSessionRetentionDays`](#tasksessionretentiondays) Before 19.28495.0: `coworkSessionRetentionDays` | Task retention period | Limits | Admin Console |
| [`codeSessionRetentionDays`](#codesessionretentiondays) | Code retention period | Limits | Admin Console |
| [`codeSessionRetentionIncludeSshAndWsl`](#codesessionretentionincludesshandwsl) | Delete idle SSH and WSL Code sessions | Limits | Admin Console |
| [`inferenceMaxTokensPerWindow`](#inferencemaxtokensperwindow) | Max tokens per window | Limits | Admin Console |
| [`inferenceTokenWindowHours`](#inferencetokenwindowhours) | Token cap window | Limits | Admin Console |
| [`inferenceTokenWarningPercent`](#inferencetokenwarningpercent) | Token limit warning | Limits | Admin Console |
| [`endUserAttribution`](#enduserattribution) | End-user attribution | Appearance | Admin Console |
| [`deploymentDisplayName`](#deploymentdisplayname) | Deployment display name | Appearance | Admin Console |
| [`deploymentDisplaySubtitle`](#deploymentdisplaysubtitle) | Deployment display subtitle | Appearance | |
| [`deploymentLogo`](#deploymentlogo) | Deployment logo | Appearance | |
| [`disableConfigDeprecationWarnings`](#disableconfigdeprecationwarnings) | Hide configuration deprecation warnings | Appearance | Admin Console |
| [`organizationAnnouncement`](#organizationannouncement) | Organization announcement | Appearance | Admin Console |
| [`banner`](#banner) | Organization banner | Appearance | Admin Console |
| [`sessionStatusLine`](#sessionstatusline) | Status line | Appearance | Admin Console |
| [`disableFeatureDiscovery`](#disablefeaturediscovery) | Hide feature announcements | Appearance | Admin Console |
| [`allowedPluginMarketplaces`](#allowedpluginmarketplaces) | Plugin marketplaces | Plugins | Admin Console |
| [`orgPluginSettings`](#orgpluginsettings) | Organization plugin settings | Plugins | Admin Console |
| [`bootstrapEnabled`](#bootstrapenabled) | Use bootstrap config | Source | |
| [`bootstrapUrl`](#bootstrapurl) | Bootstrap config URL | Source | |
| [`bootstrapOidc`](#bootstrapoidc) | Bootstrap OIDC parameters | Source | |
| [`bootstrapHeaders`](#bootstrapheaders) | Bootstrap request headers | Source | |
| [`bootstrapHeadersHelper`](#bootstrapheadershelper) | Bootstrap headers helper script | Source | |
| [`trustBootstrapDelivery`](#trustbootstrapdelivery) | Trust bootstrap-delivered settings | Source | |

## Connection

### `inferenceProvider`

enumSince 1.2581.0

**Inference provider.** Selects the inference backend. Setting this key activates third-party mode.

One of: `gateway`, `anthropic`, `anthropicAws`, `bedrock`, `mantle`, `vertex`, `anthropicGoogleCloud`, `foundry`

> [accordion] More detail
>
> The app opens in third-party mode unless the user chose to sign in to Claude.ai at the login screen. `deploymentMode` at `3p`, or `disableDeploymentModeChooser`, removes that choice.
>
> When this key is unset, the app opens in standard mode unless another key, such as `bootstrapUrl`, asks for third-party mode.
>
> A misspelt value from a machine-wide MDM profile still asks for third-party mode, which then shows a configuration error. From the local configuration file or Windows policy under `HKCU`, it reads as unset.

***

### `inferenceCredentialKind`

enumSince 1.8555.0

**Credential kind.** Selects the credential source. When set, only that source is used (no fallback).

One of: `static`, `helper-script`, `interactive`, `vendor-profile`, `workforce`, `external-idp`

> [!WARNING]
>
> **Deprecated**
>
> * `inferenceCredentialKind: "interactive" together with inferenceGatewayOidc (gateway)`; use "external-idp" once every desktop in the fleet is on a release that reads it. The original combination will keep working ("interactive" with inferenceGatewayOidc is read as "external-idp"), and no end date has been set.

***

### `inferenceSessionLifetimeSec`

integerRange: 1 or moreSince 1.14271.0

**Sign-in session lifetime.** Seconds your identity provider keeps a sign-in valid. The app shows a re-authenticate banner before then.

***

### `userContentRendererUrl`

stringSince 1.24012.0

**Artifact preview iframe origin.** HTTPS origin of the server that artifact and file previews load from. Unset: [www.claudeusercontent.com](http://www.claudeusercontent.com).

***

### `inferenceCustomHeaders`

object: name → valueSince 1.8089.0

**Custom inference headers.** Extra headers sent with every model request. Routing and tenant headers only: do not put credentials here.

> [accordion] More detail
>
> This key is stored and distributed as plain configuration. For tokens, and for values that differ per user, have `inferenceCredentialHelper` print JSON with a `headers` field. Neither this key nor the helper script can give a chat, task, or Code session its own header value, but a tag in `usageTags` can. On a conflict, the helper script's header takes priority.

***

### `inferenceCredentialHelper`

string

Consent required (A value that a bootstrap server delivers applies only after the user approves it, unless machine-scoped device management set that server's address. The trustBootstrapDelivery key overrides that default. A value set in an MDM profile, the local configuration file or the Enterprise Admin Console needs no approval.)

Since 1.2581.0

**Helper script.** Absolute path to an executable that prints the credential, optionally with headers to add to every model request.

> [accordion] More detail
>
> The helper script must exit with code `0`. Its standard output must hold only one of these, with no banners, prompts or log lines:
>
> * the token by itself
> * `{"token": "...", "headers": {"Name": "Value"}}`, to also send headers with each request
>
> The app sets `CLAUDE_HELPER_CONTEXT` so that the script can decide whether to prompt the user. [Write a credential helper](https://claude.com/docs/third-party/claude-desktop/credential-helper) lists its values.

***

### `inferenceCredentialHelperWindows`

string

Consent required (A value that a bootstrap server delivers applies only after the user approves it, unless machine-scoped device management set that server's address. The trustBootstrapDelivery key overrides that default. A value set in an MDM profile, the local configuration file or the Enterprise Admin Console needs no approval.)

Since 2.2553.0

**Helper script (Windows).** Full path to the script that Windows devices run instead of Helper script. Unset: Helper script runs on every platform.

***

### `inferenceCredentialHelperArgs`

string\[]

Consent required (A value that a bootstrap server delivers applies only after the user approves it, unless machine-scoped device management set that server's address. The trustBootstrapDelivery key overrides that default. A value set in an MDM profile, the local configuration file or the Enterprise Admin Console needs no approval.)

Since 2.110.0

**Helper script arguments.** Arguments passed to the helper script, one per entry, in order. Leave unset to run it with none.

> [accordion] More detail
>
> Do not put secrets in arguments: the diagnostic report and other processes on the device can see them.
>
> A Windows `.cmd` or `.bat` helper script receives each argument in double quotes. Read it with `%~1` to strip them.

***

### `inferenceCredentialHelperTtlSec`

integerDefault: 3600

Consent required (A value that a bootstrap server delivers applies only after the user approves it, unless machine-scoped device management set that server's address. The trustBootstrapDelivery key overrides that default. A value set in an MDM profile, the local configuration file or the Enterprise Admin Console needs no approval.)

Range: 1 or moreSince 1.2581.0

**Helper script TTL.** Seconds the helper script’s output is cached. When it expires, the script runs again. Unset: 3600.

***

### `inferenceCredentialHelperTimeoutSec`

integerDefault: 60

Consent required (A value that a bootstrap server delivers applies only after the user approves it, unless machine-scoped device management set that server's address. The trustBootstrapDelivery key overrides that default. A value set in an MDM profile, the local configuration file or the Enterprise Admin Console needs no approval.)

Range: 1–600Since 1.8089.0

**Credential helper timeout.** Seconds to wait for the helper script to finish. Raise this if it opens a browser for sign-in. Unset: 60.

***

### `inferenceCredentialHelperSilentRefreshEnabled`

booleanDefault: true

Consent required (A value that a bootstrap server delivers applies only after the user approves it, unless machine-scoped device management set that server's address. The trustBootstrapDelivery key overrides that default. A value set in an MDM profile, the local configuration file or the Enterprise Admin Console needs no approval.)

Since 1.10628.0

**Re-run helper for silent refresh.** When the credential expires mid-session, run the helper script again to recover silently. Turn off if it cannot run without user input.

***

### `egressProxyUrl`

string

MDM only (You can set the key only in an MDM profile or the local configuration file. Claude Desktop ignores it in a bootstrap server's response. Where a key's description says MDM profile only, you cannot set the key in the local configuration file either.)

Since 1.44121.1

**Proxy server URL.** Send the app’s and the agent’s traffic through this HTTP proxy instead of the operating system’s proxy settings.

[Guide for this setting](/docs/third-party/claude-desktop/network-proxy)

[Admin Console](#the-works-with-column): Not available.

> [accordion] More detail
>
> This sets a route. It is not a network access control. If the proxy is unreachable, requests fail instead of connecting directly.
>
> **Not proxied:** the workspace VM on Linux, EDR sensors, credential and header helper scripts, update downloads, the OS identity broker and the system browser.
>
> SOCKS proxies and embedded credentials (`user:pass@`) are rejected.
>
> In an MDM profile of only app-behavior keys, the app ignores user or server values that could undo this key. Set any you use in MDM. [See which](https://claude.com/docs/third-party/claude-desktop/mdm#update-keys-and-managed-precedence).

***

### `egressProxyPacUrl`

string

MDM only (You can set the key only in an MDM profile or the local configuration file. Claude Desktop ignores it in a bootstrap server's response. Where a key's description says MDM profile only, you cannot set the key in the local configuration file either.)

Since 1.44121.1

**Proxy auto-config (PAC) URL.** URL of a PAC file that decides the proxy per request. Wins over the proxy server URL when both are set.

[Guide for this setting](/docs/third-party/claude-desktop/network-proxy)

[Admin Console](#the-works-with-column): Not available.

> [accordion] More detail
>
> If the PAC file can't be fetched, the app goes direct. On macOS and Windows, Claude's VM gets a copy at each start. If that fails, it goes direct until the next. If that's unacceptable, block direct connections.
>
> For your inference endpoint, return HTTP `PROXY host:port`. `DIRECT` or only `SOCKS` means none. If `DIRECT` follows a down proxy, new Code sessions skip it fully until it's back. They can skip it per `DIRECT` host: plugin marketplaces, `api.`, `codeload.`, `uploads.`, `gist.github.com`. `github.com` and other subdomains need `DIRECT` for it and all four.
>
> What skips `egressProxyUrl`, like EDR, skips the PAC file too.
>
> In an MDM profile of only app-behavior keys, the app ignores user or server values that could undo this key. Set any you use in MDM. [See which](https://claude.com/docs/third-party/claude-desktop/mdm#update-keys-and-managed-precedence).

***

### `workspaceVmIpv6Enabled`

booleanSince 1.52386.0

Before Claude Desktop 19.28495.0, this key's name is `coworkVmIpv6Enabled`. Later versions read both names.

**Enable IPv6 in the workspace VM.** Give the workspace VM an IPv6 address so Claude’s tools can reach IPv6-only hosts through the device. macOS and Windows only.

> [accordion] More detail
>
> IPv6 works in the VM only where the device's own IPv6 works.
>
> This is not a network access control. `allowedEgressHosts` still decides which hosts tools can reach, by name, over either protocol. It does not accept IPv6 addresses. Make sure your network filters the allowed hosts over IPv6 the way you intend.

***

### Gateway

#### `inferenceGatewayBaseUrl`

string

Consent required (A value that a bootstrap server delivers applies only after the user approves it, unless machine-scoped device management set that server's address. The trustBootstrapDelivery key overrides that default. A value set in an MDM profile, the local configuration file or the Enterprise Admin Console needs no approval.)

Origin-pinned (A URL that a bootstrap server delivers must share the origin of bootstrapUrl, or Claude Desktop drops it. The limit is lifted when bootstrapOidc is set, and it does not apply to a value set in an MDM profile, the local configuration file or the Enterprise Admin Console.)

Since 1.2581.0

**Gateway base URL.** Full URL of the inference gateway endpoint.

***

#### `inferenceGatewayApiKey`

stringSince 1.2581.0

**Gateway API key.** API key for the configured inference gateway.

[Admin Console](#the-works-with-column): Not available.

***

#### `inferenceGatewayAuthScheme`

enumDefault: bearerSince 1.3036.0

**Gateway auth scheme.** How the gateway credential is sent on the wire (Authorization: Bearer vs x-api-key header).

One of: `bearer` (default), `x-api-key`

> [!WARNING]
>
> **Deprecated**
>
> * `inferenceGatewayAuthScheme: "sso"`; use inferenceCredentialKind: "interactive". The original value will keep working, and no end date has been set.

***

#### `inferenceGatewayOidcAuthFlow`

enumSince 1.25927.0

**Gateway sign-in flow.** How the IdP sign-in runs: system browser (default) or the OS Microsoft Entra broker.

One of: `browser`, `broker`

> [!WARNING]
>
> **Deprecated**
>
> * Use inferenceIdpAuthFlow together with inferenceIdpOidc once every desktop in the fleet is on a release that reads them. The original key will keep working, and no end date has been set.

> [accordion] More detail
>
> * **`browser`:** register the redirect URI `http://127.0.0.1:<port>/callback` with your identity provider (for Entra, `http://127.0.0.1/callback`).
> * **`broker`:** uses Web Account Manager on Windows or Company Portal on macOS, and does not work on Linux. It can satisfy Conditional Access device and token-protection policies.
>
> `broker` needs Microsoft Entra ID, with the `issuer` in `inferenceGatewayOidc` set to `https://login.microsoftonline.com/{tenant-id}/v2.0`. Add the redirect URIs from [Register the Entra ID application](https://claude.com/docs/third-party/claude-desktop/entra-broker#register-the-entra-id-application).

***

#### `inferenceGatewayOidc`

object

Consent required (A value that a bootstrap server delivers applies only after the user approves it, unless machine-scoped device management set that server's address. The trustBootstrapDelivery key overrides that default. A value set in an MDM profile, the local configuration file or the Enterprise Admin Console needs no approval.)

Since 1.6889.0

**Gateway SSO IdP (OIDC).** External IdP for gateway sign-in. The user’s token from this issuer is sent to the gateway as the Bearer credential.

> [!WARNING]
>
> **Deprecated**
>
> * Use inferenceIdpOidc with inferenceCredentialKind: "external-idp" once every desktop in the fleet is on a release that reads them. The original key will keep working, and no end date has been set.

[Guide for this setting](/docs/third-party/claude-desktop/gateway#single-sign-on-with-your-identity-provider)

> [accordion] More detail
>
> Used with `inferenceCredentialKind` set to `interactive`. Leave it unset for a gateway that runs its own sign-in and serves `<baseUrl>/.well-known/oauth-authorization-server`.
>
> Your gateway must check the token's audience (`aud`). Otherwise it accepts any token from your tenant.
>
> Register the redirect URI given under `inferenceGatewayOidcAuthFlow`.

> [accordion] Child attributes (12)
>
> **clientId** `string` *required*
>
> OAuth client ID of the desktop app registration at your identity provider (public client, PKCE).
>
> **issuer** `string`
>
> HTTPS issuer with OIDC discovery. Set this, or set the authorization and token URLs instead.
>
> > [accordion] More detail
> >
> > Enter your identity provider's discovery URL without `/.well-known/openid-configuration`. End it with a slash if the `issuer` value in the discovery document ends with a slash.
>
> **authorizationUrl** `string`
>
> HTTPS authorization endpoint. Used with the token URL when no issuer is set.
>
> **tokenUrl** `string`
>
> HTTPS token endpoint. Used with the authorization URL when no issuer is set.
>
> **bearerTokenType** `enum` (default: id_token)
>
> Which token to send as the bearer. Use access token for a gateway, proxy, or server that validates as an OAuth resource server.
>
> One of: `id_token` (default), `access_token`
>
> > [accordion] More detail
> >
> > An ID token's audience (`aud`) is `clientId`. An access token's audience must be your gateway, proxy, or server.
> >
> > With Entra ID the scopes decide the audience, so add its API scope to `scopes`, such as `api://<server-app-id>/.default`.
>
> **scopes** `string`
>
> Space-separated. Access-token mode: add your gateway, proxy, or server’s API scope, and the app adds offline_access unless turned off below.
>
> > [accordion] More detail
> >
> > When unset, the browser sign-in requests `openid profile email offline_access`.
> >
> > In ID-token mode, `offline_access` is not added to scopes that you set. Include it yourself, or users sign in again each time the token expires.
>
> **appendOfflineAccess** `boolean` (default: true)
>
> In access-token mode, add offline_access to scopes so the identity provider returns a refresh token for silent refresh.
>
> > [accordion] More detail
> >
> > Turn off only if your authorization server rejects `offline_access` as an unknown scope. Then add the server’s own refresh-token scope to `scopes`.
>
> **resource** `string`
>
> Access-token audience of the gateway or proxy: an https URL or an AD FS relying-party identifier. Leave unset for Entra ID.
>
> > [accordion] More detail
> >
> > Use it only with `bearerTokenType` set to `access_token`, and only if your identity provider supports RFC 8707. After you change it, users must sign in again.
> >
> > For AD FS, enter one of the relying-party trust's identifiers. A value with no scheme is sent as `https://<value>`, so a plain name or GUID does not match. Add an `https://…` or `urn:…` identifier to the trust and enter that.
>
> **redirectPort** `integer`
>
> Fixed loopback port for the sign-in redirect. Leave unset to use a free port each time.
>
> > [accordion] More detail
> >
> > Leave unset for Entra ID, which accepts any loopback port. Set it for an identity provider that requires an exact port match, such as Okta. Register `http://127.0.0.1:<port>/callback` there, or `http://localhost:<port>/callback` if `redirectHost` is `localhost`.
>
> **redirectHost** `enum`
>
> Use localhost only if your IdP’s registered redirect URI specifies it.
>
> One of: `127.0.0.1`, `localhost`
>
> **additionalRedirectReferrerHosts** `string`
>
> Space-separated hostnames also accepted as the referrer of the sign-in callback, besides the authorization URL’s host.
>
> > [accordion] More detail
> >
> > If the app rejects the sign-in callback because of its referrer, the app log names the rejected host. Add that hostname here.
>
> **browserFallback** `boolean`
>
> With the broker sign-in flow, continue in the system browser if the OS broker is missing or reports a fault.
>
> > [accordion] More detail
> >
> > Register the redirect URIs of both flows, and leave `resource` unset. After a fallback, the app stores any refresh token that the identity provider returns. A Conditional Access policy that checks the device can refuse the browser sign-in.

***

#### `inferenceIdpAuthFlow`

enumSince 2.7032.0

**Identity provider sign-in flow.** How the identity-provider sign-in runs: system browser (default) or the OS Microsoft Entra broker.

One of: `browser`, `broker`

> [accordion] More detail
>
> * **`browser`:** register the redirect URI `http://127.0.0.1:<port>/callback` with your identity provider (for Entra, `http://127.0.0.1/callback`).
> * **`broker`:** uses Web Account Manager on Windows or Company Portal on macOS, and does not work on Linux. It can satisfy Conditional Access device and token-protection policies.
>
> `broker` needs Microsoft Entra ID, with the `issuer` in `inferenceIdpOidc` set to `https://login.microsoftonline.com/{tenant-id}/v2.0`. Add the redirect URIs from [Register the Entra ID application](https://claude.com/docs/third-party/claude-desktop/entra-broker#register-the-entra-id-application).

***

#### `inferenceIdpOidc`

object

Consent required (A value that a bootstrap server delivers applies only after the user approves it, unless machine-scoped device management set that server's address. The trustBootstrapDelivery key overrides that default. A value set in an MDM profile, the local configuration file or the Enterprise Admin Console needs no approval.)

Since 2.7032.0

**Identity provider (OIDC).** Your organization’s OpenID Connect identity provider. The user’s token is sent as the Bearer credential to your gateway, proxy, or server.

> [accordion] More detail
>
> Used when `inferenceCredentialKind` is `external-idp`. Register the redirect URI given under `inferenceIdpAuthFlow` with your identity provider.
>
> Your gateway, proxy, or server must check the token's audience (`aud`). Otherwise it accepts any token from your tenant.
>
> On Bedrock, set `inferenceBedrockBaseUrl` to a proxy that checks the token, because Amazon Bedrock itself does not accept it. Also list your models in `inferenceModels`.

> [accordion] Child attributes (12)
>
> **clientId** `string` *required*
>
> OAuth client ID of the desktop app registration at your identity provider (public client, PKCE).
>
> **issuer** `string`
>
> HTTPS issuer with OIDC discovery. Set this, or set the authorization and token URLs instead.
>
> > [accordion] More detail
> >
> > Enter your identity provider's discovery URL without `/.well-known/openid-configuration`. End it with a slash if the `issuer` value in the discovery document ends with a slash.
>
> **authorizationUrl** `string`
>
> HTTPS authorization endpoint. Used with the token URL when no issuer is set.
>
> **tokenUrl** `string`
>
> HTTPS token endpoint. Used with the authorization URL when no issuer is set.
>
> **bearerTokenType** `enum` (default: id_token)
>
> Which token to send as the bearer. Use access token for a gateway, proxy, or server that validates as an OAuth resource server.
>
> One of: `id_token` (default), `access_token`
>
> > [accordion] More detail
> >
> > An ID token's audience (`aud`) is `clientId`. An access token's audience must be your gateway, proxy, or server.
> >
> > With Entra ID the scopes decide the audience, so add its API scope to `scopes`, such as `api://<server-app-id>/.default`.
>
> **scopes** `string`
>
> Space-separated. Access-token mode: add your gateway, proxy, or server’s API scope, and the app adds offline_access unless turned off below.
>
> > [accordion] More detail
> >
> > When unset, the browser sign-in requests `openid profile email offline_access`.
> >
> > In ID-token mode, `offline_access` is not added to scopes that you set. Include it yourself, or users sign in again each time the token expires.
>
> **appendOfflineAccess** `boolean` (default: true)
>
> In access-token mode, add offline_access to scopes so the identity provider returns a refresh token for silent refresh.
>
> > [accordion] More detail
> >
> > Turn off only if your authorization server rejects `offline_access` as an unknown scope. Then add the server’s own refresh-token scope to `scopes`.
>
> **resource** `string`
>
> Access-token audience of the gateway or proxy: an https URL or an AD FS relying-party identifier. Leave unset for Entra ID.
>
> > [accordion] More detail
> >
> > Use it only with `bearerTokenType` set to `access_token`, and only if your identity provider supports RFC 8707. After you change it, users must sign in again.
> >
> > For AD FS, enter one of the relying-party trust's identifiers. A value with no scheme is sent as `https://<value>`, so a plain name or GUID does not match. Add an `https://…` or `urn:…` identifier to the trust and enter that.
>
> **redirectPort** `integer`
>
> Fixed loopback port for the sign-in redirect. Leave unset to use a free port each time.
>
> > [accordion] More detail
> >
> > Leave unset for Entra ID, which accepts any loopback port. Set it for an identity provider that requires an exact port match, such as Okta. Register `http://127.0.0.1:<port>/callback` there, or `http://localhost:<port>/callback` if `redirectHost` is `localhost`.
>
> **redirectHost** `enum`
>
> Use localhost only if your IdP’s registered redirect URI specifies it.
>
> One of: `127.0.0.1`, `localhost`
>
> **additionalRedirectReferrerHosts** `string`
>
> Space-separated hostnames also accepted as the referrer of the sign-in callback, besides the authorization URL’s host.
>
> > [accordion] More detail
> >
> > If the app rejects the sign-in callback because of its referrer, the app log names the rejected host. Add that hostname here.
>
> **browserFallback** `boolean`
>
> With the broker sign-in flow, continue in the system browser if the OS broker is missing or reports a fault.
>
> > [accordion] More detail
> >
> > Register the redirect URIs of both flows, and leave `resource` unset. After a fallback, the app stores any refresh token that the identity provider returns. A Conditional Access policy that checks the device can refuse the browser sign-in.

***

#### `inferenceStreamIdleTimeoutSec`

integerRange: 300–1,800Since 1.44121.1

**Stream idle timeout.** Extra seconds to wait for model output on a streaming response that is sending only keep-alive pings. Gateway provider only. Default 300.

> [accordion] More detail
>
> While pings arrive (SSE `ping` events or `:` comment lines), sessions wait at least about five minutes, then this many seconds more. With no pings, each attempt fails a minute or so after this many seconds of silence. An attempt with no response headers fails after 15 minutes at most. On the Code tab, 16 minutes of silence ends the session, so a value above 900 has no further effect on that tab.
>
> While this key is set, it takes priority over `CLAUDE_STREAM_IDLE_TIMEOUT_MS` in Claude Code's managed settings for sessions the app starts.

***

#### `inferenceGatewayAutoModeServerChecks`

booleanSince 4.16336.0

**Server-side Auto mode checks.** Sends session details so your provider checks risky actions. Deprecated for Auto mode: off will cover only shell commands outside it.

[Guide for this setting](/docs/third-party/claude-desktop/gateway#auto-mode-checks)

> [accordion] More detail
>
> While off, Manual shell commands in the Claude tab get no check. A built-in check reviews other risky actions until Anthropic ends it. Apps then ignore off for those. This setting is deprecated in favor of **Allow Auto mode**: turn that off to keep session details from your provider in Code.
>
> While on, Auto and Claude tab Manual requests carry an `anthropic-beta` value and `safeguards`, session details such as rules, folder paths and a user name. Once that check ends, wherever Auto mode is allowed, other modes can send them too, for browser actions.
>
> Your gateway must forward both, and return `safeguard_results` and tool-use IDs, unchanged. Without the built-in check, a dropped result can block safe actions. If messages fail, turn both settings off and have users restart.

***

### Anthropic

#### `inferenceAnthropicApiKey`

stringSince 1.8089.0

**Claude API key.** Key for the Claude API. To sign in with your browser or use a helper script instead, change Credential kind.

[Admin Console](#the-works-with-column): Not available.

***

### Bedrock

#### `inferenceBedrockRegion`

stringSince 1.2581.0

**AWS region.** AWS region for the Bedrock runtime endpoint.

***

#### `inferenceBedrockBaseUrl`

string

Consent required (A value that a bootstrap server delivers applies only after the user approves it, unless machine-scoped device management set that server's address. The trustBootstrapDelivery key overrides that default. A value set in an MDM profile, the local configuration file or the Enterprise Admin Console needs no approval.)

Origin-pinned (A URL that a bootstrap server delivers must share the origin of bootstrapUrl, or Claude Desktop drops it. The limit is lifted when bootstrapOidc is set, and it does not apply to a value set in an MDM profile, the local configuration file or the Enterprise Admin Console.)

Since 1.2581.0

**Bedrock base URL.** For VPC endpoints or gateway proxies. Enter https\:// and the host, plus any path it needs. Amazon’s Bedrock Mantle hosts need /anthropic.

***

#### `inferenceBedrockServiceTier`

enumSince 1.5186.0

**Bedrock service tier.** Sent as the X-Amzn-Bedrock-Service-Tier header. Leave unset for on-demand.

One of: `flex`, `priority`

***

#### `inferenceBedrockBearerToken`

stringSince 1.2581.0

**AWS bearer token.** Static bearer token for inference. For providers that support profile or helper-script credentials, prefer those.

[Admin Console](#the-works-with-column): Not available.

***

#### `inferenceBedrockSsoStartUrl`

string

Consent required (A value that a bootstrap server delivers applies only after the user approves it, unless machine-scoped device management set that server's address. The trustBootstrapDelivery key overrides that default. A value set in an MDM profile, the local configuration file or the Enterprise Admin Console needs no approval.)

Since 1.6259.0

**AWS SSO start URL.** Enables in-app AWS sign-in (no AWS CLI needed). Set with the three SSO fields below.

***

#### `inferenceBedrockSsoRegion`

string

Consent required (A value that a bootstrap server delivers applies only after the user approves it, unless machine-scoped device management set that server's address. The trustBootstrapDelivery key overrides that default. A value set in an MDM profile, the local configuration file or the Enterprise Admin Console needs no approval.)

Since 1.6259.0

**AWS SSO region.** IAM Identity Center home region.

***

#### `inferenceBedrockSsoAccountId`

string

Consent required (A value that a bootstrap server delivers applies only after the user approves it, unless machine-scoped device management set that server's address. The trustBootstrapDelivery key overrides that default. A value set in an MDM profile, the local configuration file or the Enterprise Admin Console needs no approval.)

Since 1.6259.0

**AWS SSO account ID.** 12-digit AWS account ID assigned to users in IAM Identity Center.

***

#### `inferenceBedrockSsoRoleName`

string

Consent required (A value that a bootstrap server delivers applies only after the user approves it, unless machine-scoped device management set that server's address. The trustBootstrapDelivery key overrides that default. A value set in an MDM profile, the local configuration file or the Enterprise Admin Console needs no approval.)

Since 1.6259.0

**AWS SSO role name.** IAM Identity Center permission set that lets users run Claude in the account above.

> [accordion] More detail
>
> The permission set needs:
>
> * **Bedrock:** `bedrock:InvokeModel*`
> * **Claude Platform on AWS:** `aws-external-anthropic:CreateInference`, `sts:GetWebIdentityToken` and `sts:TagGetWebIdentityToken`
>
> Code sessions over SSH to a Linux or macOS host sign in with an AWS profile of the host's that uses this account and role. Each user sets one up there with `aws configure sso --use-device-code`, which needs no browser on the host.

***

#### `inferenceBedrockProfile`

string

Consent required (A value that a bootstrap server delivers applies only after the user approves it, unless machine-scoped device management set that server's address. The trustBootstrapDelivery key overrides that default. A value set in an MDM profile, the local configuration file or the Enterprise Admin Console needs no approval.)

Since 1.2581.0

**AWS profile name.** AWS named profile to use for inference credentials.

> [accordion] More detail
>
> Code sessions over SSH to a Linux or macOS host sign in with that host's profile of this name.
>
> * **Set up:** each user needs the profile on each host.
> * **Permissions:** give it inference access only. Claude's `aws` commands there use it too.
> * **Launcher:** with `claudeCodeProcessWrapperEnabled` on, a host's launcher leads.
> * **Unset, or files outside the home:** see `inferenceBedrockAwsDir`.

***

#### `inferenceBedrockAwsDir`

string

Consent required (A value that a bootstrap server delivers applies only after the user approves it, unless machine-scoped device management set that server's address. The trustBootstrapDelivery key overrides that default. A value set in an MDM profile, the local configuration file or the Enterprise Admin Console needs no approval.)

Since 1.2581.0

**AWS config directory.** Folder with AWS config/credentials. Defaults to \~/.aws when no bearer token is set.

[Guide for this setting](/docs/third-party/claude-desktop/ssh-remote-sessions#amazon-bedrock-with-a-named-profile)

> [accordion] More detail
>
> Code sessions over SSH read the AWS files from the same folder under the user's home folder on the host. If it is not inside the home folder on this computer, they need a launcher. With `inferenceBedrockProfile` unset, the `default` profile is used, but never from `~/.aws`: there a launcher is needed too. Use regular files, not links, in a folder of their own. Keep a `credential_process` program where the user cannot write.

***

#### `inferenceBedrockAwsCliPath`

string

Consent required (A value that a bootstrap server delivers applies only after the user approves it, unless machine-scoped device management set that server's address. The trustBootstrapDelivery key overrides that default. A value set in an MDM profile, the local configuration file or the Enterprise Admin Console needs no approval.)

Since 1.13576.0

**AWS CLI path.** Absolute path to the aws executable. Leave unset to find it on PATH.

***

### Claude Platform on AWS

#### `inferenceAnthropicAwsRegion`

stringSince 19.9903.0

**Workspace region.** AWS region that the workspace belongs to.

***

#### `inferenceAnthropicAwsWorkspaceId`

string

Consent required (A value that a bootstrap server delivers applies only after the user approves it, unless machine-scoped device management set that server's address. The trustBootstrapDelivery key overrides that default. A value set in an MDM profile, the local configuration file or the Enterprise Admin Console needs no approval.)

Since 19.9903.0

**Workspace ID.** Workspace that usage is billed to. Find its ID in the AWS Console, under Claude Platform on AWS > Workspaces.

***

#### `inferenceAnthropicAwsApiKey`

stringSince 19.9903.0

**AWS API key.** Key generated in the AWS Console, under Claude Platform on AWS. Claude Console keys do not work here.

[Admin Console](#the-works-with-column): Not available.

***

### Vertex

#### `inferenceVertexProjectId`

string

Consent required (A value that a bootstrap server delivers applies only after the user approves it, unless machine-scoped device management set that server's address. The trustBootstrapDelivery key overrides that default. A value set in an MDM profile, the local configuration file or the Enterprise Admin Console needs no approval.)

Since 1.2581.0

**GCP project ID.** Google Cloud project ID for Vertex AI inference.

***

#### `inferenceVertexRegion`

stringSince 1.2581.0

**GCP region.** GCP region where your Vertex AI Claude models are deployed.

***

#### `inferenceVertexBaseUrl`

string

Consent required (A value that a bootstrap server delivers applies only after the user approves it, unless machine-scoped device management set that server's address. The trustBootstrapDelivery key overrides that default. A value set in an MDM profile, the local configuration file or the Enterprise Admin Console needs no approval.)

Origin-pinned (A URL that a bootstrap server delivers must share the origin of bootstrapUrl, or Claude Desktop drops it. The limit is lifted when bootstrapOidc is set, and it does not apply to a value set in an MDM profile, the local configuration file or the Enterprise Admin Console.)

Since 1.2581.0

**Vertex AI base URL.** Private Service Connect endpoint, if you use one.

***

#### `inferenceVertexOAuthClientId`

string

Consent required (A value that a bootstrap server delivers applies only after the user approves it, unless machine-scoped device management set that server's address. The trustBootstrapDelivery key overrides that default. A value set in an MDM profile, the local configuration file or the Enterprise Admin Console needs no approval.)

Since 1.2581.0

**Google OAuth client ID.** Desktop-app OAuth client ID. Enables Sign in with Google instead of a credentials file.

> [accordion] More detail
>
> With Claude Models on Google Cloud and its default scopes, Code sessions over SSH use this sign-in. On Vertex AI, or with wider scopes, its token stays on this computer. Each user then runs `gcloud auth application-default login --no-launch-browser` on each Linux or macOS host.

***

#### `inferenceVertexOAuthClientSecret`

stringSince 1.2581.0

**Google OAuth client secret.** Secret for the Desktop-app OAuth client above. Google does not treat such secrets as confidential, so the Admin Console can set it.

***

#### `inferenceVertexOAuthScopes`

stringSince 1.2581.0

**Google OAuth scopes.** Override the Google OAuth scopes (space-separated). The default uses claude.api, or cloud-platform on Vertex AI.

***

#### `inferenceVertexOAuthLoginHint`

stringSince 1.12603.0

**Google OAuth login hint.** Pre-fill Google's account chooser and forward to your federated IdP. \{username} expands to the OS login name.

***

#### `inferenceVertexWorkforceAudience`

string

Consent required (A value that a bootstrap server delivers applies only after the user approves it, unless machine-scoped device management set that server's address. The trustBootstrapDelivery key overrides that default. A value set in an MDM profile, the local configuration file or the Enterprise Admin Console needs no approval.)

Since 1.10628.0

**Workforce Identity audience.** Workforce-pool provider audience. When set, sign-in uses your own IdP plus a GCP STS exchange instead of a Google identity.

***

#### `inferenceVertexWorkforceUserProject`

string

Consent required (A value that a bootstrap server delivers applies only after the user approves it, unless machine-scoped device management set that server's address. The trustBootstrapDelivery key overrides that default. A value set in an MDM profile, the local configuration file or the Enterprise Admin Console needs no approval.)

Since 1.10628.0

**Workforce Identity billing project.** GCP project for STS billing and quota. Defaults to the Vertex project ID above.

***

#### `inferenceVertexWorkforceAuthFlow`

enumSince 1.25927.0

**Workforce Identity sign-in flow.** How the IdP sign-in runs: system browser (default) or the OS Microsoft Entra broker.

One of: `browser`, `broker`

> [accordion] More detail
>
> * **`browser`:** register the redirect URI `http://127.0.0.1:<port>/callback` with your identity provider (for Entra, `http://127.0.0.1/callback`).
> * **`broker`:** uses Web Account Manager on Windows or Company Portal on macOS, and does not work on Linux. It can satisfy Conditional Access device and token-protection policies.
>
> `broker` needs Microsoft Entra ID, with the `issuer` in `inferenceVertexWorkforceOidc` set to `https://login.microsoftonline.com/{tenant-id}/v2.0`. Add the redirect URIs from [Register the Entra ID application](https://claude.com/docs/third-party/claude-desktop/entra-broker#register-the-entra-id-application).

***

#### `inferenceVertexWorkforceOidc`

object

Consent required (A value that a bootstrap server delivers applies only after the user approves it, unless machine-scoped device management set that server's address. The trustBootstrapDelivery key overrides that default. A value set in an MDM profile, the local configuration file or the Enterprise Admin Console needs no approval.)

Since 1.10628.0

**Workforce Identity IdP (OIDC).** Your organization’s OpenID Connect identity provider. Users sign in there, and the app exchanges their ID token at GCP STS.

> [accordion] Child attributes (9)
>
> **clientId** `string` *required*
>
> OAuth client ID of the desktop app registration at your identity provider (public client, PKCE).
>
> **issuer** `string`
>
> HTTPS issuer with OIDC discovery. Set this, or set the authorization and token URLs instead.
>
> > [accordion] More detail
> >
> > Enter your identity provider's discovery URL without `/.well-known/openid-configuration`. End it with a slash if the `issuer` value in the discovery document ends with a slash.
>
> **authorizationUrl** `string`
>
> HTTPS authorization endpoint. Used with the token URL when no issuer is set.
>
> **tokenUrl** `string`
>
> HTTPS token endpoint. Used with the authorization URL when no issuer is set.
>
> **scopes** `string`
>
> Space-separated scopes. Defaults to openid profile email offline_access.
>
> **redirectPort** `integer`
>
> Fixed loopback port for the sign-in redirect. Leave unset to use a free port each time.
>
> > [accordion] More detail
> >
> > Leave unset for Entra ID, which accepts any loopback port. Set it for an identity provider that requires an exact port match, such as Okta. Register `http://127.0.0.1:<port>/callback` there, or `http://localhost:<port>/callback` if `redirectHost` is `localhost`.
>
> **redirectHost** `enum`
>
> Use localhost only if your IdP’s registered redirect URI specifies it.
>
> One of: `127.0.0.1`, `localhost`
>
> **omitOfflineAccess** `boolean`
>
> Turn on only if your identity provider rejects offline_access on this client. Users then sign in again each time the token expires.
>
> **additionalRedirectReferrerHosts** `string`
>
> Space-separated hostnames also accepted as the referrer of the sign-in callback, besides the authorization URL’s host.
>
> > [accordion] More detail
> >
> > If the app rejects the sign-in callback because of its referrer, the app log names the rejected host. Add that hostname here.

***

#### `inferenceVertexCredentialsFile`

string

Consent required (A value that a bootstrap server delivers applies only after the user approves it, unless machine-scoped device management set that server's address. The trustBootstrapDelivery key overrides that default. A value set in an MDM profile, the local configuration file or the Enterprise Admin Console needs no approval.)

Since 1.2581.0

**GCP credentials file path.** Full path to a service-account JSON file. Unset: Application Default Credentials.

> [accordion] More detail
>
> Code sessions over SSH to a Linux or macOS host use the file at the same place under the user's home folder there. If it is not inside the home folder on this computer, they need a launcher. Unset, they use the file that `gcloud auth application-default login` leaves there.

***

### Claude Models on Google Cloud (Anthropic managed)

#### `inferenceAnthropicGoogleCloudProjectId`

string

Consent required (A value that a bootstrap server delivers applies only after the user approves it, unless machine-scoped device management set that server's address. The trustBootstrapDelivery key overrides that default. A value set in an MDM profile, the local configuration file or the Enterprise Admin Console needs no approval.)

Since 19.9903.0

**Google Cloud project ID.** Google Cloud project that is subscribed to the service.

***

#### `inferenceAnthropicGoogleCloudWorkspaceId`

string

Consent required (A value that a bootstrap server delivers applies only after the user approves it, unless machine-scoped device management set that server's address. The trustBootstrapDelivery key overrides that default. A value set in an MDM profile, the local configuration file or the Enterprise Admin Console needs no approval.)

Since 19.9903.0

**Claude workspace ID.** Workspace that usage is billed to. Find its ID in the Claude Console, under Settings > Workspaces.

***

### Foundry

#### `inferenceFoundryResource`

string

Consent required (A value that a bootstrap server delivers applies only after the user approves it, unless machine-scoped device management set that server's address. The trustBootstrapDelivery key overrides that default. A value set in an MDM profile, the local configuration file or the Enterprise Admin Console needs no approval.)

Since 1.2581.0

**Azure AI Foundry resource name.** Azure AI Foundry resource name used to construct the endpoint URL.

***

#### `inferenceFoundryBaseUrl`

string

Consent required (A value that a bootstrap server delivers applies only after the user approves it, unless machine-scoped device management set that server's address. The trustBootstrapDelivery key overrides that default. A value set in an MDM profile, the local configuration file or the Enterprise Admin Console needs no approval.)

Origin-pinned (A URL that a bootstrap server delivers must share the origin of bootstrapUrl, or Claude Desktop drops it. The limit is lifted when bootstrapOidc is set, and it does not apply to a value set in an MDM profile, the local configuration file or the Enterprise Admin Console.)

Since 2.110.0

**Azure AI Foundry base URL.** Full base URL for a gateway or proxy in front of Foundry, path included (replaces [https://RESOURCE.services.ai.azure.com/anthropic](https://RESOURCE.services.ai.azure.com/anthropic)).

> [accordion] More detail
>
> Point it only at a gateway or proxy that you run. Requests carry the credential that the app would send to Foundry: the user's Entra ID token, the API key or the helper script's output.
>
> Use the value that you would give Claude Code as `ANTHROPIC_FOUNDRY_BASE_URL`. `inferenceFoundryResource` is still required and should name the resource behind the gateway.

***

#### `inferenceFoundryApiKey`

stringSince 1.2581.0

**Azure AI Foundry API key.** API key for Azure AI Foundry inference.

[Admin Console](#the-works-with-column): Not available.

***

#### `inferenceFoundryTenantId`

string

Consent required (A value that a bootstrap server delivers applies only after the user approves it, unless machine-scoped device management set that server's address. The trustBootstrapDelivery key overrides that default. A value set in an MDM profile, the local configuration file or the Enterprise Admin Console needs no approval.)

Since 1.9255.0

**Entra ID tenant ID.** Directory (tenant) ID of the Entra ID app registration that has the Cognitive Services scope.

***

#### `inferenceFoundryClientId`

string

Consent required (A value that a bootstrap server delivers applies only after the user approves it, unless machine-scoped device management set that server's address. The trustBootstrapDelivery key overrides that default. A value set in an MDM profile, the local configuration file or the Enterprise Admin Console needs no approval.)

Since 1.9255.0

**Entra ID client ID.** Application (client) ID of the Entra ID app registration. Device-code sign-in requires the app to allow public client flows.

***

#### `inferenceFoundryAuthFlow`

enumSince 1.19367.0

**Entra ID sign-in flow.** How Entra sign-in runs: device code (default), system browser, or the OS identity broker.

One of: `device-code`, `browser`, `broker`

> [accordion] More detail
>
> * **`device-code`:** shows a code to enter at microsoft.com/devicelogin. The app registration must have **Allow public client flows** enabled.
> * **`browser`:** register `http://127.0.0.1/callback` under **Mobile and desktop applications**. It works with **Allow public client flows** disabled. Conditional Access policies that block device-code sign-in do not affect it.
> * **`broker`:** uses Web Account Manager on Windows or Company Portal on macOS, and does not work on Linux. It can satisfy Conditional Access device and token-protection policies. Add the redirect URIs from [Register the Entra ID application](https://claude.com/docs/third-party/claude-desktop/entra-broker#register-the-entra-id-application).

***

### Authentication

#### `enforceConsoleSignInOrgList`

boolean

MDM only (You can set the key only in an MDM profile or the local configuration file. Claude Desktop ignores it in a bootstrap server's response. Where a key's description says MDM profile only, you cannot set the key in the local configuration file either.)

Since 5.11492.0

**Enforce Required organization for Claude Console sign-in.** Only organizations in Required organization can sign in with Claude Console. Off or unset: others still work, with a warning.

[Admin Console](#the-works-with-column): Not available.

> [accordion] More detail
>
> MDM profile only. Applies where the profile sets `forceLoginOrgUUID` and uses Claude Console sign-in with the Anthropic (Claude API) provider.
>
> Off or unset, an unlisted organization’s sign-in works, with a configuration warning in main.log. When on, chats, tasks, and Code do not start on it, and the app renews the saved sign-in with Anthropic at each launch. If that fails, no session starts.
>
> Before you turn it on, add your Claude Console organization’s ID to the list. Your Claude organization’s ID does not cover it. People with a key saved by an earlier version must then sign in again. An unreadable value counts as on, and a `[]` or unreadable list then allows no organization. Update all devices first. An earlier version ignores this key, and on Linux can reject the whole file.

***

### Models

#### `modelDiscoveryEnabled`

booleanSince 1.8089.0

**Model discovery.** Auto-populate the model picker from the provider at launch.

> [accordion] More detail
>
> Turn this off if your network cannot reach your inference provider's model-list endpoint.
>
> * **Off:** `inferenceModels` is required and must use full model IDs. Tier aliases such as `sonnet` need discovery.
> * **Unset:** on. With a gateway or the Claude API, also on AWS or Google Cloud, the app skips discovery when `inferenceModels` is set without tier aliases.

***

#### `modelPrefer1mContext`

booleanSince 1.28929.0

**Use 1M wherever it’s available.** Every model that offers 1M context shows only its 1M option in the model picker.

> [accordion] More detail
>
> A listed model offers 1M when its `inferenceModels` entry sets `supports1m`. Without a list, a model offers 1M when your gateway's model list marks it.

***

#### `inferenceModels`

object\[]Since 1.2581.0

**Model list.** Models to show in the picker. They replace any that the app discovers. First entry is the default.

> [accordion] More detail
>
> Each entry is a model ID or an object:
>
> ```json theme={null}
> [
>   {"name": "claude-sonnet-5",
>    "supports1m": true},
>   "claude-opus-4-8"
> ]
> ```
>
> Use your provider's exact model ID:
>
> * **Vertex:** the publisher ID (`claude-sonnet-5`).
> * **Bedrock:** the inference-profile ID (`us.anthropic.claude-sonnet-5`).
> * **Foundry:** the deployment name.
> * **Gateway:** the ID its `/v1/models` endpoint returns.
>
> Until its built-in check ends, Auto mode on a gateway needs `claude-sonnet-5` here, or an Opus or older Sonnet entry tagged by tier.

> [accordion] Child attributes (9)
>
> **name** `string` *required*
>
> The provider’s exact ID, such as us.anthropic.claude-sonnet-5 on Bedrock, claude-sonnet-5 on Vertex AI, or your deployment name on Foundry.
>
> **labelOverride** `string`
>
> Shown in the model picker. Leave blank to auto-format from the ID.
>
> **supports1m** `boolean`
>
> Adds a 1M-context variant of this model to the picker. Set only if the deployment accepts 1M-token context for it.
>
> **prefer1m** `boolean`
>
> Shows one option for this model and requests 1M from your provider. Does nothing unless the entry offers 1M.
>
> **supportsFastMode** `boolean`
>
> Significantly faster output at the same model quality in Code, at a higher rate. Set only if your provider offers it for this model.
>
> > [accordion] More detail
> >
> > Users get fast mode only with the Claude API, Vertex AI, or a gateway. A model ID that ends in a date, or that cannot be matched to a Claude model that has fast mode, does not get it.
> >
> > If several entries name the same Claude model, set it on all of them. Otherwise none of them gets fast mode. On Vertex AI, it works for Claude Fable 5.2, with `inferenceVertexRegion` set to `global`, `us`, or `eu`.
>
> **anthropicFamilyTier** `enum`
>
> The Claude tier this model stands in for. A tier alias such as ‘opus’ then uses this model.
>
> One of: `sonnet`, `opus`, `haiku`, `fable`, `mythos`
>
> **isFamilyDefault** `boolean`
>
> When several models share a tier alias, marks this one as the model the alias resolves to. Otherwise it resolves to the first one listed.
>
> **behavesAs** `string`
>
> The Claude model behind an ID that the app cannot identify, such as a gateway alias. The ID gets that model’s effort levels and limits.
>
> > [accordion] More detail
> >
> > Enter a Claude model ID such as `claude-sonnet-5`. Region prefixes, dates and upper case are fine. A family name without `claude-`, such as `sonnet-5`, is ignored. The model picker also ignores a model that Claude Desktop does not know.
> >
> > If `name` contains a Claude model name with its version, as in `acme-claude-sonnet-4`, Claude Code uses that model and ignores this value. Enter that same model here. If that ID serves a different model, rename it so that it contains no version.
>
> **maxEffort** `enum`
>
> Highest effort level offered for this model. Claude Desktop hides higher levels and never requests them. An unrecognized value means low.
>
> One of: `low`, `medium`, `high`, `xhigh`, `max`

***

#### `deniedModels`

string\[]Since 20.10192.0

**Disabled models.** Models that are off in Claude Desktop, even if your model list has them. All others stay available, including new ones.

> [accordion] More detail
>
> * `opus`, `sonnet`, `haiku`, or `fable`: that whole family.
> * `claude-opus-5-5`: that version, with any date or provider prefix.
> * `claude-opus-5`: every 5.x version.
> * Any other text: the model or deployment with exactly that name.
>
> A deployment with a name of its own also goes by its `behavesAs`.
>
> Not covered: the Microsoft 365 add-in, Claude Code in a terminal, and sub-agents where an SSH host starts Claude Code through its own launcher.

***

#### `defaultModelEffort`

enumSince 2.110.0

**Default model effort.** Effort level the default model (the first listed model) starts at, instead of Anthropic’s recommended level.

One of: `low`, `medium`, `high`, `xhigh`, `max`

> [accordion] More detail
>
> * A user's own effort choice for that model still applies, unless `alwaysStartWithDefaultModel` is on.
> * A level that the model does not offer becomes the nearest lower level, or its lowest if none is lower.
> * In Code, the `CLAUDE_CODE_EFFORT_LEVEL` environment variable or `effortLevel` in Claude Code's settings takes priority.
>
> Without `inferenceModels`, the default model is the first one in the picker.

***

#### `alwaysStartWithDefaultModel`

booleanSince 2.110.0

**Always start with the default model.** Each new conversation or task starts on the default model and effort, not the user’s last choice. Users can then change both.

> [accordion] More detail
>
> When off, users keep their last choice until another model becomes the first entry of `inferenceModels`. When users next open Claude, that model replaces their picks, and they can pick again. If it is of the earlier one's family, such as a newer Claude Sonnet, picks of other families stay. In Code, a folder keeps the model that was last picked there. A pick can also stay if the two names differ in more than the model, such as in `eu.`.

***

#### `inferenceModelPricingEnabled`

booleanSince 1.37937.0

**Show estimated cost.** Show an estimated cost on the Usage page, at Anthropic list price unless you set a multiplier or per-model rates.

> [accordion] More detail
>
> The estimate is in USD. `inferenceModelPricingMultiplier` and `inferenceModelPricing` adjust it, and are ignored while this is off.
>
> Model IDs that cannot be matched to a Claude model, such as an opaque gateway alias, are left out until `inferenceModelPricing` gives them a rate.
>
> A `modelPricing` in Claude Code's managed settings takes priority over all three keys.

***

#### `inferenceModelPricingMultiplier`

numberRange: 0–1Since 1.37937.0

**Price multiplier.** Scales every estimated cost (0.85 = 85% of the price); between 0 and 1.

***

#### `inferenceModelPricing`

object\[]Since 1.37937.0

**Model pricing.** Per-model rates replacing Anthropic list price in the Usage page’s estimate.

> [accordion] Child attributes (5)
>
> **name** `string` *required*
>
> A model ID from the list above, or another ID or alias your provider serves. A built-in Claude ID also covers its dated and provider forms.
>
> **inputPerMtok** `number` *required*
>
> USD per million input tokens.
>
> **outputPerMtok** `number` *required*
>
> USD per million output tokens.
>
> **cacheReadPerMtok** `number` *required*
>
> USD per million prompt-cache read tokens.
>
> **cacheWritePerMtok** `number` *required*
>
> USD per million prompt-cache write tokens (5-minute and 1-hour writes alike).

***

#### `modelCatalogEnabled`

booleanSince 2.110.0

**Model catalog metadata.** Fetch Anthropic’s model catalog for model picker names, descriptions and effort options. When off, the app uses only its bundled copy.

[Admin Console](#the-works-with-column): Not available.

> [accordion] More detail
>
> On unless set to `false`. The app fetches Anthropic's signed catalog from `downloads.claude.ai`, or from `modelCatalogUrl` if that is set. The catalog never changes which models people can use. On the Claude API, also on AWS or Google Cloud, without `inferenceModels`, it names the default model (the bundled copy does when off).
>
> When off, the app makes no catalog request. A newer model may then show no effort options until the app is updated.

***

#### `modelCatalogUrl`

stringSince 2.110.0

**Model catalog URL.** Get the model catalog from a mirror inside your network instead of downloads.claude.ai.

[Admin Console](#the-works-with-column): Not available.

> [accordion] More detail
>
> Mirror two Anthropic files unchanged: `https://downloads.claude.ai/model-catalog/v1/catalog.json` and its signature file. The app looks for the signature at this URL with `.raw-sig.json` added to the path.
>
> * The app refuses an edited or re-signed copy and keeps its last good one.
> * Use `https://`. The app does not follow redirects.
> * An invalid value turns the catalog fetch off. The app does not fall back to `downloads.claude.ai`.

***

## Capabilities

### Task surface

#### `coworkTabEnabled`

booleanDefault: trueSince 1.9659.0

**Allow tasks.** Let Claude work on longer tasks like research, analysis, and documents.

> [!WARNING]
>
> **Deprecated**
>
> * `coworkTabEnabled` (accepted until December 17, 2026); use desktopHome. If it is still present after that, releases that follow 4.4212 and its hot fixes will ignore it, and earlier releases go on reading it. On the releases that ignore it, people who had only Code will get the Claude tab too, unless desktopHome is set to off, and a device profile that holds nothing but settings past their deprecation date will have no effect, as if it were not installed.

***

### Code surface

#### `isClaudeCodeForDesktopEnabled`

booleanDefault: trueSince 1.2581.0

**Allow Code.** Enable Code. Claude writes and runs code.

***

#### `disableDesktopLocalSessions`

booleanSince 2.42304.0

**Disable local Code sessions.** Turn off Code sessions that run on the device, WSL included, so Code offers only remote environments such as SSH.

[Guide for this setting](/docs/third-party/claude-desktop/ssh-remote-sessions)

> [accordion] More detail
>
> Set `sshHostAllowlist` too. While it allows no host, Code has nowhere to start a session. SSH to `localhost` counts as local. Other names for this device are blocked only by leaving them out of `sshHostAllowlist`.
>
> Chats and tasks still run on the device. A running session ends at its next message or later, and cannot be resumed. Claude Code started from a terminal ignores this key. Code routines set to run on the device are held while the key is set.
>
> `false` does not undo a `true` in Claude Code's managed setting of the same name. Where a bootstrap server or the Admin Console delivers configuration, set this key in it. That configuration replaces the MDM profile's value, even if it omits this key.

***

#### `iosSimulatorEnabled`

booleanSince 19.9903.0

**Allow the iOS Simulator.** Show the iOS Simulator in Code, on macOS 15 or later with Xcode. Claude’s simulator tools build and run apps outside Code’s sandbox.

> [accordion] More detail
>
> `allowedEgressHosts`, `allowedWorkspaceFolders` and `blockReadsOutsideWorkingDirectories` do not limit these tools. Builds run the project's scripts. The simulator uses the Mac's network and can open home folder files.
>
> Builds and launches ask. In Auto mode, the default unless `autoModeEnabled` is `false`, a safety check decides. Bypass never asks, nor do taps and typing once allowed. Screenshots and app debugging data go to your model provider.

***

#### `sshHostAllowlist`

string\[]Since 1.40609.0

**SSH host allowlist.** Turns on SSH sessions for these hosts. Unset: off, unless the device’s Claude Code managed settings list hosts. \* allows any host.

[Guide for this setting](/docs/third-party/claude-desktop/ssh-remote-sessions)

> [accordion] More detail
>
> The app may forward the session's inference credential to the SSH host (no AWS sign-in or Google credentials file). `otlpEndpoint` adds your collector endpoint and headers.
>
> * **Entries:** a hostname or a wildcard (`*.corp.example.com` also matches `corp.example.com`).
> * **Aliases:** list the `HostName` from `~/.ssh/config`, not the alias. Add jump hosts too.
> * **Removing a host:** ends its sessions and terminals within minutes.
>
> This does not limit network access. A host's own Claude Code managed settings replace the app's rules, unless they set `parentSettingsBehavior` to `"merge"`.

***

#### `sshConfigs`

object\[]

Consent required (A value that a bootstrap server delivers applies only after the user approves it, unless machine-scoped device management set that server's address. The trustBootstrapDelivery key overrides that default. A value set in an MDM profile, the local configuration file or the Enterprise Admin Console needs no approval.)

Since 2.42304.0

**SSH connections.** SSH connections offered to everyone in Code’s environment menu. In Code, users can select them but not edit or remove them.

[Guide for this setting](/docs/third-party/claude-desktop/ssh-remote-sessions)

> [accordion] More detail
>
> Every connection is still checked against `sshHostAllowlist`. While that list allows no host, Code offers none of these.
>
> For a connection from this list, the app does not first ask the user to confirm the host. SSH's own host-key checks still apply, so a first connection to a host missing from the user's `known_hosts` may ask the user or fail. Users can still add connections of their own.
>
> While `disableDesktopLocalSessions` is on, new sessions default to the first SSH connection in the user's list, which can be one of these.

> [accordion] Child attributes (6)
>
> **id** `string` *required*
>
> Identifier of your choice, unique in the list. A user’s entry with the same ID in Claude Code’s user settings replaces yours.
>
> **name** `string` *required*
>
> Shown in Code’s environment menu.
>
> **sshHost** `string` *required*
>
> host, user\@host, or a host alias from the user’s \~/.ssh/config.
>
> **sshPort** `integer`
>
> A number from 1 to 65535.
>
> **sshIdentityFile** `string`
>
> Path of a private key file on the user’s device.
>
> **startDirectory** `string`
>
> Folder on the host where sessions start. Begins with / or \~/.

***

#### `sshClientPath`

string

Consent required (A value that a bootstrap server delivers applies only after the user approves it, unless machine-scoped device management set that server's address. The trustBootstrapDelivery key overrides that default. A value set in an MDM profile, the local configuration file or the Enterprise Admin Console needs no approval.)

Since 1.46388.1

**SSH client program.** Absolute path to the OpenSSH ssh program the app runs for SSH sessions. Unset: the first ssh on the user’s PATH.

[Guide for this setting](/docs/third-party/claude-desktop/ssh-remote-sessions)

> [accordion] More detail
>
> The app never runs another `ssh` in its place. If the program is missing, SSH sessions fail. So deliver this key only to devices that have it. Where a bootstrap server or the Admin Console delivers configuration, set this key there too: the MDM profile's value alone has no effect.
>
> It must be OpenSSH 7.6 or newer, and on Windows an `.exe`. Windows normally needs Microsoft OpenSSH 9.4 or newer. Without it, the built-in library connects if `sshTransport` is unset or `auto`. Under `system-openssh`, a Windows path may start with `%LOCALAPPDATA%\`. Device management must set such a path as a plain string. Admin Console organizations cannot use one.
>
> Choose a path that users cannot write to. Anyone who can replace the program can see SSH passwords and get around this key and `sshHostAllowlist`.

***

#### `sshTransport`

enumSince 1.52386.0

**SSH connection engine.** How Code connects over SSH: with the OpenSSH ssh program on the device, or with the app’s built-in SSH library. Unset: the app’s default.

One of: `auto`, `system-openssh`, `builtin`

[Guide for this setting](/docs/third-party/claude-desktop/ssh-remote-sessions)

> [accordion] More detail
>
> With `system-openssh`, your OpenSSH client's own Kerberos, certificate and `ssh_config` support applies. See `sshClientPath` for which program runs.
>
> * The program must be OpenSSH 7.6 or newer, and on Windows normally Win32-OpenSSH 9.4 or newer.
> * If `sshClientPath` is unset and Windows has no usable client, the app uses its built-in library instead.
>
> Unset or `auto` normally means OpenSSH. On Windows devices, a host already reached with the built-in library stays on it. For one engine on every host, set `system-openssh` or `builtin`.
>
> A bootstrap server or the Admin Console that leaves this key out still overrides device management's value. So set it everywhere you manage settings.

***

#### `sshHostSandboxUnavailable`

enumSince 6.28899.2

**When the sandbox cannot start on an SSH host.** Choose whether sessions run without the sandbox or don’t run. By default, they run with a warning.

One of: `warn`, `refuse`

[Guide for this setting](/docs/third-party/claude-desktop/ssh-remote-sessions#refuse-sessions-on-a-host-without-a-working-sandbox)

> [accordion] More detail
>
> `refuse` stops new SSH sessions where the sandbox cannot start, and all on Windows hosts.
>
> In an administrator’s configuration, it applies unless `allowedEgressHosts` holds `*` and `allowedWorkspaceFolders` is unset. Unreadable values count as `refuse`.
>
> It has no effect where a host’s launcher locates Claude Code. Where a host’s managed settings replace yours, it applies only if settings there turn a sandbox on. For both, see the guide: host settings can require one, but also apply outside SSH sessions.
>
> It does not protect against the host’s account, repository settings, hooks, MCP servers, `!` commands, or approved terminal commands.
>
> If a server or the Admin Console delivers configuration, set it there, not in MDM.

***

#### `codeModeWithSandboxEnabled`

booleanSince 19.39161.0

**Allow Code Mode where the sandbox is required.** Let people turn on Code Mode (experimental) in Code sessions that use the sandbox. Claude’s scripts then run outside the sandbox.

[Admin Console](#the-works-with-column): Not available.

> [accordion] More detail
>
> If a web page or file misleads Claude, a script could act with the user's full access and reach hosts outside `allowedEgressHosts`.
>
> Claude Code's managed settings, on the device or an SSH host, can require a sandbox too. In each file or profile that does, set `allowCodeMode` to `true` under `sandbox`.
>
> Code Mode stays off if you set `allowedWorkspaceFolders`, limit built-in tools, or connect through a gateway, a proxy, or the Claude API.

***

#### `remoteFileDownloads`

enumSince 5.1231.0

**SSH and WSL file downloads.** Files users can download from an SSH host or WSL in Code. Unset: documents, images, small text; with no admin policy, all but blocked types.

One of: `all`, `limited`, `none`

[Guide for this setting](/docs/third-party/claude-desktop/ssh-remote-sessions)

> [accordion] More detail
>
> `all` can take files off a host in bulk where devices block `ssh`, with no app log. With no admin policy, unset means `all`, so set `limited` in a script-installed file.
>
> `none` is not a security boundary: users can still open files.
>
> In an MDM profile:
>
> * Update all devices first: older versions can lose settings.
> * If MDM sets your connection keys, set it beside them. On Windows and macOS, machine policy hides per-user policy.
> * Alone or beside app-behavior keys, it wins over the console. Otherwise a server or console that omits it wins.
> * Alone, this key marks the device as managed. WSL sessions need a machine-wide `disableWslSessions` of `false`. Shell commands can lose network until the user lists hosts in Setup. `allowedEgressHosts` here would replace the user's configuration.

***

#### `sshHostProgramsPreinstalled`

boolean

MDM only (You can set the key only in an MDM profile or the local configuration file. Claude Desktop ignores it in a bootstrap server's response. Where a key's description says MDM profile only, you cannot set the key in the local configuration file either.)

Since 6.6395.0

**Use preinstalled programs on SSH hosts.** On SSH hosts, run Claude’s helper, and Claude Code unless a launcher locates it, only from a folder that you fill. Device management only.

[Guide for this setting](/docs/third-party/claude-desktop/ssh-remote-sessions#preinstall-the-remote-server-and-claude-code-on-ssh-hosts)

[Admin Console](#the-works-with-column): Not available.

> [accordion] More detail
>
> The app takes its helper, and Claude Code unless a host's launcher locates it, only from root-owned `/usr/libexec/claude-desktop-ssh`, and uploads neither. It refuses macOS, Windows and unprepared hosts. It does not stop code run as the user.
>
> Hold updates until hosts have each release's programs, or devices cannot connect. In Windows machine policy, it hides all user policy. Turning it on or off interrupts work. If no device policy can be read, the app may still upload.

***

### Chat surface

#### `chatTabEnabled`

booleanSince 1.13576.0

**Allow Chat.** Enable Chat. Quick questions and drafting.

> [!WARNING]
>
> **Deprecated**
>
> * `chatTabEnabled` (accepted until December 17, 2026); use desktopHome. If it is still present after that, releases that follow 4.4212 and its hot fixes will ignore it, and earlier releases go on reading it. On the releases that ignore it, people who had only Code will get the Claude tab too, unless desktopHome is set to off, and a device profile that holds nothing but settings past their deprecation date will have no effect, as if it were not installed.

***

#### `desktopHome`

enumSince 1.52386.0

**Desktop home.** Unified Claude: chats and tasks in one view. It replaces Allow Chat, Advanced file analysis, and Allow tasks.

One of: `standard`, `off`

> [accordion] More detail
>
> `standard` turns on Unified Claude. `off` turns it off, which leaves only Code, or nothing where Code is off. `isClaudeCodeForDesktopEnabled` still decides Code. Under `standard`, if you use `chatSessionRetentionDays`, set the task retention period as well: it covers new conversations that are tasks.
>
> **Unset:** the app reads `standard`.
>
> A non-empty value that the app does not recognize, such as `Standard`, is read as `off`.

***

### Workspace

#### `disableWslSessions`

boolean

MDM only (You can set the key only in an MDM profile or the local configuration file. Claude Desktop ignores it in a bootstrap server's response. Where a key's description says MDM profile only, you cannot set the key in the local configuration file either.)

Since 1.19367.0

**Block WSL sessions.** Block Code sessions inside WSL, where Windows endpoint policy does not reach. MDM profile only. Unset: blocked on managed devices.

[Admin Console](#the-works-with-column): Not available.

> [accordion] More detail
>
> MDM profile only. Only a machine-wide `false` (`HKLM`) allows WSL sessions on a device with any managed configuration.
>
> Under `allowedWorkspaceFolders`, a WSL session needs bubblewrap and socat in the distro, and its shell commands can read the Windows drives under `/mnt`. Claude Code's server-managed settings, among others, can remove its sandbox and `blockReadsOutsideWorkingDirectories`: see the Path help of `allowedWorkspaceFolders`.

***

#### `claudeCodeProcessWrapperEnabled`

booleanSince 2.7032.0

**Use Claude Code’s corporate launcher.** Start Claude Code through the launcher named in Claude Code’s managed settings (processWrapper).

[Guide for this setting](/docs/third-party/claude-desktop/code#interaction-with-claude-code%E2%80%99s-own-managed-settings)

> [accordion] More detail
>
> The launcher comes from the device's managed settings, not server-managed settings. SSH to Linux or macOS uses the host's managed-settings files.
>
> * **Credentials:** have the launcher supply a credential, such as `ANTHROPIC_AUTH_TOKEN`, and have it keep `ANTHROPIC_BASE_URL` or set your gateway's. Otherwise replies can fail.
> * **Not used:** for sessions on a Windows device or in WSL, tasks, connection tests, or title generation.
>
> To keep users from changing this key, set it in your MDM profile and on any bootstrap server named there. A profile with more than app-behavior keys also needs `disableDeploymentModeChooser`.

***

#### `allowedEgressHosts`

object\[]Since 1.2581.0

Before Claude Desktop 19.28495.0, this key's name is `coworkEgressAllowedHosts`. Later versions read both names.

**Allowed egress hosts.** Hosts for chats, tasks and Code’s sandbox. Empty: none. Unset: usually none. A plugin’s command-line tools can still reach hosts it lists.

[Guide for this setting](/docs/third-party/claude-desktop/web-tools#web-fetch)

> [accordion] More detail
>
> Not covered: web search, models, MCP servers, and EDR.
>
> * **Entries:** a host, a wildcard (`*.corp.com`, subdomains only), `$packageManagers` or `*` for all.
> * **Limited:** `{"host": "*", "tools": ["WebFetch"]}` opens public pages to web fetch. With no plain entry, the rest is unset unless you add `none.invalid`. Older apps and terminal Claude Code see it empty or unset.
> * **Built-in browser:** limited by an empty list or any plain entry but `*`.
> * **Charts:** listed library sites.
> * **Connectors’ apps:** listed sites.
> * **Code:** any list but `*` locks any shell sandbox on. Unset too, unless only a local file sets up the app and `blockReadsOutsideWorkingDirectories` is off. Claude Code managed settings usually win without `parentSettingsBehavior: merge`.

> [accordion] Child attributes (3)
>
> **host** `string` *required*
>
> Host, `*`, or `$packageManagers` for GitHub and common package sites such as npm and PyPI.
>
> > [accordion] More detail
> >
> > A host or a wildcard can end in `:port`, which Code ignores.
> >
> > `$packageManagers` includes `github.com`, so a command that can reach it can also send data there, with any account.
>
> **surfaces** `enum[]`
>
> Where it applies: `claude` or `code`, the two parts of the app. Left out, both.
>
> Any of: `claude`, `code`
>
> **tools** `enum[]`
>
> Set to `WebFetch` to open the host to web fetch alone. Left out, commands can reach it too.
>
> Any of: `WebFetch`
>
> > [accordion] More detail
> >
> > With `*`, web fetch in tasks and chats opens any public web page. It refuses private addresses, but behind a proxy, the proxy can decide. Claude asks before it opens a page that the user did not name, no search found, and no page of the same site linked to. In **Auto**, a safety check judges it, and in **Skip all approvals** nobody is asked. Pages of a host that another entry names open without a question. In Code, web fetch is not limited to this list.

***

#### `allowedWorkspaceFolders`

object\[]Since 1.2581.0

**Allowed workspace folders.** Folders that Claude can use. Code’s shell commands are only partly limited. Unset: all folders.

> [accordion] More detail
>
> Claude can read and write in each listed folder unless its `mode` is `ro`. An empty list allows none.
>
> * **Paths:** `~` and these expand per user: `%OneDrive%`, `%OneDriveCommercial%`, `%OneDriveConsumer%`, `%APPDATA%`, `%LOCALAPPDATA%`, `%USERNAME%`, `%XDG_DOCUMENTS_DIR%`. Any other variable, or an unset one, adds no folder.
> * **Code shell commands:** this key turns on Claude Code's sandbox on macOS, and on Linux and WSL2 where bubblewrap and socat work. There, most writes outside the list are refused, and most reads are not. Elsewhere, Windows included, only file tools follow the list. Claude Code managed settings usually win without `parentSettingsBehavior: merge`.
>
> Do not list a home folder: it holds SSH keys and shell start-up files.

> [accordion] Child attributes (3)
>
> **path** `string` *required*
>
> Absolute folder path. May start with \~ or one of the listed %VAR% tokens, expanded per user. Subfolders are included.
>
> > [accordion] More detail
> >
> > Desktop checks this list inside the distro for a WSL session that starts under it. `~` also means the distro user's home. The session needs both bubblewrap and socat there to start. Shell commands can read the Windows drives under `/mnt`. To hide them, apart from listed `/mnt` folders, set `blockReadsOutsideWorkingDirectories`. Users can re-open them. Claude Code's server-managed settings, managed settings in the distro or a Windows policy with `wslInheritsWindowsSettings` replace Desktop's session settings. A session can then run with no sandbox, with or without those programs. Shell commands can read the drives and write outside the list, with no prompt in Auto or bypass mode. If the one in force sets `parentSettingsBehavior` to `merge`, those settings stay, but it can undo them.
>
> **isDefaultSelected** `boolean`
>
> Shows as a folder chip on the new-task page and skips the trust prompt. Users can remove it.
>
> **mode** `enum`
>
> With `ro`, Claude can view the folder but not change it. In Code this mostly limits file tools, not shell commands.
>
> One of: `rw`, `ro`
>
> > [accordion] More detail
> >
> > * **Code on the device:** Claude's file tools cannot change the folder. Shell commands can.
> > * **Code over SSH or in WSL:** the same, but shell commands are partly limited where Claude Code's sandbox runs there. Nothing is enforced on Windows hosts.
> >
> > In Code, a device or SSH host with Claude Code managed settings limits only file tools, unless they set `parentSettingsBehavior` to `merge`. Where a folder must not change, use operating system permissions. A read-only folder that holds Claude's own data, such as the home folder, is enforced in tasks only.

***

#### `blockReadsOutsideWorkingDirectories`

booleanSince 1.46388.1

**Block reads outside working directories.** Keep Claude’s file tools from reading outside a Code session’s working directories. Shell commands are only partly limited.

> [accordion] More detail
>
> * **File tools** refuse most reads outside the session folder and any `allowedWorkspaceFolders`, in every mode.
> * **Shell commands:** where Claude Code's sandbox runs (see `allowedWorkspaceFolders`), most reads in user folders are refused. Elsewhere, Claude Code asks if it spots such a read, unless Auto mode's check runs on Anthropic's API and decides. Claude Code cannot see what a script or program reads.
> * **Users** can re-open folders, even home, in their Claude Code settings.
>
> Git configuration stays readable and can hold credentials.
>
> Claude Code managed settings usually win without `parentSettingsBehavior: merge`.

***

#### `autoModeEnabled`

booleanSince 1.10628.0

**Allow Auto mode.** Offer Auto mode, where Claude decides which actions need approval. Unset: in Code only. True adds the Claude tab.

> [accordion] More detail
>
> Unless `false`, new Code sessions normally start in Auto mode.
>
> To check risky actions, Auto mode sends session details, such as folder paths and a user name, to your provider. [A gateway must forward the check and its result](https://claude.com/docs/third-party/claude-desktop/gateway#auto-mode-checks).
>
> Once the built-in check ends, where Auto mode is allowed, other modes can send those details too, for browser actions. In Auto mode, if a needed check then gets no result, Code asks the user or refuses the action. The Claude tab and scheduled tasks refuse. Even if `false`, your provider checks that tab's Manual shell commands, except on older Bedrock models and gateways with server-side checks off.
>
> Until then, the built-in check steps in. Your gateway must accept its model, by default `claude-sonnet-5`.

***

#### `autoModeClassifierModel`

stringSince 5.11492.0

**Auto mode classifier model.** The model that Claude Code’s built-in safety check uses until Anthropic ends that check. If unset, Claude Code chooses the model.

> [accordion] More detail
>
> Once the built-in safety check ends, up-to-date versions of the app don't use this model to review actions. Remove this setting then, once everyone has updated.
>
> Use your provider's ID for an Anthropic model. If you set `inferenceModels`, list it there and in any group's model list. If your provider refuses it, the check blocks every action it reviews.
>
> Don't use Claude Opus 5, Sonnet 5.5 or Opus 5.5: their IDs are ignored. Weaker models may allow what the default would block.

***

#### `autoModeRules`

object

Consent required (A value that a bootstrap server delivers applies only after the user approves it, unless machine-scoped device management set that server's address. The trustBootstrapDelivery key overrides that default. A value set in an MDM profile, the local configuration file or the Enterprise Admin Console needs no approval.)

Since 6.28899.2

**Auto mode rules.** Tell Auto mode what your organization trusts, and add rules for what it blocks and allows.

> [accordion] More detail
>
> Written as the value of [`autoMode`](https://code.claude.com/docs/en/auto-mode-config) in Claude Code's settings, in at most 16,384 characters.
>
> * **`$defaults`:** start each list with it to keep the built-in rules. A list without it can replace them.
> * **Other lists:** these rules join the app's own, the user's, and those in the device's Claude Code managed settings. An `allow` line can overrule a `soft_deny` line, but never a `hard_deny` line.
> * **Not a boundary:** a model applies these rules. To block a tool for certain, use `disabledBuiltinTools`.
> * **A malformed value,** such as an unknown member, turns Auto mode off on the user's device until you correct it.

> [accordion] Child attributes (5)
>
> **allow** `string[]`
>
> Exceptions to the soft deny rules.
>
> **soft_deny** `string[]`
>
> Actions that Auto mode blocks unless the user asked for them.
>
> **hard_deny** `string[]`
>
> Actions that Auto mode blocks even when the user asked for them.
>
> **environment** `string[]`
>
> The hosts, repositories, and services that Auto mode trusts.
>
> **classifyAllShell** `boolean`
>
> In Auto mode, suspend permission rules that allow Bash or PowerShell commands, so more of Claude’s commands wait for the check.

***

#### `disableBypassPermissionsMode`

booleanSince 1.46388.1

**Disable bypass permissions mode.** Remove the bypass permissions mode from Code sessions and tasks, so Claude always follows the permission policy. Off by default.

***

#### `skipApprovalsEnabled`

booleanSince 20.3155.0

**Allow “Skip all approvals” mode.** Let Claude work in tasks without asking for approval. This can put organizational data at risk. Off by default.

> [accordion] More detail
>
> In this mode, Claude uses tools, edits files, and fetches web pages in tasks without asking. In Claude in Chrome, it stops asking about most websites only if `autoModeEnabled` is `true` and the model supports Auto mode.
>
> Blocked tools stay blocked, and tools that you set to `ask` still ask. `disableBypassPermissionsMode`, or a ban on bypass mode in Claude Code's managed settings, turns this off. To end it in open tasks, write `false`. Code sessions do not use this key.

***

#### `disableBundledSkills`

booleanSince 1.15962.0

**Disable bundled skills and workflows.** Disables Claude Code’s bundled skills and workflows (deep-research and similar). Use where WebFetch/WebSearch aren’t available.

***

#### `skillCreationEnabled`

booleanSince 1.25927.0

**Allow user-created skills.** Let users create and upload their own skills, and let Claude save skills. Skill files added outside the app are not blocked.

> [accordion] More detail
>
> Skills already on the device stay usable. Plugins from your organization and bundled skills are not affected. To turn off bundled skills, use `disableBundledSkills`.

***

#### `skillScanningEnabled`

booleanSince 3.1623.0

**Skill and plugin security scanning.** Run a security scan on each skill or plugin a user creates or uploads before it can be used. Any that fail the security scan are blocked.

[Guide for this setting](/docs/third-party/claude-desktop/skill-scanning)

> [accordion] More detail
>
> How well the scan catches unsafe skills and plugins depends on your model. One judged possibly unsafe becomes usable with a caution. Scan tokens count toward the user's usage and token limit.
>
> The app does not scan:
>
> * plugins from marketplaces
> * anything saved before you turn this on
> * files changed any other way, such as by a Code session
> * skills in `.claude/skills` folders
> * files named as PDFs, Office files, databases, lock files, or most media types
> * most programs and archives, and files such as `.docm`, which bring a caution
>
> With `otlpEndpoint` set and `otlpDesktopLogLevel` not `off`, your collector gets one record for each finished scan. It holds the name, a scan id, the verdict and the model's summary, which may quote the files.

***

#### `userPluginMarketplacesEnabled`

booleanSince 1.37937.0

**Allow user-added plugin marketplaces.** Let users add plugin marketplaces. When off, the app hides the ones your organization did not add and normally does not load their plugins.

> [accordion] More detail
>
> Turning it back on restores those marketplaces. Off normally also stops plugins in skills folders, with their hooks and servers, and /plugin-authoring.
>
> * It does not limit Claude Code in a terminal.
> * Claude Code managed settings usually win without `parentSettingsBehavior: merge`. Restrict marketplaces there too.
>
> Applies only while the app runs in third-party mode. A user who chooses Claude.ai at sign-in can leave that mode. To prevent that, see `deploymentMode`.

***

#### `userPluginUploadsEnabled`

booleanSince 1.37937.0

**Allow user-added plugins.** Allow users to add their own plugins. When off, the app hides every option for adding one and refuses uploads.

> [accordion] More detail
>
> Plugins that are already installed, or placed on disk outside the app, are not removed or blocked.
>
> Applies only while the app runs in third-party mode. A user who chooses Claude.ai at sign-in can leave that mode. To prevent that, see `deploymentMode`.

***

#### `locationMetadataEnabled`

booleanSince 20.10192.0

**Location metadata.** Allow Claude to use coarse location metadata (time zone) to improve product experiences. When off, users can’t turn it on.

> [accordion] More detail
>
> On unless `false`. While it is on, each user can turn it off for themselves in **Settings → Privacy**. Claude is given no city or region in either case.
>
> When off, Claude isn’t told the user’s time zone. A task or Code session on the user’s computer still goes by that computer’s clock. In a chat, the commands that Claude runs go by UTC.

***

#### `scheduledTasksEnabled`

booleanSince 2.110.0

**Allow scheduled tasks.** Allow scheduled tasks. When off, scheduled tasks stop running, and neither users nor Claude can create new ones.

> [accordion] More detail
>
> Existing tasks are kept, not deleted, and run again when this is turned back on. While off, they no longer keep their project's chats and tasks from being deleted under a retention period. Sessions also start without Claude Code's own scheduling tools, such as the `/loop` command.

***

#### `projectsEnabled`

booleanSince 4.4212.0

**Allow projects.** Let users group chats and tasks into projects. When off, projects are hidden, not deleted.

> [accordion] More detail
>
> Projects come back when you turn this on again. Until then, their tasks and chats are listed ungrouped, and **Free up space** deletes old ones with the files that Claude saved in them.
>
> A task open in a project keeps working. On the user's own computer, the chat that starts a project's tasks takes no messages. A scheduled task in a project keeps running, even if the project was paused. To stop all scheduled tasks, turn off `scheduledTasksEnabled`.

***

#### `managedProjects`

object\[]Since 20.10192.0

**Managed projects.** Ready-made projects. Each user gets their own copy.

> [accordion] More detail
>
> Claude gets a project's instructions in each task in it. Users can change, archive, or delete their copy. Your later changes reach only the copies that users haven't changed. When you remove a project here, users keep their copy.
>
> In **Ask your org**, Claude answers questions about your organization from the connectors that the user has on, as in claude.ai's project of that name.

> [accordion] Child attributes (4)
>
> **id** `string` *required*
>
> Identifier of your choice, unique in the list: lowercase letters, digits and hyphens. A new ID makes a new project.
>
> **name** `string` *required*
>
> Shown in the user’s list of projects.
>
> **description** `string`
>
> A short text that users see with the project.
>
> **instructions** `string`
>
> Instructions for Claude in this project.

***

#### `projectCoordinatorEnabled`

booleanSince 18.57950.1

**Project coordinator.** Let Claude coordinate your organization’s projects, working across threads, files, and repositories.

> [accordion] More detail
>
> `projectsEnabled` must be on too.
>
> With `autoModeEnabled`, project chats and their threads normally run in Auto mode, unless a user picks another.
>
> When you turn this off, people keep their projects and tasks, and can read project chats but not send messages there. **Free up space** then deletes a thread's files with the thread. Scheduled tasks keep running, even in paused projects. To stop them, turn off `scheduledTasksEnabled`.

***

#### `incognitoChatsEnabled`

booleanSince 20.10192.0

**Allow incognito chats.** Let users start incognito chats, which stay out of their history, memory, and search.

> [accordion] More detail
>
> Off unless set to `true`.
>
> Your model provider gets what any chat sends. Your telemetry collector gets nothing of incognito chats. A chat on the user’s computer leaves you no record. It is deleted when Claude quits or restarts (after a crash, when that user starts it again), or after 30 unused days (`chatSessionRetentionDays` if set).
>
> Turning this off stops new ones. Existing ones are still deleted.

***

#### `keepAwakeEnabled`

booleanSince 2.7032.0

**Allow keep awake.** Let Claude keep the device awake. When off, Claude never prevents sleep and hides its keep-awake switches.

***

#### `developerModeEnabled`

booleanSince 2.37337.1

**Allow Developer Mode.** Let users turn on Developer Mode. When off, the app’s developer tools and the option to install an unpacked extension are unavailable.

> [accordion] More detail
>
> Unpacked extensions that are already installed keep working. An extension folder that someone copies into the app's extensions folder is not blocked. Packaged (`.mcpb`) extensions follow `isDesktopExtensionEnabled`, not this key.

***

#### `quickEntryDefaultShortcut`

stringSince 3.1623.0

**Default Quick Entry shortcut.** Set the shortcut that opens Quick Entry, such as Ctrl+Alt+K, for users who haven’t set their own in Settings. Use “off” for no shortcut.

> [accordion] More detail
>
> Unset keeps the built-in shortcut: double-tap Option on macOS, `Ctrl+Alt+Space` elsewhere.
>
> * **Combination:** pair `Ctrl`, `Cmd` or `Super` with `Alt` or `Shift`, plus one key other than `Insert`, `Capslock` or `F5`. Names are case-sensitive.
> * `off`: the string, not `false`.
> * `double-tap-option`: macOS only.
>
> Claude ignores a value that it does not accept, as if unset. Other apps do not receive the shortcut while Claude runs, so choose one that users do not need elsewhere.

***

#### `quickEntryScreenshotsEnabled`

booleanSince 3.6556.1

**Allow screenshots of the screen and other apps.** Let users screenshot their screen or other apps’ windows in Quick Entry on macOS. When off, it never asks for Screen Recording access.

> [accordion] More detail
>
> When off, another app's window that a user mentions with @ in a chat also comes without its picture.
>
> Not covered: screenshots that users take with the operating system's own tools and paste in, and pictures that Claude takes of its own content. A local MCP server or desktop extension can still capture the screen (`isLocalDevMcpEnabled`, `isDesktopExtensionEnabled`).

***

#### `quickEntryFileSharingEnabled`

booleanSince 3.6556.1

**Allow sharing files open in other apps.** Let users attach the file open in another app’s window in Quick Entry on macOS. When off, it never asks for Accessibility access.

> [accordion] More detail
>
> Off applies even where the Accessibility permission is already granted. Another app's window that a user mentions with @ in a chat then also comes without its file. Not covered: Claude's other uses of that permission, and files that users attach themselves.

***

#### `workspaceVmDiskSizeGB`

integerRange: 10–100Since 19.9903.0

Before Claude Desktop 19.28495.0, this key's name is `coworkVmDiskSizeGB`. Later versions read both names.

**Workspace VM disk size.** The size of each user’s disk for Claude’s working files, from 10 to 100 GB. Lowering it does not shrink a disk. Unset: 10.

> [accordion] More detail
>
> An existing disk keeps its files and grows the next time the VM starts with at least 5 GB free on the device.
>
> Allow for the full size on devices and in backups. Deleting files may not free space on the device. On Windows with under 20 GB free, restarting Claude a few times can. With under 5 GB free, the app may clear idle tasks’ caches and old temporary files.
>
> To stop enlarging disks, set 10. Removing the key also turns off space reclaiming.

***

#### `skipWebFetchPreflight`

booleanSince 1.37937.0

**Skip WebFetch domain check.** Skip Claude Code’s WebFetch domain lookup against api.anthropic.com in Code sessions. Off by default; turn on when that host is blocked.

> [accordion] More detail
>
> Before fetching a page, Claude Code's WebFetch tool asks `api.anthropic.com` whether the domain is on Anthropic's content blocklist.
>
> * **Off:** where the host is reachable, every fetched hostname is sent to Anthropic. Where it is blocked, every WebFetch in Code sessions fails.
> * **On:** Code sessions fetch without the lookup and never contact that host for it.
>
> Where `disabledBuiltinTools` lists the tool name `WebFetch`, no lookup is made, whatever this key says.

***

#### `builtinToolPolicy`

object: name → valueSince 1.8089.0

**Built-in tool policy.** Approval per tool or rule such as Bash(curl \*). “Always ask”: each matching call needs user approval. To block, use Disabled built-in tools.

> [accordion] More detail
>
> Entries use the tool names, rules, and limits of `disabledBuiltinTools`.
>
> `ask` also turns off users' saved “always allow” choices for that tool. After two hours, a scheduled task in the Claude tab skips unapproved calls.
>
> With `ask` on `Write` and `Edit` alone, Claude's shell commands can change files without a prompt, so set `Bash` to `ask`.
>
> **Rules such as `Bash(curl *)`:** Claude Code managed settings usually win without `parentSettingsBehavior: merge`. A tool name like `Bash` still applies. Update all devices first: older versions drop these rules, so the tool runs without a prompt.

***

#### `disabledBuiltinTools`

object\[]Since 1.2581.0

**Disabled built-in tools.** Built-in tools, or rules such as Read(//etc/\*\*), blocked for Claude. Shell commands do not fully follow file-path rules.

> [accordion] More detail
>
> A [tool name](https://code.claude.com/docs/en/tools-reference) or [permission rule](https://code.claude.com/docs/en/permissions#permission-rule-syntax). Start full paths with `//`. A relative rule covers only a Code project folder. `Bash(…)` rules apply only in Code, not to `PowerShell`. Command rules aren't a security boundary.
>
> `mcp__visualize__show_widget` draws charts. `mcp__memory` is memory outside Code.
>
> The list doesn't stop all plugin code or hooks. A hook's connector call is stopped only in Code.
>
> Only Code's sandbox (`allowedWorkspaceFolders`) hides a denied folder from its shell: deny the full path.

> [accordion] Child attributes (2)
>
> **tool** `string` *required*
>
> The tool or rule, as in the list.
>
> **surfaces** `enum[]`
>
> Where it is blocked: `claude` or `code`, the two parts of the app. Left out, both.
>
> Any of: `claude`, `code`
>
> > [accordion] More detail
> >
> > Only `WebSearch` and `WebFetch` can have surfaces. Another tool is blocked everywhere. Older versions ignore an entry with surfaces and leave its tool on. If every entry of the list has surfaces, they turn every tool off, so keep one plain entry, such as `mcp__none__none`, which no tool has.

***

#### `toolSearchEnabled`

booleanSince 1.21459.0

**Enable tool search.** Load MCP tool definitions only when Claude needs them, which saves context (tool search). Unset: on for most gateways.

[Guide for this setting](/docs/third-party/claude-desktop/gateway#mcp-tool-search)

> [accordion] More detail
>
> On a gateway, it is on unless set to `false`. It is also on for Vertex AI, Bedrock, and Bedrock Mantle with a base URL at Amazon’s or Google’s own host. With any other base URL on those three, and on Foundry, it is off unless set to `true`. With a base URL, and on Foundry, it also switches Claude Code’s other betas.
>
> Claude sends a beta: `advanced-tool-use-2025-11-20` on Foundry, and `tool-search-tool-2025-10-19` elsewhere. If that is refused with HTTP 400 or 422, Claude retries without tool search.
>
> On the Claude API, and on those three with no base URL, this key has no effect. PrivateLink and Private Service Connect names count as Amazon’s or Google’s.

***

#### `organizationInstructions`

stringSince 1.37937.0

**Organization instructions.** Appended to Claude’s system prompt. Guidance the model follows, not an enforced control. Up to 3,000 characters.

> [accordion] More detail
>
> Claude is told that they take priority over a user's personal preferences.
>
> A value over 3,000 characters is ignored with a configuration error, not shortened. The Group Policy (ADMX) and Intune text box holds a single line. JSON, `.mobileconfig` and `.reg` files keep line breaks.

***

#### `requireCoworkFullVmSandbox`

booleanDefault: false

Deprecated (On third-party deployments Claude Desktop no longer reads the key and ignores any value set for it. Remove it from your configuration.)

Since 1.2581.0

**Require full VM sandbox.** Runs tools inside an isolated VM instead of the host. Stronger isolation; slower file access and no host-process tools.

[Admin Console](#the-works-with-column): Not available.

***

### Authentication

#### `disableDeploymentModeChooser`

booleanDefault: falseSince 1.3834.0

**Disable Claude.ai sign-in.** Users see only this provider at the login screen. The option to sign in to Claude.ai is hidden.

[Admin Console](#the-works-with-column): Not available.

> [accordion] More detail
>
> In an MDM profile, this key also keeps that profile in charge. Without it, a user can sign in to Claude.ai with an organization that configures Claude Desktop in the Admin Console. The device then mostly follows that organization's configuration, at later launches too.
>
> * A value sent only by the bootstrap server does not do this.
> * `forceLoginOrgUUID` in the profile limits the move to the organizations it lists.
> * Added to a profile that sets only app-behavior keys such as `disableAutoUpdates`, it makes that profile the device's whole configuration.

***

#### `deploymentMode`

enum

MDM only (You can set the key only in an MDM profile or the local configuration file. Claude Desktop ignores it in a bootstrap server's response. Where a key's description says MDM profile only, you cannot set the key in the local configuration file either.)

Since 4.16336.0

**Deployment mode.** Whether Claude Desktop runs only on your third-party setup, only signed in to Claude.ai, or as each person chooses at sign-in.

One of: `any`, `3p`, `1p`

[Admin Console](#the-works-with-column): Not available.

> [accordion] More detail
>
> Replaces `disableDeploymentModeChooser`: use `3p` for its `true`. `3p` or `1p` wins over it. A bootstrap server can change it, not this key. Earlier versions do not read this key.
>
> * `3p`: keeps the app on the connection this configuration names, with no Claude.ai sign-in. With no connection, Claude.ai sign-in opens. To block Claude.ai sign-in, name a connection.
> * `1p`: always Claude.ai sign-in, even where a connection is named. No Claude API account sign-in and no setup of the user's own.
> * `any`: the same as unset.
>
> In an MDM profile, `3p` or `1p` blocks a move to an Admin Console organization. It also makes that profile the device's whole configuration, even one of app-behavior keys only. In a user's own saved configuration, the user can change it.
>
> A misspelled value counts as `3p`.

***

#### `disableDeepLinkRegistration`

booleanDefault: falseSince 1.6889.0

**Disable claude:// deep-link handling.** Stop external apps and websites from opening Claude Desktop via claude:// links.

> [accordion] More detail
>
> The Claude tab then offers no sign-in to a connector that a plugin brings. That sign-in returns to the app by a claude:// link.

***

### Built-in browser

#### `builtinBrowserEnabled`

booleanDefault: falseSince 2.2553.0

**Allow the built-in browser.** A browser in the app where users and Claude can open and work with web pages. Site sign-ins stay on the device until cleared.

[Admin Console](#the-works-with-column): Set automatically.

> [accordion] More detail
>
> The app checks the addresses of public sites that open or are framed in the browser (query removed) against Anthropic's site safety list on `releases.claude.com`.
>
> * The check is signed out, with no account, organization, or device identifier. In an Admin Console organization it is signed in, on the host that serves the configuration.
> * Private addresses, names resolving to them, and internal-suffix or single-label names are never sent. A name under a public domain is checked even if only your VPN resolves it.
> * Allow `releases.claude.com` through your firewall. If a check fails, users can browse but Claude's page tools stay off for that site.

***

#### `builtinBrowserDefaultDomainPolicy`

enumDefault: allowSince 2.2553.0

**Default site policy in the built-in browser.** Whether Claude may open sites in the built-in browser by default. Users can still view any site. Unset: allow.

One of: `allow` (default), `block`

[Admin Console](#the-works-with-column): Set automatically.

> [accordion] More detail
>
> Under `block`, allowed sites open even if `allowedEgressHosts` leaves them out.

***

#### `builtinBrowserAllowedDomains`

string\[]Since 2.2553.0

**Allowed sites in the built-in browser.** Sites Claude may open, read, and act on in the built-in browser when the default site policy is block. Users can still view other sites.

[Admin Console](#the-works-with-column): Set automatically.

> [accordion] More detail
>
> Entries are as the plain ones of `allowedEgressHosts`, except:
>
> * `example.com` also covers `www.example.com`, but no other subdomain.
> * `*`, `$packageManagers` and a wildcard on a public suffix, such as `*.co.uk`, are ignored.
>
> A site that `builtinBrowserBlockedDomains` or Anthropic's site safety list blocks stays blocked to Claude. Where the safety list only asks for confirmation, Claude works with a listed site and does not ask each time.

***

#### `builtinBrowserBlockedDomains`

string\[]Since 2.2553.0

**Blocked sites in the built-in browser.** Sites Claude may not open, read, or act on in the built-in browser, even if an allowed site covers them. Users can still view them.

[Admin Console](#the-works-with-column): Set automatically.

> [accordion] More detail
>
> Entries use the format of the plain ones in `allowedEgressHosts`, without `$packageManagers`. `*` blocks every external site under the `allow` policy, and does nothing under `block`. `example.com` also covers `www.example.com`, but no other subdomain.
>
> A blocked site is refused before the site safety check, so its address is never sent to Anthropic.

***

#### `builtinBrowserDataImportEnabled`

booleanSince 20.12914.0

**Import cookies from other browsers.** Let users import another browser’s cookies, so sites open signed in.

[Admin Console](#the-works-with-column): Not available.

> [accordion] More detail
>
> Users confirm the import on their computer, then choose the browser and the sites. Claude can then use those sites signed in as the user, under the same site policy and safety check. From Chrome-based browsers, it also copies the chosen sites’ saved data. On Windows, only Firefox cookies can be imported. If you turn this off later, cookies already imported stay until they expire or the user clears the browser’s data.

***

#### `builtinBrowserSignInCodesEnabled`

booleanSince 20.10192.0

**One-time sign-in codes.** Let Claude find a one-time sign-in code in a user’s connected apps, such as email, and offer it for them to approve.

[Admin Console](#the-works-with-column): Not available.

> [accordion] More detail
>
> Applies in the built-in browser and in Claude in Chrome. Users can always type a code themselves. Claude offers no code at sites that the app knows as banks or payment sites. Nor does it at the sign-in services of Google, Apple, Microsoft, Okta, Auth0 and GitHub.
>
> A code that Claude finds stays in the chat, and in any logs that hold the chat.

***

#### `builtinBrowserClientCertificateHosts`

string\[]

MDM only (You can set the key only in an MDM profile or the local configuration file. Claude Desktop ignores it in a bootstrap server's response. Where a key's description says MDM profile only, you cannot set the key in the local configuration file either.)

Since 5.11492.0

**Sites allowed a client certificate in the built-in browser and preview panes.** Sites that get a client certificate from the device’s store when they ask for one in the built-in browser or a preview pane. Unset: none.

[Admin Console](#the-works-with-column): Not available.

> [accordion] More detail
>
> Entries use the `allowedEgressHosts` format: `host`, `host:port`, or `*.example.com` for its subdomains only. An IPv6 address goes in brackets, such as `[2001:db8::5]`, and a single-label name such as `intranet` is matched exactly. A bare `*` admits every site. A listed site gets the first matching certificate without asking. If a TLS-inspecting proxy asks for a certificate in a site’s place, list that site, not the proxy. Unlisted sites get none from these panes, which also make no background requests to a host you declared unless an entry names it. Only machine-wide device management can set it: a value from per-user Windows policy or the local configuration file is shown but not applied. A change applies at the next start.

***

### Claude.ai data import

#### `claudeAiImport`

objectSince 1.10628.0

**Claude.ai data import.** Lets users import Claude.ai chats and projects, and earlier Claude sessions on this device.

> [accordion] Child attributes (5)
>
> **enabled** `boolean` (default: false)
>
> Lets users import a Claude.ai data export, earlier sessions here, or another device’s Claude Desktop export, in Settings → Import & export.
>
> > [accordion] More detail
> >
> > The user confirms another device’s export is their own. Memory and some app preferences apply at once. Artifacts other than live artifacts come where users can list and open them, unless the type’s setting is off. Tasks, plugins, and skills arrive turned off. Local MCP servers start when the user adds them in a dialog. Each needs its setting on: `scheduledTasksEnabled`, `userPluginUploadsEnabled`, `skillCreationEnabled`, `isLocalDevMcpEnabled`.
>
> **allowedOrganizationUuids** `string[]`
>
> When set, users import by sign-in only, and only from the Claude.ai organizations with these IDs.
>
> > [accordion] More detail
> >
> > * The list narrows `enabled`. It turns nothing on by itself and does not affect `automatic3pImport`.
> > * An empty list, or one that cannot be read, allows no organization, so no import is offered. A null or empty string counts as unset.
> > * Each import is reported to your OpenTelemetry collector with the ID of its organization. Set `otlpDesktopLogLevel` to `info` to receive it.
>
> **automatic3pImport** `boolean`
>
> Copy this computer’s earlier third-party sessions into the app once, in the background. Independent of `enabled`.
>
> > [accordion] More detail
> >
> > Unset is off except in Admin Console organizations. Without the Admin Console, also set `deploymentOrganizationUuid`: only sessions stored before then are copied.
> >
> > Most copied chats and tasks continue without confirmation. Without asking, it copies more, such as:
> >
> > * Memory, global and project instructions, Instructions for Claude, and project descriptions, used at once, unreviewed.
> > * Folders of projects and tasks. Claude can read and change them.
> > * Scheduled tasks, which run if they were on. One in Auto or bypass permissions mode gets Auto mode if its tab offers it (`autoModeEnabled`).
> > * Artifacts.
> > * Uploaded plugins, unless `userPluginUploadsEnabled` is off. They can run programs.
> > * Saved skills, unless `skillCreationEnabled` is off.
>
> **exportEnabled** `boolean` (default: false)
>
> Lets users export their Claude data on this device as a zip file, to import on another device. No effect unless Enable import is on.
>
> > [accordion] More detail
> >
> > The zip can contain sessions, projects and their files, memory, scheduled tasks, saved skills, and uploaded plugins. It can also contain artifacts other than live artifacts, some app preferences, and local MCP server commands. Passwords or API keys in them are included. Treat it as sensitive data.
> >
> > This setting does not cover the `/export` command.
>
> **bannerBehavior** `enum`
>
> Prompt to import on a new chat or task, if Enable import is on. `show`: always. `detect`: if earlier Claude sessions are found (default).
>
> One of: `off`, `detect`, `show`

***

### Artifacts

#### `artifactsEnabled`

booleanSince 4.16336.0

**Allow Artifacts.** Let users open and change designs and slide decks. To let them make new ones, also turn on Design, Slides, or both.

[Guide for this setting](/docs/third-party/claude-desktop/design-and-slides)

> [accordion] More detail
>
> While this key is off or unset, designs and slide decks already on a device cannot be opened. They are not deleted. On a device, live artifacts (interactive pages) do not depend on this key.

***

#### `artifactsDesignSystemPlugins`

string\[]Since 5.11492.0

**Design systems.** Allow Claude to use these plugins as design systems in Design and Slides. Enter each plugin as name\@marketplace. The first is the default.

[Guide for this setting](/docs/third-party/claude-desktop/design-and-slides#design-systems)

> [accordion] More detail
>
> Has no effect until Artifacts, and Design, Slides, or both, are on. Add each plugin’s marketplace to Plugin marketplaces and pin it there, or the plugin is not offered. A Git marketplace needs a full commit SHA as its `ref`. A `url` marketplace needs `manifestSha256` and the archive’s `sha256` in its `marketplace.json`, unless your gateway’s or bootstrap server’s origin serves the marketplace. A plugin kept in another repository is never offered.

***

#### `artifactsDesignSystemsEnabled`

booleanSince 19.9903.0

**Allow design systems.** Let users capture colors, fonts, and components once so Claude applies them to new decks and designs.

[Guide for this setting](/docs/third-party/claude-desktop/design-and-slides#design-systems)

> [accordion] More detail
>
> Has no effect until Artifacts, and Design, Slides, or both, are on. When off, users cannot add or pick a design system, and neither your organization’s default nor their own applies. Nothing is deleted, and a conversation keeps the design system that it already uses. While this is unset, a plugin listed in `artifactsDesignSystemPlugins` stays available.

***

#### `artifactsDesignEnabled`

booleanSince 4.16336.0

**Allow Design.** Let users make new designs while Artifacts is on. If this is off, they can still open and change existing designs.

***

#### `artifactsSlidesEnabled`

booleanSince 4.16336.0

**Allow Slides.** Let users make new slide decks while Artifacts is on. If this is off, they can still open and change existing decks.

***

#### `liveArtifactsEnabled`

booleanSince 18.57950.0

**Allow Live Artifacts.** Let Claude save live artifacts (interactive pages) on users’ computers. When off, users see only a saved preview of each page, if any.

> [accordion] More detail
>
> Covers live artifacts made in chats, in tasks, and in Code sessions. While this is off, Claude cannot make or change one. Turning it off deletes none, but they no longer open, so they cannot use connectors or ask Claude. Viewing the saved preview is not use, so `chatSessionRetentionDays` can still delete those made in chats. `artifactsEnabled` does not govern live artifacts.

***

#### `artifactsClaudeEnabled`

booleanSince 19.9903.0

**Allow Claude in artifacts.** Let artifacts ask Claude. When off, an artifact still opens, and its requests to Claude fail.

> [accordion] More detail
>
> On a device, this covers every live artifact, and every other artifact whose page asks Claude itself. To stop live artifacts altogether, use `liveArtifactsEnabled`.

***

#### `artifactsConnectorsEnabled`

booleanSince 19.9903.0

**Allow artifact connectors.** Let artifacts call users’ connectors. When off, an artifact still opens, and those calls fail.

> [accordion] More detail
>
> On a device, this covers every live artifact. To stop live artifacts altogether, use `liveArtifactsEnabled`.

***

#### `artifactsDeviceAccessEnabled`

booleanSince 20.3155.0

**Allow artifacts to use devices.** Let artifacts ask each person for camera or microphone access.

> [accordion] More detail
>
> An artifact can save what it captures, or send it to Claude or to other people who have it open. In a browser, an artifact can also ask for motion access. On a device, this covers live artifacts, which can use the camera and microphone.

***

#### `artifactsEmbeddedVideosEnabled`

booleanSince 20.3155.0

**Allow embedded videos in artifacts.** Let artifacts play videos from YouTube, Vimeo, Loom, and Google Drive.

> [accordion] More detail
>
> On unless set to `false` (in Claude for Government, off unless `true`). Each player loads straight from its site. When off, a slide links to the video instead.
>
> Where Claude runs on people’s computers, `disableNonessentialServices` turns videos off too, and an organization under HIPAA gets none.
>
> In a firewall, allow `www.youtube-nocookie.com`, `player.vimeo.com`, `www.loom.com`, and `drive.google.com`, and the hosts that serve their videos.

***

## Connectors

### MCP

#### `managedMcpServers`

object\[]Since 1.2581.0

**Managed MCP servers.** Org-pushed MCP servers: remote (HTTP/SSE) or local (stdio command).

> [accordion] More detail
>
> `toolPolicy`, by tool name:
>
> * `allow`: pre-approves the tool, except in Code. GitHub tools that cannot be undone and Microsoft 365 tools that send or schedule need an exact name set in MDM or the Admin Console. Auto mode's safety check still applies.
> * `ask`: every call needs approval. After two hours, a scheduled task in the Claude tab skips unapproved calls.
> * `blocked`: removes the tool.
>
> A name can use `*`, like `read_*`. In third-party mode, an exact name takes priority on servers the app connects to, except over a `blocked` name like `delete_*`. Otherwise the strictest applies. To block by default, use `"*": "blocked"` plus exact `allow` names.

> [accordion] Child attributes
>
> **name** `string` *required*
>
> Must be unique. A rename resets each user’s on/off choice, tool permissions and device sign-in, and can break a plugin server’s match.
>
> > [accordion] More detail
> >
> > After a rename:
> >
> > * Users' own choices start over: a server they had turned off can be on again, and a tool they had blocked is no longer blocked.
> > * If a plugin's server matched this entry by name, the entry's `toolPolicy` may stop applying to it.
> > * In the Admin Console, enter a permission policy's rules for the server again. They do not carry over.
> > * Giving the entry its old name back restores users' choices and tool permissions.
> >
> > Do not reuse an old name for a different server. It can inherit choices that users made for the old one.
>
> **toolPolicy** `object: name → value`
>
> Sets tool approval. On third-party, “Always ask” and “Blocked” stop plugins’ own calls, except to SSH hosts. Hooks may need “Always allow”.
>
> > [accordion] More detail
> >
> > Plugins' own code can call an `allow` or unlisted tool without approval. Some built-in write tools ask by default. `blocked` can stop a hook. In SSH sessions, all but `allow` by exact name can. What the hook guards can still run.
> >
> > The policy also covers a plugin's server with this entry's URL or name.
> >
> > * It follows this entry, not `orgPluginSettings`, even with no `toolPolicy`. A built-in (`server`) entry applies only with `toolPolicy`, a local one only where it has a `command`.
> > * For a plugin-only server, use `transport: "policy-only"`.
> > * Claude Code runs some plugin servers. There, `allow` counts only in a `policy-only` entry or `orgPluginSettings`. Claude Code managed settings usually win without `parentSettingsBehavior: merge`. No value stops hooks there or to SSH hosts.
>
> > [tab] microsoft365
> >
> > Applies when `server` is `microsoft365`. The in-app configuration window calls it **Microsoft 365**.
> >
> > **server** `string` *required*
> >
> > Which bundled connector this entry turns on. Set instead of a transport; each built-in server has its own fields.
> >
> > Must be: `microsoft365`
> >
> > **tenantId** `string` *required*
> >
> > Your organization’s Microsoft Entra directory (tenant) ID.
> >
> > **clientId** `string` *required*
> >
> > OAuth app client ID for this built-in server. Optional for GitHub, where people can connect with their GitHub CLI sign-in instead.
> >
> > **azureCloud** `enum`
> >
> > Microsoft cloud for sign-in and Graph. Use global for commercial Microsoft 365. US Government clouds need your own app registration.
> >
> > One of: `global`, `us-gov-high`, `us-gov-dod`
> >
> > **continuousAccessEvaluation** `enum` (default: enabled)
> >
> > Requests Microsoft Graph tokens that last up to about 28 hours but can be revoked within minutes. “disabled” keeps one-hour tokens.
> >
> > One of: `enabled` (default), `disabled`
> >
> > > [accordion] More detail
> > >
> > > With a Conditional Access policy on IP named locations or Global Secure Access compliant networks, a token presented from outside that network is cut off. Tenants without such a policy get no network-based replay protection.
> > >
> > > After a change, users sign in again.
> >
> > **scope** `string`
> >
> > What the server may request at sign-in. If blank, the server requests Desktop’s default set of read scopes.
> >
> > **sensitivityLabels** `object[]`
> >
> > Blocks Outlook email and Word, Excel, PowerPoint, PDF and MP4 files in OneDrive and SharePoint with these Purview labels.
> >
> > > [accordion] More detail
> > >
> > > * **Checked:** files by extension, and email with its attachments by the email's label. Word, Excel, PowerPoint and PDF attachments are also checked by their own label, except .doc, .xls and .ppt attachments. OneNote, Loop and Whiteboard items are refused.
> > > * **Not checked:** new files and new email, calendar events, Teams messages, site pages and meeting transcripts. Nor are files in a folder that is moved, copied or deleted.
> > > * **Search** can show a blocked file's name or an email's headers until Microsoft indexes the label.
> > > * **Tenant:** `tenantId` must be your tenant's GUID. Give other Microsoft 365 entries that can reach your tenant the GUID and this list too, or remove them.
> > >
> > > Update all devices first: an older version blocks only files, or nothing.
> >
> > > [accordion] Child attributes (2)
> > >
> > > **sensitivityLabels.labelId** `string` *required*
> > >
> > > The Purview label’s GUID, not its name. A parent label does not cover its sublabels: list each sublabel too.
> > >
> > > **sensitivityLabels.effect** `string` *required*
> > >
> > > What the connector does with files and email that carry the label. The only effect is “block”: the connector refuses to read or change them.
>
> > [tab] websearch
> >
> > Applies when `server` is `websearch`. The in-app configuration window calls it **Web search**.
> >
> > **headers** `object: name → value`
> >
> > Static routing and tenant headers, sent only to the server’s own origin. No credentials here: use the headers helper script for those.
> >
> > **headersHelper** `string`
> >
> > Consent required (A value that a bootstrap server delivers applies only after the user approves it, unless machine-scoped device management set that server's address. The trustBootstrapDelivery key overrides that default. A value set in an MDM profile, the local configuration file or the Enterprise Admin Console needs no approval.)
> >
> > Script that prints the auth header as a JSON object to stdout. Runs before each request (cached for the TTL below).
> >
> > > [accordion] More detail
> > >
> > > The helper normally runs with `CLAUDE_CODE_MCP_SERVER_NAME` set to this entry's `name`, so one script can serve several servers. Put the variable in double quotes, compare it with the names you expect, and do not pass it to another command.
> >
> > **headersHelperArgs** `string[]`
> >
> > Consent required (A value that a bootstrap server delivers applies only after the user approves it, unless machine-scoped device management set that server's address. The trustBootstrapDelivery key overrides that default. A value set in an MDM profile, the local configuration file or the Enterprise Admin Console needs no approval.)
> >
> > Arguments passed to the headers helper script, one per entry, in order. Leave unset to run it with none.
> >
> > > [accordion] More detail
> > >
> > > * An argument cannot be empty or contain a double quote, a percent sign or a control character.
> > > * Do not put secrets in arguments. They are visible in the app log and to other processes on the device.
> > > * Have the script fail when a needed argument is missing. A version that does not know this setting passes none.
> >
> > **headersHelperTtlSec** `integer`
> >
> > How long the helper’s headers are reused before it runs again, in seconds. Defaults to 300.
> >
> > **headersHelperRefreshBufferSec** `integer`
> >
> > The helper re-runs mid-session this many seconds before the TTL expires. Defaults to 60. Keep it larger than the helper’s typical runtime.
> >
> > **server** `string` *required*
> >
> > Which bundled connector this entry turns on. Set instead of a transport; each built-in server has its own fields.
> >
> > Must be: `websearch`
> >
> > **provider** `enum` *required*
> >
> > Runs web search from the user’s device, for inference providers without built-in search. Supply the API key with the headers helper script.
> >
> > One of: `brave`, `tavily`, `exa`, `custom`
> >
> > > [accordion] More detail
> > >
> > > Not needed on the Anthropic API or Vertex, where the model's built-in web search is available.
> > >
> > > Every search provider except `custom` needs an auth header. The API key is a credential, so have `headersHelper` print the header rather than storing it in `headers`:
> > >
> > > * **Brave:** `X-Subscription-Token`
> > > * **Exa:** `x-api-key`
> > > * **Tavily:** `Authorization` (Bearer …)
> >
> > **platformOverrides** `object`
> >
> > On that operating system, each setting here replaces the entry’s own. A setting left out keeps the entry’s.
> >
> > > [accordion] More detail
> > >
> > > Lists and maps are replaced, not merged.
> > >
> > > * A local (`stdio`) entry can repeat `command`, `args`, `env`, `envHelper` and `envHelperArgs`.
> > > * A remote or web search entry can repeat `headersHelper` and `headersHelperArgs`. Set `headersHelper` here only if the entry sets it too.
> > > * A mistake under any operating system drops the server on all.
> > > * Older versions ignore this setting and use the entry's values. They and some later versions drop a local entry with no `command` of its own. Until all devices are updated, put the Windows values in the entry itself.
> >
> > > [accordion] Child attributes (3)
> > >
> > > **platformOverrides.win32** `object: name → value`
> > >
> > > On Windows, these replace the entry’s own settings. A setting left out keeps the entry’s value.
> > >
> > > **platformOverrides.darwin** `object: name → value`
> > >
> > > On macOS, these replace the entry’s own settings. A setting left out keeps the entry’s value.
> > >
> > > **platformOverrides.linux** `object: name → value`
> > >
> > > On Linux, these replace the entry’s own settings. A setting left out keeps the entry’s value.
> >
> > **customUrl** `string`
> >
> > POST endpoint accepting \{q} JSON and returning a results\[] array. Only used when provider is Custom.
>
> > [tab] github
> >
> > Applies when `server` is `github`. The in-app configuration window calls it **GitHub**.
> >
> > **server** `string` *required*
> >
> > Which bundled connector this entry turns on. Set instead of a transport; each built-in server has its own fields.
> >
> > Must be: `github`
> >
> > **clientId** `string`
> >
> > GitHub OAuth app client ID (device flow must be enabled on the app). If blank, people connect with their GitHub CLI sign-in.
> >
> > > [accordion] More detail
> > >
> > > Without `clientId`, **Connect** asks whether Claude may use the person's GitHub CLI (`gh`) sign-in.
> > >
> > > * **Access:** Claude gets all of that sign-in's access, within `toolsets`, `readOnly`, and `toolPolicy`. A `scope`, or a `host` with a port, needs a `clientId`.
> > > * **Sign-in:** people first run `gh auth login`, adding `--hostname` for GitHub Enterprise Server.
> > > * **Older versions** drop an entry without `clientId`. Update them first.
> >
> > **host** `string`
> >
> > Leave blank for github.com. For GitHub Enterprise Server, your instance’s base URL.
> >
> > **scope** `string`
> >
> > Space-separated GitHub OAuth scopes for the client ID. Unset: Desktop’s defaults. Ignored for GitHub Apps: their registration sets them.
> >
> > **toolsets** `string`
> >
> > Comma-separated github-mcp-server toolsets to enable. If blank, the bundled server’s default toolsets are used.
> >
> > > [accordion] More detail
> > >
> > > A person approves tools that change something per call or, outside Code, per task, unless `toolPolicy` says otherwise. In a task in Auto mode, the safety check decides.
> > >
> > > A `"*"` or wildcard `allow` doesn't cover `merge_pull_request`, `push_files`, `create_or_update_file`, `delete_file`, `actions_run_trigger`, `pull_request_review_write`, `delete_repository`. An `allow` by name does, when MDM, a server that MDM names, or the Admin Console sets it.
> >
> > **readOnly** `boolean`
> >
> > Offer only read tools — the server registers no write tools at all.
>
> > [tab] http / sse
> >
> > Applies when `transport` is `http` or `sse`. The in-app configuration window calls it **Streamable HTTP** or **SSE (legacy)**.
> >
> > **transport** `enum` *required*
> >
> > How the app connects: HTTP, legacy SSE or a local command (stdio). policy-only connects to nothing: it sets a plugin server’s tool policy.
> >
> > One of: `http`, `sse`
> >
> > **url** `string` *required*
> >
> > HTTPS endpoint of the remote MCP server. Enter its final address: A redirect is followed only if it adds or drops a slash at the end.
> >
> > **oauth** `object`
> >
> > OAuth sign-in for a remote server: register a client automatically, use your own client ID, or use an Anthropic-hosted client identity.
> >
> > [Guide for this setting](/docs/third-party/claude-desktop/mcp-sign-in)
> >
> > > [accordion] More detail
> > >
> > > Choose **Bring your own client** when the provider requires an OAuth client that you register, and set `clientId`. Add `clientSecret` and `authorizationServer` only when the provider also requires the secret.
> >
> > > [accordion] Child attributes
> > >
> > > > [tab] dcr
> > > >
> > > > Applies when `oauth.mode` is `dcr`. The in-app configuration window calls it **Auto-register (dynamic client registration)**. No other fields apply.
> > > >
> > > > Write `"oauth": true`. `{"mode": "dcr"}` means the same and takes no other member. To register automatically with scopes of your choice, write an object that sets any of `scope`, `appendOfflineAccess` and `additionalRedirectReferrerHosts` and nothing else, as Bring your own client describes.
> > >
> > > > [tab] byo
> > > >
> > > > Applies when `oauth.mode` is `byo`. The in-app configuration window calls it **Bring your own client**.
> > > >
> > > > `mode` can be left out. Without `clientId` the object may set only `scope`, `appendOfflineAccess` and `additionalRedirectReferrerHosts`, and the app registers a client automatically; with any other member listed here and no `clientId`, the app drops the entry.
> > > >
> > > > **oauth.clientId** `string`
> > > >
> > > > OAuth client ID from your identity provider’s app registration. Unset: auto-register (dynamic client registration).
> > > >
> > > > **oauth.clientSecret** `string`
> > > >
> > > > Only if the provider requires one. The Admin Console stores only a Google Desktop-app secret (GOCSPX-…). For others use the helper script.
> > > >
> > > > **oauth.clientSecretHelper** `string`
> > > >
> > > > Consent required (A value that a bootstrap server delivers applies only after the user approves it, unless machine-scoped device management set that server's address. The trustBootstrapDelivery key overrides that default. A value set in an MDM profile, the local configuration file or the Enterprise Admin Console needs no approval.)
> > > >
> > > > Script that prints the client secret as a JSON object with a single clientSecret key. Takes priority over Client secret.
> > > >
> > > > > [accordion] More detail
> > > > >
> > > > > * Its standard output must be exactly `{"clientSecret": "…"}`, with no other keys or lines. Any other output stops the server from connecting.
> > > > > * It must exit with code `0` within 30 seconds.
> > > > > * It runs with no arguments each time the server connects and each time its sign-in is renewed in the background. Choose a script that does not prompt the user.
> > > > >
> > > > > The helper normally runs with `CLAUDE_CODE_MCP_SERVER_NAME` set to this entry's `name`, so one script can serve several servers. Put the variable in double quotes, compare it with the names you expect, and do not pass it to another command.
> > > >
> > > > **oauth.authorizationServer** `string[]`
> > > >
> > > > Issuer URLs the OAuth sign-in may use, as a JSON array. Pre-filled by presets; ask your IdP admin if unsure.
> > > >
> > > > **oauth.authorizationUrl** `string`
> > > >
> > > > Only for IdPs that don’t serve a .well-known discovery document. Set together with Token URL; requires Client ID.
> > > >
> > > > **oauth.tokenUrl** `string`
> > > >
> > > > Only for IdPs that don’t serve a .well-known discovery document. Set together with Authorization URL; requires Client ID.
> > > >
> > > > **oauth.tenantId** `string`
> > > >
> > > > Required for single-tenant Entra apps. Leave blank for multi-tenant or non-Microsoft IdPs.
> > > >
> > > > > [accordion] More detail
> > > > >
> > > > > For a GCC High or DoD tenant, leave this unset and set `authorizationServer` to `["https://login.microsoftonline.us/<tenant-id>/v2.0"]`.
> > > >
> > > > **oauth.authFlow** `enum`
> > > >
> > > > How Entra sign-in runs for this server: the system browser (default) or the OS identity broker.
> > > >
> > > > One of: `browser`, `broker`
> > > >
> > > > > [accordion] More detail
> > > > >
> > > > > `broker` can satisfy Conditional Access policies requiring a compliant or managed device, or token protection.
> > > > >
> > > > > * It requires `tenantId`, `clientId` and `scope`, an Entra-registered device, and Company Portal on macOS.
> > > > > * It works only with commercial and GCC tenants. For other tenants, do not set `tenantId`. See [GCC High and DoD tenants](https://claude.com/docs/third-party/claude-desktop/entra-broker#gcc-high-and-dod-tenants).
> > > > > * The app registration must list the [broker redirect URIs](https://claude.com/docs/third-party/claude-desktop/entra-broker).
> > > > > * Where the broker is not available, as on Linux, sign-in uses the system browser.
> > > >
> > > > **oauth.autoConnect** `boolean`
> > > >
> > > > Signs each person in without a Connect press, if your identity provider can do it with no prompt. Otherwise they press Connect.
> > > >
> > > > [Guide for this setting](/docs/third-party/claude-desktop/mcp-sign-in)
> > > >
> > > > > [accordion] More detail
> > > > >
> > > > > * **Requires:** `clientId`, `scope` (with `openid`, unless `authFlow` is `broker`), and `tenantId`, one `authorizationServer`, or `authorizationUrl` with `tokenUrl`. Otherwise the entry is not loaded.
> > > > > * **Windows:** for Entra ID set `authFlow` to `broker`. Another provider must accept the Windows sign-in.
> > > > > * **Same person:** the account must carry the user name or email address that the person has in Claude.
> > > > > * **If it fails:** `main.log` says why.
> > > >
> > > > **oauth.enterpriseManaged** `boolean`
> > > >
> > > > Your identity provider confirms each person to this server, so nobody presses Connect. If it cannot, they press Connect.
> > > >
> > > > [Guide for this setting](/docs/third-party/claude-desktop/mcp-sign-in)
> > > >
> > > > > [accordion] More detail
> > > > >
> > > > > * **Requires:** `clientId`, one `authorizationServer`, and an API `scope`, all from the connector's service.
> > > > > * **App sign-in:** `inferenceIdpOidc` with `bearerTokenType` `access_token`, or `bootstrapOidc` with a `clientId` whose ID tokens your gateway never gets. Its `scopes` need `openid`, `profile`, `email`, and `offline_access`.
> > > > > * **At your identity provider:** let that client connect to the service. In Okta, make it an AI agent with `Client ID only`.
> > > >
> > > > **oauth.scope** `string`
> > > >
> > > > Space-separated scopes to request. Unset: the scopes the server advertises. Required with Tenant ID, Auto-connect, or no resource parameter.
> > > >
> > > > **oauth.appendOfflineAccess** `boolean`
> > > >
> > > > Requests offline_access (for a refresh token) even where the app cannot see that your IdP supports it. Leave unset for Google.
> > > >
> > > > > [accordion] More detail
> > > > >
> > > > > Usually leave this unset: browser sign-in adds `offline_access` when your identity provider lists it in `scopes_supported`. **Off** does not stop that. Off only stops the app asking Google for a refresh token.
> > > > >
> > > > > **On** also adds it when it is not listed. With `authorizationUrl` and `tokenUrl` the app reads no such list: use On if your provider accepts that scope.
> > > > >
> > > > > If neither `scope` nor the MCP server names a scope, the app adds nothing, so set `scope`.
> > > >
> > > > **oauth.omitResource** `boolean`
> > > >
> > > > Sends no OAuth resource parameter. Use only if your identity provider rejects it. Requires Client ID, Scope and one sign-in server.
> > > >
> > > > [Guide for this setting](/docs/third-party/claude-desktop/mcp-sign-in#omit-the-resource-parameter)
> > > >
> > > > > [accordion] More detail
> > > > >
> > > > > By default, sign-in sends, as the OAuth `resource` parameter, the URL that this server publishes. That ties the token to this server. Entra ID rejects the parameter with `AADSTS9010010` when the URL is not an Application ID URI in your tenant.
> > > > >
> > > > > * **Requires:** `clientId`, a `scope` with an API scope, and exactly one of `tenantId`, a single `authorizationServer`, or `authorizationUrl` with `tokenUrl`. Otherwise the entry is not loaded.
> > > > > * **Risk:** `scope` alone now says which API the token is for, so check that it names this server's app. A scope for another app is accepted, and this server receives a token meant for that app.
> > > > > * **Entra ID:** write the scope in full, as in `api://<app-id>/<scope>`.
> > > >
> > > > **oauth.callbackHost** `enum`
> > > >
> > > > Use localhost only if your IdP’s registered redirect URI specifies it.
> > > >
> > > > One of: `127.0.0.1`, `localhost`
> > > >
> > > > **oauth.callbackPort** `integer`
> > > >
> > > > Only set if your IdP requires an exact-match redirect port. Entra accepts any.
> > > >
> > > > **oauth.additionalRedirectReferrerHosts** `string`
> > > >
> > > > Space-separated hostnames also accepted as the referrer of the sign-in callback, besides the authorization URL’s host.
> > > >
> > > > > [accordion] More detail
> > > > >
> > > > > If the app rejects the sign-in callback because of its referrer, the app log names the rejected host. Add that hostname here.
> > >
> > > > [tab] hosted
> > > >
> > > > Applies when `oauth.mode` is `hosted`. The in-app configuration window calls it **Anthropic-hosted client identity (requires Claude.ai sign-in)**.
> > > >
> > > > Always write `"mode": "hosted"`. Without it the object is read as Bring your own client, which needs `clientId` beside `authorizationServer`, so the app drops the entry.
> > > >
> > > > **oauth.clientId** `string`
> > > >
> > > > Filled in by Claude.ai: the URL of Anthropic’s hosted client-metadata document. Do not set it.
> > > >
> > > > **oauth.authorizationServer** `string[]` *required*
> > > >
> > > > The exact issuer string(s) that the server’s authorization server advertises, as a JSON array. Anthropic signs the identity only for these.
> > > >
> > > > **oauth.scope** `string`
> > > >
> > > > Space-separated scopes to request. Unset: the scopes the server advertises. Required with Tenant ID, Auto-connect, or no resource parameter.
> >
> > **headers** `object: name → value`
> >
> > Static routing and tenant headers, sent only to the server’s own origin. No credentials here: use the headers helper script for those.
> >
> > **headersHelper** `string`
> >
> > Consent required (A value that a bootstrap server delivers applies only after the user approves it, unless machine-scoped device management set that server's address. The trustBootstrapDelivery key overrides that default. A value set in an MDM profile, the local configuration file or the Enterprise Admin Console needs no approval.)
> >
> > Absolute path to an executable that prints a JSON object of HTTP headers on stdout. Merged over static headers; the helper wins on conflict.
> >
> > > [accordion] More detail
> > >
> > > The helper normally runs with `CLAUDE_CODE_MCP_SERVER_NAME` set to this entry's `name`, so one script can serve several servers. Put the variable in double quotes, compare it with the names you expect, and do not pass it to another command.
> >
> > **headersHelperArgs** `string[]`
> >
> > Consent required (A value that a bootstrap server delivers applies only after the user approves it, unless machine-scoped device management set that server's address. The trustBootstrapDelivery key overrides that default. A value set in an MDM profile, the local configuration file or the Enterprise Admin Console needs no approval.)
> >
> > Arguments passed to the headers helper script, one per entry, in order. Leave unset to run it with none.
> >
> > > [accordion] More detail
> > >
> > > * An argument cannot be empty or contain a double quote, a percent sign or a control character.
> > > * Do not put secrets in arguments. They are visible in the app log and to other processes on the device.
> > > * Have the script fail when a needed argument is missing. A version that does not know this setting passes none.
> >
> > **headersHelperTtlSec** `integer`
> >
> > How long the helper’s headers are reused before it runs again, in seconds. Defaults to 300.
> >
> > **headersHelperRefreshBufferSec** `integer`
> >
> > The helper re-runs mid-session this many seconds before the TTL expires. Defaults to 60. Keep it larger than the helper’s typical runtime.
> >
> > **platformOverrides** `object`
> >
> > On that operating system, each setting here replaces the entry’s own. A setting left out keeps the entry’s.
> >
> > > [accordion] More detail
> > >
> > > Lists and maps are replaced, not merged.
> > >
> > > * A local (`stdio`) entry can repeat `command`, `args`, `env`, `envHelper` and `envHelperArgs`.
> > > * A remote or web search entry can repeat `headersHelper` and `headersHelperArgs`. Set `headersHelper` here only if the entry sets it too.
> > > * A mistake under any operating system drops the server on all.
> > > * Older versions ignore this setting and use the entry's values. They and some later versions drop a local entry with no `command` of its own. Until all devices are updated, put the Windows values in the entry itself.
> >
> > > [accordion] Child attributes (3)
> > >
> > > **platformOverrides.win32** `object: name → value`
> > >
> > > On Windows, these replace the entry’s own settings. A setting left out keeps the entry’s value.
> > >
> > > **platformOverrides.darwin** `object: name → value`
> > >
> > > On macOS, these replace the entry’s own settings. A setting left out keeps the entry’s value.
> > >
> > > **platformOverrides.linux** `object: name → value`
> > >
> > > On Linux, these replace the entry’s own settings. A setting left out keeps the entry’s value.
> >
> > **toolTimeoutSec** `integer`
> >
> > Maximum time in seconds that Claude waits for one tool call to this server. Leave empty to use the MCP tool call timeout.
> >
> > > [accordion] More detail
> > >
> > > For Claude's calls to this server it takes the place of `mcpToolTimeoutSec`. Use a whole number from 5 to 3600: any other value is ignored.
> > >
> > > * Progress messages from the server do not extend the limit.
> > > * Time that a user spends on a sign-in or consent step during the call counts toward the limit. On a server that asks for sign-in, set a generous value.
> >
> > **icon** `string`
> >
> > Icon shown for this connector: a PNG or JPEG image as a base64 data: URI, at most 4,096 characters.
> >
> > > [accordion] More detail
> > >
> > > A PNG of 48 by 48 pixels or smaller works well. Keep icons small: Windows Group Policy holds the whole `managedMcpServers` list in one value of at most 65,535 characters.
> >
> > **defaultState** `enum`
> >
> > Whether this connector starts on or off for each person.
> >
> > One of: `on`, `off`
> >
> > > [accordion] More detail
> > >
> > > Unset means `on`.
> > >
> > > * This is a starting point, not a restriction: each user can turn the connector on. To withhold a connector, remove it or block its tools with `toolPolicy`.
> > > * Adding `off` to a connector already in use turns it off for all users who have not switched it on themselves, scheduled tasks included.
> > > * This setting does not apply to a plugin's server that matches this entry.
> >
> > **replacesBuiltinTools** `object`
> >
> > Makes Claude’s web fetch get every page through a tool of this server. Set it on one server only, or web fetch turns off.
> >
> > > [accordion] More detail
> > >
> > > * Also list `WebFetch` in `disabledBuiltinTools` for older versions, for Claude Code outside the app, and for groups without this server.
> > > * The server decides what it reaches: `allowedEgressHosts` and the sandbox do not limit it.
> > > * Write rules and hooks on `WebFetch`. Beside a `domain:` deny or ask rule, the tool must return `destination_url` in its structured content.
> > > * Web fetch stops for anyone given this server who has it turned off.
> >
> > > [accordion] Child attributes (1)
> > >
> > > **replacesBuiltinTools.WebFetch** `string`
> > >
> > > Name of the tool that returns a page as text. It gets the page’s URL in an argument named url. Unset keeps Claude Desktop’s own fetch.
>
> > [tab] stdio
> >
> > Applies when `transport` is `stdio`. The in-app configuration window calls it **Local command (stdio)**.
> >
> > **transport** `string` *required*
> >
> > How the app connects: HTTP, legacy SSE or a local command (stdio). policy-only connects to nothing: it sets a plugin server’s tool policy.
> >
> > Must be: `stdio`
> >
> > **command** `string`
> >
> > Consent required (A value that a bootstrap server delivers applies only after the user approves it, unless machine-scoped device management set that server's address. The trustBootstrapDelivery key overrides that default. A value set in an MDM profile, the local configuration file or the Enterprise Admin Console needs no approval.)
> >
> > Absolute path to the server executable on the user’s machine. Without it, the server runs only on operating systems with their own Command.
> >
> > > [accordion] More detail
> > >
> > > Required, unless `platformOverrides` gives a `command` for at least one operating system. The server then runs only where it has a `command`. Elsewhere its `toolPolicy` does not apply. It still counts as a managed server there, so Claude Code drops MCP servers that users add. No other entry can use its name.
> >
> > **args** `string[]`
> >
> > Consent required (A value that a bootstrap server delivers applies only after the user approves it, unless machine-scoped device management set that server's address. The trustBootstrapDelivery key overrides that default. A value set in an MDM profile, the local configuration file or the Enterprise Admin Console needs no approval.)
> >
> > Arguments passed to the command, one per entry.
> >
> > **env** `object: name → value`
> >
> > Consent required (A value that a bootstrap server delivers applies only after the user approves it, unless machine-scoped device management set that server's address. The trustBootstrapDelivery key overrides that default. A value set in an MDM profile, the local configuration file or the Enterprise Admin Console needs no approval.)
> >
> > Environment variables set for the command.
> >
> > **envHelper** `string`
> >
> > Consent required (A value that a bootstrap server delivers applies only after the user approves it, unless machine-scoped device management set that server's address. The trustBootstrapDelivery key overrides that default. A value set in an MDM profile, the local configuration file or the Enterprise Admin Console needs no approval.)
> >
> > Script that prints environment variables as a JSON object to stdout. Runs when the local server starts (cached for the TTL below).
> >
> > > [accordion] More detail
> > >
> > > * Its values take priority over `env`.
> > > * If the script fails, the server does not start. Make the script fail if a value is empty.
> > > * A script with nothing to set must print `{}`. Empty output is a failure.
> > > * The helper normally runs with `CLAUDE_CODE_MCP_SERVER_NAME` set to this entry's `name`, so one script can serve several servers. Put the variable in double quotes, compare it with the names you expect, and do not pass it to another command.
> >
> > **envHelperArgs** `string[]`
> >
> > Consent required (A value that a bootstrap server delivers applies only after the user approves it, unless machine-scoped device management set that server's address. The trustBootstrapDelivery key overrides that default. A value set in an MDM profile, the local configuration file or the Enterprise Admin Console needs no approval.)
> >
> > Arguments passed to the environment helper script, one per entry, in order. Leave unset to run it with none.
> >
> > > [accordion] More detail
> > >
> > > * An argument cannot be empty or contain a double quote, a percent sign or a control character.
> > > * Do not put secrets in arguments. They are visible in the app log and to other processes on the device.
> > > * Have the script fail when a needed argument is missing. A version that does not know this setting passes none.
> >
> > **envHelperTtlSec** `integer` (default: 300)
> >
> > Maximum age of a cached helper result, in seconds (default 300). Applies when the server starts or restarts.
> >
> > > [accordion] More detail
> > >
> > > Set this at or below your token lifetime. Otherwise a server that crashes because its token expired can restart with the same cached values until this time is up.
> >
> > **startupTimeoutSec** `integer` (default: 120)
> >
> > Maximum wait in seconds for the server to start and list its tools.
> >
> > **platformOverrides** `object`
> >
> > On that operating system, each setting here replaces the entry’s own. A setting left out keeps the entry’s.
> >
> > > [accordion] More detail
> > >
> > > Lists and maps are replaced, not merged.
> > >
> > > * A local (`stdio`) entry can repeat `command`, `args`, `env`, `envHelper` and `envHelperArgs`.
> > > * A remote or web search entry can repeat `headersHelper` and `headersHelperArgs`. Set `headersHelper` here only if the entry sets it too.
> > > * A mistake under any operating system drops the server on all.
> > > * Older versions ignore this setting and use the entry's values. They and some later versions drop a local entry with no `command` of its own. Until all devices are updated, put the Windows values in the entry itself.
> >
> > > [accordion] Child attributes (3)
> > >
> > > **platformOverrides.win32** `object: name → value`
> > >
> > > On Windows, these replace the entry’s own settings. A setting left out keeps the entry’s value.
> > >
> > > **platformOverrides.darwin** `object: name → value`
> > >
> > > On macOS, these replace the entry’s own settings. A setting left out keeps the entry’s value.
> > >
> > > **platformOverrides.linux** `object: name → value`
> > >
> > > On Linux, these replace the entry’s own settings. A setting left out keeps the entry’s value.
> >
> > **toolTimeoutSec** `integer`
> >
> > Maximum time in seconds that Claude waits for one tool call to this server. Leave empty to use the MCP tool call timeout.
> >
> > > [accordion] More detail
> > >
> > > For Claude's calls to this server it takes the place of `mcpToolTimeoutSec`. Use a whole number from 5 to 3600: any other value is ignored.
> > >
> > > * Progress messages from the server do not extend the limit.
> > > * Time that a user spends on a sign-in or consent step during the call counts toward the limit. On a server that asks for sign-in, set a generous value.
> >
> > **icon** `string`
> >
> > Icon shown for this connector: a PNG or JPEG image as a base64 data: URI, at most 4,096 characters.
> >
> > > [accordion] More detail
> > >
> > > A PNG of 48 by 48 pixels or smaller works well. Keep icons small: Windows Group Policy holds the whole `managedMcpServers` list in one value of at most 65,535 characters.
> >
> > **replacesBuiltinTools** `object`
> >
> > Makes Claude’s web fetch get every page through a tool of this server. Set it on one server only, or web fetch turns off.
> >
> > > [accordion] More detail
> > >
> > > * Also list `WebFetch` in `disabledBuiltinTools` for older versions, for Claude Code outside the app, and for groups without this server.
> > > * The server decides what it reaches: `allowedEgressHosts` and the sandbox do not limit it.
> > > * Write rules and hooks on `WebFetch`. Beside a `domain:` deny or ask rule, the tool must return `destination_url` in its structured content.
> > > * Web fetch stops for anyone given this server who has it turned off.
> >
> > > [accordion] Child attributes (1)
> > >
> > > **replacesBuiltinTools.WebFetch** `string`
> > >
> > > Name of the tool that returns a page as text. It gets the page’s URL in an argument named url. Unset keeps Claude Desktop’s own fetch.
>
> > [tab] policy-only
> >
> > Applies when `transport` is `policy-only`. The in-app configuration window calls it **Tool permissions only (plugin server)**.
> >
> > **transport** `string` *required*
> >
> > How the app connects: HTTP, legacy SSE or a local command (stdio). policy-only connects to nothing: it sets a plugin server’s tool policy.
> >
> > Must be: `policy-only`
> >
> > > [accordion] More detail
> > >
> > > For a `policy-only` entry:
> > >
> > > * Set `name` to the server's name exactly as the plugin declares it. A name that matches no plugin server does nothing.
> > > * On a plugin server that Claude Code runs, `allow` in `toolPolicy` removes the prompt only in the Claude tab, in Manual mode. Its other limits are those listed for `permission` in `orgPluginSettings`.
> > > * The entry takes priority over `orgPluginSettings` for that server. With no `toolPolicy`, the server is left unrestricted.
> > > * An older version drops the entry and applies `orgPluginSettings` instead. Until all devices are updated, keep the same permissions there, and do not deploy a list made only of `policy-only` entries.

***

#### `mcpPersistentAlwaysAllowEnabled`

booleanDefault: trueSince 1.24012.9

**Allow persistent tool approvals.** Offer the persistent “Always allow” approval options for MCP tools. Disable to keep tool approvals per-call or session-scoped only.

> [accordion] More detail
>
> When off, saved approvals in the Claude tab stop applying, and read-only tools of known connectors ask. Scheduled tasks reuse none, unless `mcpScheduledTaskApprovalLifetimeDays` is 1 or more. Live artifacts ask at each call, unless you provide the server and `allow` the tool. In the built-in browser, Claude opens a saved private-network site unasked, but asks to read or act there.
>
> In Code, hooks and user or project allow rules still apply.

***

#### `mcpWriteToolsAlwaysAllowEnabled`

booleanSince 19.9903.0

**Allow persistent approvals for write tools.** Let people choose “Always allow” for MCP tools that are not marked read-only.

> [accordion] More detail
>
> When off, approvals that people have saved for these tools stop applying. People can still allow a tool for one task, and scheduled tasks keep their approvals.
>
> While `mcpPersistentAlwaysAllowEnabled` is off, this setting does nothing.

***

#### `mcpScheduledTaskApprovalLifetimeDays`

integerRange: 0–3,650Since 2.7032.0

**Scheduled-task tool approval lifetime.** Days a scheduled task reuses a persistent MCP tool approval before asking again. 0 is off. Unset: no limit (folder deletes: 30 days).

> [accordion] More detail
>
> * If `mcpPersistentAlwaysAllowEnabled` is off, a limit of 1 or more brings the persistent option back for scheduled tasks only.
> * In Code, any allow rule in a user's or a project's Claude Code settings keeps allowing the tool, even at `0`, until it is removed. Earlier approvals were usually saved as such rules.
> * If the bootstrap server sets this key, scheduled tasks ask again after each app start until the app has fetched the configuration.

***

#### `mcpAppWidgetsEnabled`

booleanSince 4.4212.0

**Interactive content.** Lets Claude answer with images, or with a chart, quiz, itinerary, or other card.

> [accordion] More detail
>
> On the computer, connectors’ widgets (MCP Apps) show whether this is on or off. Claude finds images where web search uses Brave.
>
> If you record Claude’s responses with OpenTelemetry, the cards are missing from them.

***

#### `mcpFileUploadsEnabled`

booleanSince 19.28495.0

**Allow file uploads to managed MCP servers.** Lets Claude send a session’s files to managed MCP servers that accept uploads.

> [accordion] More detail
>
> This covers `http` entries of `managedMcpServers`. Files go only to the server's host, or one that `allowedEgressHosts` names with no wildcard. Recent versions ask before Claude's first file to each server. Then tool policy and permission mode decide. Local Code sessions ask about files outside their folders, except in Bypass permissions. To stop people saving Claude's files to Google Drive, block `*create_file`. Risk: Servers can keep files.

***

#### `mcpFileDownloadsEnabled`

booleanSince 19.28495.0

**Allow file downloads from managed MCP servers.** Saves the files that tools of managed MCP servers return, so that Claude and the user can open them.

> [accordion] More detail
>
> This covers the `http` entries of `managedMcpServers`. Files come only from the server's host, or one that sessions may reach (`allowedEgressHosts`). Risk: Claude reads files that the server chose, and a hostile server can hide instructions in them. Recent versions ask before the first file from each server. Then tool policy and permission mode decide. A file inside a tool's answer, as from Google Drive or Microsoft 365, is saved at any value.

***

#### `mcpFileMentionsEnabled`

booleanSince 20.12914.0

**Let members add files with @.** Members can type @ in a chat to find and reference a file.

> [accordion] More detail
>
> Off unless `true`. Typing @ lists files from the member's own Google Drive and Box where `managedMcpServers` has them at Google's or Box's address. Google Drive also counts behind your gateway or on a server of that name. What members type after @ goes there before they send. Nothing is listed while `mcpPersistentAlwaysAllowEnabled` is `false`, where `toolPolicy` blocks or asks for the search tool, or in Admin Console organizations under HIPAA.

***

#### `isLocalDevMcpEnabled`

booleanDefault: trueSince 1.2581.0

**Allow local MCP servers.** Lets users run local (stdio) MCP servers added in Developer settings. Off also stops most plugins’ local MCP servers.

> [accordion] More detail
>
> Third-party, `false` stops plugins' bundles and local servers and, in Code, users' and projects' local servers.
>
> Hooks, language servers, and org-plugins servers run. What stopped servers check may pass.
>
> MDM `false` limits local `managedMcpServers` to its own.
>
> Claude Code managed settings usually win without `parentSettingsBehavior: merge`.

***

#### `allowedPluginMcpServers`

object\[]Since 2.2553.0

**Allowed plugin MCP servers.** Remote MCP servers that user-installed and marketplace plugins can connect, as URL patterns. Empty list: none. Unset: no limit.

> [accordion] More detail
>
> * **Entries:** `{"serverUrl": "https://*.example.com/*"}` only.
> * **Once set:** no entry allows a plugin's local (`stdio`) server, and Claude Code connects no server a user or project configures. Actions a hook checks through any of these go ahead by default.
> * **`policy-only`:** a `managedMcpServers` entry with that `transport` does not allow its server. List its URL here too.
>
> Claude Code managed settings usually win without `parentSettingsBehavior: merge`.

> [accordion] Child attributes (1)
>
> **serverUrl** `string` *required*
>
> URL pattern a plugin’s remote server must match, with \* wildcards.

***

#### `deniedPluginMcpServers`

object\[]Since 2.16120.0

**Blocked plugin MCP servers.** URL patterns of remote MCP servers that plugins cannot connect, even if the Allowed plugin MCP servers list allows them.

> [accordion] More detail
>
> An entry matches an address, not a server. The same server under another host name or IP, or behind a plugin's local server, is not matched. To keep plugin servers out at any address, set `allowedPluginMcpServers`.
>
> * **Entries:** `{"serverUrl": "https://*.example.com/*"}`. This example does not match `http://`, `wss://` or `example.com` itself. A pattern with no scheme matches nothing.
> * **Not affected:** `managedMcpServers` and servers from the device's org-plugins directory.
> * **Other forms**, such as `serverName`, are reported and block all remote plugin servers.
>
> Claude Code managed settings usually win without `parentSettingsBehavior: merge`.

> [accordion] Child attributes (1)
>
> **serverUrl** `string` *required*
>
> URL pattern of the remote servers to block, with \* wildcards.

***

#### `mcpToolTimeoutSec`

integerRange: 60–3,600Since 1.37937.0

**MCP tool call timeout.** Per-call timeout for MCP tool calls, in seconds, time on forms included. Unset: 180 in the Claude tab, plus time on forms on the device.

> [accordion] More detail
>
> * **Unset:** 180 seconds in the Claude tab, none in Code. On the device, forms, approvals, and transfers for `managedMcpServers` do not count, up to an hour a call. Calls to user-added local servers also end after 30 minutes without progress.
> * **Set:** applies in Code too. Forms, file approvals, and transfers count, so 180 allows less.
> * **One server:** `toolTimeoutSec` on its entry.
> * **Claude tab's shell tool:** up to 600 seconds, or this value if lower.

***

### Authentication

#### `microsoftAuthBroker`

enumDefault: autoSince 1.19367.0

**Microsoft 365 native sign-in broker.** How Microsoft 365 signs in. “auto”: OS identity broker, else browser. “disabled”: browser only. “required”: fails without the broker.

One of: `auto` (default), `disabled`, `required`

> [accordion] More detail
>
> The OS identity broker is Web Account Manager on Windows and the Company Portal SSO extension on macOS. Linux has no broker, so `required` is not supported there.
>
> With `required` the refresh token stays held by the broker.
>
> Update all devices first: an older version treats `required` as `disabled`, so it signs in through the browser.

***

#### `microsoftAuthDefaultAccount`

enumDefault: disabledSince 2.26454.0

**Microsoft 365 sign-in with the Windows account.** “enabled”: on Windows, connecting Microsoft 365 uses the work account already signed in to Windows. “disabled”: account picker.

One of: `enabled`, `disabled` (default)

> [accordion] More detail
>
> It needs both of these:
>
> * `microsoftAuthBroker` is not `disabled`.
> * The `tenantId` of the `microsoft365` entry in `managedMcpServers` is a tenant GUID, not `common`, `organizations` or `consumers`.
>
> Users still get the account picker in some cases, such as a failed silent sign-in or a guest or personal account. They also get it once they have disconnected Microsoft 365 on the device.
>
> Turning this off signs nobody out.

***

### Workspace

#### `strictPluginOnlyCustomization`

enum\[]Since 19.56994.0

**Block MCP servers from users’ and repositories’ Claude Code files.** Set to “mcp” to stop the MCP servers that users and repositories add to Claude Code. Plugins’ servers still run.

Any of: `skills`, `agents`, `hooks`, `mcp`

> [accordion] More detail
>
> Only `["mcp"]` has an effect: Claude Code connects no server from a repository's `.mcp.json` or sub-agent files, or from a user's Claude Code files. Servers that users add in this app still connect.
>
> A server in `managedMcpServers` does the same until January 6, 2027, at the earliest. Before then, update all devices to a version with this key, then set it.
>
> Claude Code managed settings usually win without `parentSettingsBehavior: merge`.

***

### Extensions

#### `isDesktopExtensionEnabled`

booleanDefault: falseSince 1.2581.0

**Allow desktop extensions.** Let Claude Desktop load desktop extensions (.dxt and .mcpb files). Unset: off in a third-party deployment, on otherwise.

> [accordion] More detail
>
> In a third-party deployment, turning this on loads extensions that are already installed. Users cannot install new ones.
>
> `false` also stops plugins' `.mcpb` bundles, your organization's own too. In a third-party deployment, leaving it unset does not stop them. Hooks still run, but cannot check actions through a stopped server. By default those actions go ahead.

***

#### `isDesktopExtensionSignatureRequired`

booleanDefault: falseSince 1.2581.0

**Require signed extensions.** Reject desktop extensions that are not signed by a trusted publisher.

> [accordion] More detail
>
> `true` stops every plugin's `.mcpb` bundle, signed ones too. Hooks still run, but cannot check actions through a stopped server. By default those actions go ahead.

***

## Telemetry & updates

### `deploymentOrganizationUuid`

stringSince 1.2581.0

**Organization UUID.** A UUID you generate. Tags telemetry so Anthropic support can find your events, and users’ local data is stored under it. Not used for auth.

[Admin Console](#the-works-with-column): Set automatically.

> [accordion] More detail
>
> If unset, the app uses the organization of your Anthropic sign-in, where the connection has one. Otherwise, local data is stored under a placeholder UUID shared with other unconfigured deployments. Telemetry is then tagged with a value the app derives from your connection settings, or with that placeholder.
>
> **Changing this value leaves data behind.** Sessions, skills and plugins stored under the previous value do not move to the new one.

***

### `disableEssentialTelemetry`

booleanDefault: falseSince 1.2581.0

**Block essential telemetry.** Crash, error, and performance reports to Anthropic.

[Guide for this setting](/docs/third-party/claude-desktop/telemetry#essential-telemetry)

> [accordion] More detail
>
> Reports include **error messages and stack traces**, **the process that crashed**, **startup failure reasons**, **performance timings**, and **version/OS metadata**. This also stops the app's product-usage analytics and Claude Code's error reports. Reports carry a random install ID and organization ID (see `deploymentOrganizationUuid`).
>
> Reports can also include:
>
> * a few settings, such as the inference provider
> * a one-way digest of a session ID
>
> The app sends no memory dumps. With this on, it only logs crashes.

***

### `disableNonessentialTelemetry`

booleanDefault: falseSince 1.2581.0

**Block nonessential telemetry.** Product-usage analytics (no message content).

[Guide for this setting](/docs/third-party/claude-desktop/telemetry#non-essential-telemetry)

> [accordion] More detail
>
> The product-usage analytics come from the app and from Claude Code. Turning this on also stops Claude Code's error reports, its plugin auto-updates unless its settings allow them, and other nonessential requests to Anthropic.
>
> Applies only while the app runs in third-party mode. A user who chooses Claude.ai at sign-in can leave that mode. To prevent that, see `deploymentMode`.

***

### `disableNonessentialServices`

booleanDefault: falseSince 1.2581.0

**Block nonessential services.** Connector and site icons, hosted previews, MCP Apps widgets, Linux spellcheck, and GitLab and Gerrit status. Blocked widgets show an error.

> [accordion] More detail
>
> With this on:
>
> * Artifacts still render locally, without online videos.
> * Excel files in the Code tab preview only through Claude’s workspace (the local VM).
> * Spellcheck underlines are off on Linux.
> * The Code tab’s pull request bar stops updating or adding GitLab merge requests and Gerrit changes. GitHub pull requests still show. Claude Code may still check GitLab or Gerrit unless Block nonessential telemetry is on.
>
> Windows still downloads a dictionary for a language it cannot check natively.

***

### OTLP

#### `otlpEndpoint`

stringSince 1.2581.0

**OTLP endpoint.** Where OpenTelemetry logs and metrics are sent. Leave blank to disable.

> [accordion] More detail
>
> Code sessions on an SSH host or in WSL send to this collector too. Their telemetry includes `process.owner` (the OS login name on the computer that runs the app) and, unless `endUserAttribution` is off, `enduser.id`.
>
> An SSH host must be able to reach the address. If the address is a loopback address, sessions over SSH send nothing to it.

***

#### `otlpProtocol`

enumDefault: http/protobufSince 1.2581.0

**OTLP protocol.** Transport protocol for the OpenTelemetry exporters.

One of: `http/protobuf` (default), `http/json`, `grpc`

> [accordion] More detail
>
> With `grpc`, some exports still go over HTTP to the same endpoint, such as the app's own events.
>
> Choose `grpc` only if your collector also accepts OTLP/HTTP at that address. Otherwise keep `http/protobuf` and point `otlpEndpoint` at the collector's OTLP/HTTP receiver, usually port 4318.

***

#### `otlpHeaders`

object: name → valueSince 1.2581.0

**OTLP headers.** Static headers for routing and tenants only. No credentials here: use Collector authentication or the OTLP headers helper script.

***

#### `otlpAuthMode`

enumSince 1.30096.1

**Collector authentication.** inference-credential sends a user’s bearer-token inference credential to the collector. Use it only for a collector you operate.

One of: `none`, `inference-credential`

> [accordion] More detail
>
> The credential can also make model requests as the user. For a collector you do not operate, use `otlpHeadersHelper` with a credential that can only send telemetry.
>
> The collector must accept the credential as issued. Some credentials are never sent, such as an AWS profile, a Google credentials file or a Claude Console sign-in. Telemetry then exports without the header, so use `otlpHeadersHelper` instead.

***

#### `otlpHeadersHelper`

string

Consent required (A value that a bootstrap server delivers applies only after the user approves it, unless machine-scoped device management set that server's address. The trustBootstrapDelivery key overrides that default. A value set in an MDM profile, the local configuration file or the Enterprise Admin Console needs no approval.)

Since 1.30096.1

**OTLP headers helper script.** Full path to a helper script that prints collector headers as JSON. They take priority over OTLP headers and Collector authentication.

> [accordion] More detail
>
> The app runs it with no arguments. Sample output: `{"Authorization": "Bearer …"}`.
>
> Chats, tasks, and Code sessions run it again as tokens rotate. If it fails, they send no telemetry until it works.
>
> The app runs it once, at the start, for SSH and WSL sessions, and any that use `grpc` or a `.ps1` file. If that run fails, telemetry is sent without its headers. So are the app's own events. On Windows, use an `.exe`, `.cmd`, or `.bat` file.

***

#### `otlpResourceAttributes`

object: name → valueSince 1.5354.0

**Resource attributes.** Extra attributes to attach to every span, metric and log. An enduser.id set here takes priority over the signed-in user’s identity.

> [accordion] More detail
>
> `process.owner` (the OS login name) is always sent to your collector. Set it here to replace the value. A `service.name` set here applies to Code sessions only.

***

#### `usageTags`

object\[]

Beta (The feature that the key configures is in beta.)

Since 18.57950.0

**Tags.** Tags, such as client, that users add to projects and, if you allow it, chats and sessions. For your collector or model provider.

> [accordion] Child attributes (5)
>
> **name** `string` *required*
>
> Up to 64 letters, digits, dots, hyphens and underscores. The tag client is sent as claude.project.client, for chats and sessions too.
>
> **values** `string[]`
>
> Users pick one of these. If unset, they type any text.
>
> **required** `boolean`
>
> Users must fill in this tag to create a project.
>
> **chatsAndSessions** `enum` (default: off)
>
> Whether users can tag a chat or session outside a project.
>
> One of: `off` (default), `optional`, `required`
>
> **header** `string`
>
> If set, each model request that has the tag also carries its value in this header.
>
> > [accordion] More detail
> >
> > A request without the tag keeps the value that `inferenceCustomHeaders` gives the header. Code sessions that a launcher starts never send the tag in it.

***

#### `otlpDesktopLogLevel`

enumDefault: errorSince 1.9255.0

**Desktop telemetry export level.** Lowest level of the Claude Desktop application’s own events to export, separate from tasks and Code sessions. Unset: error.

One of: `off`, `error` (default), `warn`, `info`, `debug`

> [accordion] More detail
>
> Every level but `off` also sends `lam_vm_edr_extension_install_completed` each time the workspace VM reports that an endpoint security (EDR) package installed. Filter on the name to leave it out.
>
> At `off`, users also cannot rate Claude's responses.

***

#### `rateChatsEnabled`

booleanSince 20.10192.0

**Rate chats.** Let users rate Claude’s responses in the Claude tab and send that feedback to your collector.

> [accordion] More detail
>
> Each rating is sent as `custom3p_reply_rated` and names the user as other events do. What the user typed is sent whatever `otlpContentCapture` says.

***

#### `otlpContentCapture`

enum\[]Since 1.15962.0

**Content capture.** Content categories sent unredacted to your collector. `userPrompts` also sends Claude’s responses.

Any of: `userPrompts`, `assistantResponses`, `toolDetails`, `toolContent`, `rawApiBodies`

> [accordion] More detail
>
> * `userPrompts`: what users type, and Claude's responses
> * `assistantResponses`: Claude's responses
> * `toolDetails`: tool inputs, such as a web search query
> * `toolContent`: tool outputs, such as page text
> * `rawApiBodies`: request and response bodies
>
> To send prompts without responses, leave out `rawApiBodies`. Then set `OTEL_LOG_ASSISTANT_RESPONSES` to `0` in the `env` block of the highest-priority Claude Code managed settings, not a per-user Windows registry policy. Update all devices first: an older version still sends responses.
>
> Without `parentSettingsBehavior` set to `"merge"` in [those settings](https://claude.com/docs/third-party/claude-desktop/code#interaction-with-claude-code%E2%80%99s-own-managed-settings), Claude Code can drop Claude Desktop's restrictions.
>
> What users type in a rating is always sent.

***

#### `otlpTracesEnabled`

booleanSince 1.22209.0

**Export traces.** Also export OpenTelemetry traces to your collector.

> [accordion] More detail
>
> Has no effect without `otlpEndpoint`. With it set, this key alone decides whether tasks and Code sessions export traces. Unset or `false` keeps traces off even if a user's or a project's Claude Code settings, or managed settings, turn tracing on.

***

#### `otlpAttrMaxChars`

integerRange: 256–15,000,000Since 2.31226.0

**Telemetry attribute length limit.** Maximum length, in characters, of captured content such as a raw API body. Unset: 61,440 in tasks and Code sessions.

> [accordion] More detail
>
> In tasks and Code sessions it applies to model responses, tool content and raw API bodies, not to user prompts.
>
> A cut request body loses its newest messages. To capture whole bodies with `rawApiBodies`, set this just above your longest body, not at the maximum.
>
> Keep your collector's request size limit at a few times your longest body. A collector refuses an export over its limit, and every event in that export is lost.
>
> The Claude add-in for Microsoft 365 uses 4,000 when unset, and counts values above 32,000 as 32,000.

***

### Auto update

#### `disableAutoUpdates`

booleanDefault: falseSince 1.2581.0

**Block auto-updates.** Stop Claude Desktop from fetching updates entirely (no time limit). You’ll need to push new versions yourself.

> [accordion] More detail
>
> When you install a newer version while Claude is open, the app shows a restart notice in the sidebar. To have Claude restart by itself if nobody restarts it, use `installedUpdateEnforcementEnabled`.
>
> On Windows the notice covers installs from the MSIX package, not the Microsoft Store version or the .exe installer. The switch to the newer version may end the tasks of other users signed in on that device.
>
> In an MDM profile of only app-behavior keys, the app ignores user or server values that could undo this key. Set any you use in MDM. [See which](https://claude.com/docs/third-party/claude-desktop/mdm#update-keys-and-managed-precedence).

***

#### `installedUpdateEnforcementEnabled`

booleanSince 3.6556.1

**Restart to apply installed updates.** With auto-updates blocked, Claude restarts itself to apply a newer version installed while it was open, and may stay closed.

> [accordion] More detail
>
> `installedUpdateEnforcementHours` sets the wait.
>
> * **Unset:** off in third-party deployments. Elsewhere it follows Anthropic's rollout, and `false` keeps it off.
> * **macOS:** outside third-party deployments, if the keychain is locked and the device is locked or idle, Claude closes instead of restarting.
> * **Windows:** Claude may not reopen, and other signed-in users' tasks may end.
> * If it stays closed, scheduled tasks and background work stop until a user opens it.

***

#### `installedUpdateEnforcementHours`

integerRange: 1–72Since 3.6556.1

**Installed-update enforcement window.** Hours before Claude restarts for a newer version installed while it was open. Unset: 72 hours, then when idle. A number skips the idle wait.

> [accordion] More detail
>
> Applies only while `disableAutoUpdates` is on and the restart is on (see `installedUpdateEnforcementEnabled`).
>
> * Only time with the app open and the device awake counts.
> * Idle means 10 minutes without input. Where the system reports no idle time (some Wayland sessions), an unset key never restarts: set a number.
> * The restart waits while Claude is mid-task on the device.
> * On macOS with no number set, it also waits up to 72 hours while the keychain is locked.
>
> In an MDM profile of only app-behavior keys, the app ignores user or server values that could undo this key. Set any you use in MDM. [See which](https://claude.com/docs/third-party/claude-desktop/mdm#update-keys-and-managed-precedence).

***

#### `autoUpdaterEnforcementHours`

integerRange: 1–72Since 1.2581.0

**Auto-update enforcement window.** Hours before a downloaded update force-installs. Only applies when auto-updates are enabled. Blank = 72-hour default.

> [accordion] More detail
>
> * **Unset:** after 72 hours the app restarts once the device is idle for 10 minutes. On macOS it also waits up to 72 hours while the keychain is locked.
> * **Any number, even 72:** the app restarts when time is up, even if the user is active.
>
> Both wait while Claude is mid-task on the device or the update server doesn't answer. On macOS, outside third-party deployments, if the keychain is still locked and the device is locked or idle, Claude closes instead of restarting.
>
> An update usually installs sooner, after 10 minutes with no window in use or task running.
>
> In an MDM profile of only app-behavior keys, the app ignores user or server values that could undo this key. Set any you use in MDM. [See which](https://claude.com/docs/third-party/claude-desktop/mdm#update-keys-and-managed-precedence).

***

#### `autoUpdaterIdleRestartHours`

integerRange: 1–72Since 18.57950.0

**Auto-update hold while Claude is in front.** Hours after download that a Claude window in front can hold back an update on an idle device. Unset: until the update force-installs.

> [accordion] More detail
>
> * Idle means 10 minutes without input, even if someone reads or presents.
> * A notification comes a minute before the restart. Input, device tasks, and unsaved work postpone it.
> * 1 means once idle, and 8 means after about 7 hours.
> * A number above `autoUpdaterEnforcementHours` has no effect.
>
> In an MDM profile of only app-behavior keys, the app ignores user or server values that could undo this key. Set any you use in MDM. [See which](https://claude.com/docs/third-party/claude-desktop/mdm#update-keys-and-managed-precedence).

***

#### `updateViaUpdatesHost`

booleanDefault: falseSince 1.26832.0

**Check for updates on releases.claude.com.** Read the update feed from releases.claude.com so api.anthropic.com can stay blocked.

> [accordion] More detail
>
> The installer still downloads from `downloads.claude.ai`, so keep that host open.
>
> If an MDM profile sets `bootstrapUrl` to a `config.claude.com` URL and leaves `bootstrapEnabled` on, the app reads the feed from `releases.claude.com` whatever this key says. Turn this key on anyway: an older version reads the feed there only when the key is on.

***

#### `releaseChannel`

enumDefault: stableSince 3.1623.0

**Release channel.** On Stable, devices take each release as it rolls out. On Staggered, they update less often, usually a week or more behind. Unset: Stable.

One of: `stable` (default), `staggered`

> [accordion] More detail
>
> `staggered` usually updates on Thursdays and is typically 7 to 14 days behind `stable`.
>
> * Devices on `staggered` get features and fixes, security fixes included, later than devices on `stable`.
> * Write the value in lowercase. A value that cannot be read, such as `Stable`, is read as `staggered`.
> * Users who sign in to Claude.ai follow `stable`, unless their organization manages Claude Desktop from the Admin Console.
> * No effect on Linux or Microsoft Store installs.
>
> In an MDM profile of only app-behavior keys, the app ignores user or server values that could undo this key. Set any you use in MDM. [See which](https://claude.com/docs/third-party/claude-desktop/mdm#update-keys-and-managed-precedence).

***

### Configuration updates

#### `relaunchEnforcementHours`

integerDefault: 24Range: 0–336Since 1.40609.0

**Configuration relaunch window.** Hours users can keep working after a configuration change that needs a restart. 0: restart required at once. Unset: 24 hours.

> [accordion] More detail
>
> When the time is up, a restart dialog blocks the app. The app then restarts by itself after 2 minutes with no activity and no running task.
>
> When an MDM profile that sets more than app-behavior keys first reaches a running app, the restart dialog can show with no countdown.
>
> In an MDM profile of only app-behavior keys, the app ignores user or server values that could undo this key. Set any you use in MDM. [See which](https://claude.com/docs/third-party/claude-desktop/mdm#update-keys-and-managed-precedence).

***

#### `configRecheckIntervalMinutes`

integerDefault: 10Range: 2–30Since 1.46388.1

**Configuration re-check interval.** Minutes between the running app’s checks for a changed managed configuration. Blank = 10 minutes.

> [accordion] More detail
>
> A change that needs a restart starts the `relaunchEnforcementHours` countdown.
>
> In an MDM profile of only app-behavior keys, the app ignores user or server values that could undo this key. Set any you use in MDM. [See which](https://claude.com/docs/third-party/claude-desktop/mdm#update-keys-and-managed-precedence).

***

#### `disableLocalConfigCache`

booleanDefault: false

Admin Console only (Only the Enterprise Admin Console can set the key. Claude Desktop ignores it in an MDM profile, in the local configuration file and in a bootstrap server's response.)

Since 2.7032.0

**Keep only your organization ID and restrictions on disk.** Between launches, keep on disk only your organization ID and restrictions, not its name or anything you have allowed.

> [accordion] More detail
>
> While this is on, the app's crash reporting does not start on these devices. Error stack traces and performance timings still leave these devices unless `disableEssentialTelemetry` is on.
>
> An earlier copy is cut down at the next launch that reaches the Admin Console.
>
> Only the Admin Console can set this key. A value from an MDM profile or a bootstrap server is ignored.

***

## Limits

### Session retention

#### `chatSessionRetentionDays`

integerRange: 1–3,650Since 1.52386.0

**Chat retention period.** Delete chats, with their files, after this many days without activity. Unset: no deletion. Projects and memory stay.

> [accordion] More detail
>
> Applies only in third-party mode. Deletion can start soon after the app gets the period. Pinned sessions go too. Opening a session or a project counts as use, except in older versions of the app.
>
> It keeps, for example:
>
> * sessions running or on screen in the active window
> * chats and tasks of a project used in the period or with a scheduled task on
> * that task's runs too, but only while the project coordinator is on and can run
> * sessions under another computer login or organization ID
> * unlisted background tasks
> * a task's artifacts
>
> An unreadable value deletes nothing.
>
> To exempt people, set all three periods to 3650 days in their configuration.

***

#### `taskSessionRetentionDays`

integerRange: 1–3,650Since 1.52386.0

Before Claude Desktop 19.28495.0, this key's name is `coworkSessionRetentionDays`. Later versions read both names.

**Task retention period.** Delete tasks, with their uploads and outputs, after this many days without activity. Unset: no deletion. Projects and memory stay.

> [accordion] More detail
>
> Applies only in third-party mode. Deletion can start soon after the app gets the period. Pinned sessions go too. Opening a session or a project counts as use, except in older versions of the app.
>
> It keeps, for example:
>
> * sessions running or on screen in the active window
> * chats and tasks of a project used in the period or with a scheduled task on
> * that task's runs too, but only while the project coordinator is on and can run
> * sessions under another computer login or organization ID
> * unlisted background tasks
> * a task's artifacts
>
> An unreadable value deletes nothing.
>
> To exempt people, set all three periods to 3650 days in their configuration.

***

#### `codeSessionRetentionDays`

integerRange: 1–3,650Since 1.52386.0

**Code retention period.** Delete Code sessions and conversations after this many idle days. Unset: the app deletes none. Uncommitted work in a chosen folder is kept.

> [accordion] More detail
>
> Applies only in third-party mode. Deletion can start soon after the app gets the period. Pinned sessions go too. Opening a session counts as use.
>
> `cleanupPeriodDays` in Claude Code's managed settings, or under 2 in a user's own, can delete conversations sooner, even if this is unset. An unchanged worktree goes with its Git-ignored files.
>
> It keeps, for example:
>
> * sessions running or on screen
> * sessions under another computer login or organization ID
> * SSH and WSL sessions, unless a setting adds them
> * prompt history and shell snapshots
>
> An unreadable value deletes nothing.
>
> To exempt people, set all three periods to 3650 days in their configuration.

***

#### `codeSessionRetentionIncludeSshAndWsl`

booleanSince 18.19841.0

**Delete idle SSH and WSL Code sessions.** Permanently delete SSH and WSL Code sessions idle for the Code retention period plus 7 days. May end idle Claude Code on SSH hosts.

> [accordion] More detail
>
> Needs `codeSessionRetentionDays` set.
>
> * Expired sessions go at once. Host and WSL files stay, transcripts too. If the host has none, the conversation is gone.
> * On a connected host, the app first ends idle Claude Code, as far as it can tell, with work it cannot see.
> * Known work (background commands, queued messages) or being unable to end it delays this, usually to the period plus 37 days. Then it is stopped or lost. Claude Code may still run.

***

### Token limits

#### `inferenceMaxTokensPerWindow`

integerRange: 1 or moreSince 1.2581.0

**Max tokens per window.** Caps each user’s input and output tokens per window. Cached tokens do not count, so it does not cap your bill. Unset: no limit.

> [accordion] More detail
>
> Has no effect unless `inferenceTokenWindowHours` is also set. A user with two devices can have a separate count on each. With `otlpEndpoint` set and `otlpDesktopLogLevel` not `off`, a device on which the limit stops Claude sends `custom3p_token_limit_reached` to your collector, which can alert an admin.

***

#### `inferenceTokenWindowHours`

integerRange: 1–720Since 1.2581.0

**Token cap window.** Length of each token cap window, in hours. The count resets to zero when a window ends.

> [accordion] More detail
>
> Used with `inferenceMaxTokensPerWindow`. Each user's window starts the first time they use the app after their previous window ends. So 24 hours does not mean midnight to midnight.

***

#### `inferenceTokenWarningPercent`

integerRange: 1–100Since 4.29.0

**Token limit warning.** Warn users once they have used this percent of their token limit. Unset: 75. At 100, the only warning comes at the limit.

> [accordion] More detail
>
> Has no effect unless `inferenceMaxTokensPerWindow` and `inferenceTokenWindowHours` are both set.
>
> Usage is counted each time Claude finishes a reply. One long-running request can reach the limit before the warning appears.

***

## Appearance

### `endUserAttribution`

booleanSince 1.25927.0

**End-user attribution.** Show the signed-in user’s identity in the app, add it to Claude’s system prompt, and send it to your OpenTelemetry collector as enduser.id.

> [accordion] More detail
>
> The identity comes from the user's sign-in, or is the OS login name when sign-in gives none. A static `enduser.id` in `otlpResourceAttributes` takes priority in telemetry, and is sent even when this setting is off.
>
> The `process.owner` attribute (the OS login name) is always sent. To replace it, set a static `process.owner` in `otlpResourceAttributes`.

***

### `deploymentDisplayName`

stringSince 1.24012.0

**Deployment display name.** The name users see for your organization, for example in the sidebar and announcements. Unset: the inference provider’s name, or none.

[Admin Console](#the-works-with-column): Set automatically.

***

### `deploymentDisplaySubtitle`

stringSince 1.24012.0

**Deployment display subtitle.** Optional detail shown after the deployment display name in the account-menu header.

[Admin Console](#the-works-with-column): Not available.

***

### `deploymentLogo`

stringSince 5.11492.0

**Deployment logo.** A logo at the app’s bottom left, in place of the user’s initials, and in announcements. In Setup, choose an image. Unset: no logo.

[Admin Console](#the-works-with-column): Not available.

> [accordion] More detail
>
> * **Form:** `data:image/png;base64,` and then the file's base64 text. Line breaks are ignored. A web address is not read.
> * **Size:** up to 32,768 characters, a file of about 24 KB, and 1,024 pixels a side.
> * **Shape:** a picture that is not square is cropped.
> * **MDM:** alone in a profile, or with app-behavior keys only, it leaves settings from other sources in force. Such a profile has the costs listed under `organizationAnnouncement`: read them first.

***

### `disableConfigDeprecationWarnings`

booleanSince 1.40609.0

**Hide configuration deprecation warnings.** Hide the in-app warning that your configuration uses a deprecated field. A final reminder still shows in the 24 hours before the cut-off.

***

### `organizationAnnouncement`

objectSince 5.1231.0

**Organization announcement.** Shows everyone one message from your organization, which each person can close. Off unless set.

> [accordion] More detail
>
> It is signed “From” and your `deploymentDisplayName`, or “From your organization”.
>
> * **Shown again:** without an `id`, when `title` or `body` changes. With one, only when the `id` changes.
> * **Links:** write `[words](address)`, with an `http` or `https` address.
> * **Invalid or too long text:** nothing is shown, and the log says why.
> * **MDM:** alone in a profile, or with app-behavior keys only, it keeps other settings and wins over the console's message. Update all devices first. A first profile blocks WSL (see `disableWslSessions`). Over a Setup configuration it also takes Code's shell offline on macOS and Linux until Setup sets `allowedEgressHosts`.
> * **Admin Console:** a group's message keeps the organization's `id` and `placement` unless it sets its own.

> [accordion] Child attributes (4)
>
> **title** `string` *required*
>
> One line of plain text, up to 80 characters.
>
> **body** `string` *required*
>
> Markdown: paragraphs, bold, lists and links. Anything else shows as plain text or is left out. Up to 1,000 characters.
>
> **placement** `enum` (default: inline)
>
> A card on the start screens of Claude and Code, or a dialog over the whole window. Unset: the card.
>
> One of: `inline` (default), `modal`
>
> **id** `string`
>
> Optional. With an ID, people who closed the message see it again only when the ID changes.

***

### `banner`

objectSince 1.7196.0

**Organization banner.** A persistent banner across the top of the app window after sign-in.

> [accordion] Child attributes (5)
>
> **enabled** `boolean`
>
> Turns the banner on. When false or unset, the other banner fields are ignored.
>
> **text** `string`
>
> Single line, truncated on overflow. Maximum 200 characters.
>
> **backgroundColor** `string` (default: #F5F5F5)
>
> Six-digit hex (#RRGGBB). Applied exactly as configured; not theme-adapted.
>
> **textColor** `string` (default: #000000)
>
> Six-digit hex (#RRGGBB). Applied exactly as configured; not theme-adapted.
>
> **linkUrl** `string`
>
> Optional HTTPS URL. The banner text becomes a link when set.

***

### `sessionStatusLine`

object

Consent required (A value that a bootstrap server delivers applies only after the user approves it, unless machine-scoped device management set that server's address. The trustBootstrapDelivery key overrides that default. A value set in an MDM profile, the local configuration file or the Enterprise Admin Console needs no approval.)

Since 4.4212.0

**Status line.** Claude runs this program and shows the first line it prints above the message box. Off unless set.

[Guide for this setting](/docs/third-party/claude-desktop/status-line)

> [accordion] More detail
>
> * **Runs:** on the user's device, as the signed-in user. When: a session opens, a turn ends or its result arrives, the app regains focus or the model changes.
> * **Input:** one JSON line on standard input: `{"session_id": "…", "model": {"id": "…", "display_name": "…"}, "cost": {"total_cost_usd": 1.24}}`. `cost` holds only the session's estimated cost in USD, while `inferenceModelPricingEnabled` is on, and is for display only. Fields with no value are left out, so no `cost` means no estimate, not 0. Do not build a file path from these values.
> * **Output:** Claude shows the first non-empty line, up to 200 characters. ANSI codes 31 to 36 and 91 to 96 set the color.
> * **Limits:** 10 seconds and 64 KiB of output. Past either, Claude stops the program.

> [accordion] Child attributes (2)
>
> **command** `string` *required*
>
> Full local path to the program or executable script.
>
> > [accordion] More detail
> >
> > Users must not be able to change the file.
> >
> > * **macOS and Linux:** a program, or an executable script that starts with `#!`. The file and every parent folder must be owned by root and not writable by group or others. It cannot be under `/home`, `/net` or `/Volumes`.
> > * **Windows:** an `.exe`, `.ps1`, `.cmd` or `.bat` file. It must be under a Program Files folder on the Windows drive.
> >
> > Otherwise it does not run, and the log says why.
> >
> > Claude does not check the interpreter on a `#!` line, so keep that out of users' reach too. An interpreter can also load code from the user's folders. Start Python isolated (for example `#!/usr/bin/python3 -I`) or use a compiled program.
>
> **platformOverrides** `object`
>
> Set a different program for Windows, macOS or Linux. Devices on a system you leave out run the setting’s own program.
>
> > [accordion] More detail
> >
> > Under `win32`, `darwin` or `linux`, give that operating system's `command`. Set the setting's own `command` too, even if all three systems have one.
> >
> > * A path under `win32` starts with a drive letter. A path under `darwin` or `linux` has no drive letter and no backslash.
> > * A path in the wrong form, or an unknown name such as `windows`, turns the status line off on every operating system.
> > * An older version rejects the whole setting if this is present, and shows no status line. Add it only after all devices are updated.
> > * In the Admin Console, a group that sets only `command` keeps the organization's programs here, and devices on those systems run them, not the group's. To change one, also set that system's `command` in the group.
>
> > [accordion] Child attributes (3)
> >
> > **platformOverrides.win32** `object: name → value`
> >
> > On Windows, Claude runs this program in place of the program above.
> >
> > **platformOverrides.darwin** `object: name → value`
> >
> > On macOS, Claude runs this program in place of the program above.
> >
> > **platformOverrides.linux** `object: name → value`
> >
> > On Linux, Claude runs this program in place of the program above.

***

### Feature discovery

#### `disableFeatureDiscovery`

booleanDefault: falseSince 1.21459.0

**Hide feature announcements.** Hide unprompted feature announcements: the “What’s new” nudge after an update and new-feature tips. Users can still open release notes.

> [accordion] More detail
>
> In Claude Desktop, this also skips the first-start question about a new user's role, and the guided setup of plugins and connectors that follows it. Users can still start the guided setup with `/setup-claude`.

***

## Plugins

### `allowedPluginMarketplaces`

object\[]Since 1.17377.1

**Plugin marketplaces.** Git repositories or hosted marketplace.json files shown as plugin marketplaces on Claude Desktop’s Plugins page.

> [accordion] Child attributes
>
> **expectedName** `string`
>
> Rejects the marketplace if its manifest name differs.
>
> > [accordion] More detail
> >
> > Also use it to move a marketplace. A change to an entry's `url`, `repo` or `path` (not `ref`) counts as removing the marketplace, which uninstalls the plugins that users installed from it.
> >
> > To avoid that, set the new entry's `expectedName` to the old marketplace's manifest name, in the same change that removes the old entry. Match the letter case and leave it set. Plugins that the new marketplace holds under the same names then normally stay installed. [Move a marketplace to a new source](https://claude.com/docs/third-party/claude-desktop/extensions#move-a-marketplace-to-a-new-source) lists the exceptions.
>
> **installationPreference** `enum`
>
> Whether users install plugins themselves or get them automatically.
>
> One of: `available`, `auto_install`, `required`, `by_plugin`
>
> > [accordion] More detail
> >
> > * **Available** (default): users add plugins.
> > * **Added by default** (`auto_install`): installs them, later ones too. A removed one stays removed.
> > * **Required**: reinstalls at every sync.
> > * **Set for each plugin** (`by_plugin`): in `plugins`.
> >
> > On a public host, `auto_install` and `required` need a pin: a full commit SHA in `ref`, or `manifestSha256` for `url`. Private repositories with a credential need none, nor do four that Anthropic curates, with no `ref`.
>
> **plugins** `object: name → value`
>
> Sets Installation for single plugins. Use \* as the name for all the others.
>
> > [accordion] More detail
> >
> > Works only with `installationPreference` at `by_plugin`. Otherwise the entry is dropped.
> >
> > Use the names in `marketplace.json`, capitals included. Values: `available`, `auto_install`, `required`, and `not_available`, which hides a plugin and stops it for users who have it. Plugins that no name or `*` covers are available, unless your own server marks them.
> >
> > Update all devices first: an older version adds no plugins and keeps those it has.
>
> **credentialHelper** `string`
>
> Consent required (A value that a bootstrap server delivers applies only after the user approves it, unless machine-scoped device management set that server's address. The trustBootstrapDelivery key overrides that default. A value set in an MDM profile, the local configuration file or the Enterprise Admin Console needs no approval.)
>
> Executable that prints the access token to send.
>
> > [accordion] More detail
> >
> > The helper script prints a token. It is sent as the Git password for user `x-access-token`, which GitHub, GitLab and Azure DevOps accept. For `url` sources it is sent as `Authorization: Bearer`.
> >
> > [Marketplace credentials](https://claude.com/docs/third-party/claude-desktop/extensions#marketplace-credentials) lists other forms, for hosts that need a username or for custom HTTP headers.
>
> > [tab] github
> >
> > Applies when `source` is `github`. The in-app configuration window calls it **GitHub**.
> >
> > **source** `string` *required*
> >
> > Where the marketplace comes from: a GitHub repository (set repo), a Git remote (set url) or a hosted marketplace.json file (set url).
> >
> > Must be: `github`
> >
> > **repo** `string` *required*
> >
> > GitHub repository in owner/repo form. Case-insensitive.
> >
> > **ref** `string`
> >
> > Commit SHA, branch, or tag. Leave empty to follow the default branch. Some automatic installs need a full SHA.
> >
> > **path** `string`
> >
> > Folder within the repository that contains the marketplace, when it isn’t at the root.
> >
> > **credentialKind** `enum`
> >
> > Sent with a fetch: nothing (unset), the user’s Git credential, a helper script’s output, or the gateway or bootstrap credential (url only).
> >
> > One of: `anonymous`, `userGit`, `credentialHelper`
>
> > [tab] git
> >
> > Applies when `source` is `git`. The in-app configuration window calls it **Git URL**.
> >
> > **source** `string` *required*
> >
> > Where the marketplace comes from: a GitHub repository (set repo), a Git remote (set url) or a hosted marketplace.json file (set url).
> >
> > Must be: `git`
> >
> > **url** `string` *required*
> >
> > HTTPS Git remote of the marketplace repository (git), or direct HTTPS URL of a hosted marketplace.json file (url).
> >
> > > [accordion] More detail
> > >
> > > For a `url` source, `marketplace.json` lists each plugin as an `archive`: a zip `url` plus its `sha256`. [Host the marketplace over HTTPS](https://claude.com/docs/third-party/claude-desktop/extensions#host-the-marketplace-over-https-instead-of-git) has an example.
> > >
> > > * Archives must be on the same origin as the manifest. Open that host on your firewall. A credential is sent only to it.
> > > * With `credentialKind` set to `inferenceCredential`, the manifest must be on your gateway's or bootstrap server's origin.
> >
> > **ref** `string`
> >
> > Commit SHA, branch, or tag. Leave empty to follow the default branch. Some automatic installs need a full SHA.
> >
> > **path** `string`
> >
> > Folder within the repository that contains the marketplace, when it isn’t at the root.
> >
> > **credentialKind** `enum`
> >
> > Sent with a fetch: nothing (unset), the user’s Git credential, a helper script’s output, or the gateway or bootstrap credential (url only).
> >
> > One of: `anonymous`, `userGit`, `credentialHelper`
>
> > [tab] url
> >
> > Applies when `source` is `url`. The in-app configuration window calls it **Marketplace URL**.
> >
> > **source** `string` *required*
> >
> > Where the marketplace comes from: a GitHub repository (set repo), a Git remote (set url) or a hosted marketplace.json file (set url).
> >
> > Must be: `url`
> >
> > **url** `string` *required*
> >
> > HTTPS Git remote of the marketplace repository (git), or direct HTTPS URL of a hosted marketplace.json file (url).
> >
> > > [accordion] More detail
> > >
> > > For a `url` source, `marketplace.json` lists each plugin as an `archive`: a zip `url` plus its `sha256`. [Host the marketplace over HTTPS](https://claude.com/docs/third-party/claude-desktop/extensions#host-the-marketplace-over-https-instead-of-git) has an example.
> > >
> > > * Archives must be on the same origin as the manifest. Open that host on your firewall. A credential is sent only to it.
> > > * With `credentialKind` set to `inferenceCredential`, the manifest must be on your gateway's or bootstrap server's origin.
> >
> > **manifestSha256** `string`
> >
> > SHA-256 of the marketplace.json to accept (url sources). Any other file is refused. Public hosts need it to install automatically.
> >
> > **credentialKind** `enum`
> >
> > Sent with a fetch: nothing (unset), the user’s Git credential, a helper script’s output, or the gateway or bootstrap credential (url only).
> >
> > One of: `anonymous`, `userGit`, `credentialHelper`, `inferenceCredential`

***

### `orgPluginSettings`

object\[]Since 1.8089.0

**Organization plugin settings.** Locks tool permissions on the MCP servers that plugins provide.

> [accordion] More detail
>
> * If a `managedMcpServers` entry is for the same server (same URL, otherwise same name), the entry here is ignored. Put the locks in that entry's `toolPolicy`. On an operating system where that local (`stdio`) entry has no `command`, the entry here applies.
> * Update all devices first: an older version ignores this list and enforces no locks.
> * Claude Code managed settings usually win without `parentSettingsBehavior: merge`.

> [accordion] Child attributes (2)
>
> **serverName** `string` *required*
>
> Name of the plugin-delivered MCP server this policy applies to, as the plugin declares it, capitals included.
>
> **tools** `object[]`
>
> Per-tool approval locks for this server. A plugin’s own code can call a tool with no lock here without approval.
>
> > [accordion] Child attributes (2)
> >
> > **tools.toolName** `string` *required*
> >
> > MCP tool name as the server reports it.
> >
> > **tools.permission** `enum` *required*
> >
> > Locks approval for this tool. Both “ask” and “blocked” stop plugins’ own calls, except to SSH hosts. Hooks differ: some need “allow”.
> >
> > One of: `allow`, `ask`, `blocked`
> >
> > > [accordion] More detail
> > >
> > > `blocked` stops an `mcp_tool` hook's call to a server that the app serves itself, such as most servers in the org-plugins folder. In SSH sessions, `ask` or no entry can stop it. In local sessions, neither stops it on any plugin server. No value stops a hook's call to an SSH host's server or a plugin server that Claude Code runs. What a stopped hook guards can still run.
> > >
> > > On a plugin server that Claude Code runs, `allow` removes the prompt only in the Claude tab, in Manual mode. It covers that name in every plugin from `allowedPluginMarketplaces`, at any address that `allowedPluginMcpServers` admits. A wildcard `ask` or `blocked` outranks it. Users are still asked in Code, and where a device's own Claude Code settings replace the plugin server lists.

***

## Source

### Bootstrap

#### `bootstrapEnabled`

booleanDefault: true

MDM only (You can set the key only in an MDM profile or the local configuration file. Claude Desktop ignores it in a bootstrap server's response. Where a key's description says MDM profile only, you cannot set the key in the local configuration file either.)

Since 1.10628.0

**Use bootstrap config.** Fetch and apply settings from the bootstrap config URL at launch. Turn off to keep the URL saved but skip the fetch.

[Admin Console](#the-works-with-column): Not available.

***

#### `bootstrapUrl`

string

MDM only (You can set the key only in an MDM profile or the local configuration file. Claude Desktop ignores it in a bootstrap server's response. Where a key's description says MDM profile only, you cannot set the key in the local configuration file either.)

Since 1.10628.0

**Bootstrap config URL.** HTTPS endpoint that returns a per-user JSON config overlay. Values from the response override local settings and become read-only.

[Admin Console](#the-works-with-column): Not available.

***

#### `bootstrapOidc`

object

MDM only (You can set the key only in an MDM profile or the local configuration file. Claude Desktop ignores it in a bootstrap server's response. Where a key's description says MDM profile only, you cannot set the key in the local configuration file either.)

Since 1.10628.0

**Bootstrap OIDC parameters.** Your organization’s OpenID Connect identity provider. The user’s token from a browser sign-in is sent as Bearer to the bootstrap server.

[Guide for this setting](/docs/third-party/claude-desktop/bootstrap)

[Admin Console](#the-works-with-column): Not available.

> [accordion] More detail
>
> When unset, the bootstrap sign-in uses a device code on the bootstrap server's own origin.
>
> In an MDM profile, write this key as one JSON string. Separate values such as `bootstrapOidc.clientId` do not work: the app silently uses the device-code sign-in instead.

> [accordion] Child attributes (8)
>
> **clientId** `string` *required*
>
> OAuth client ID of the desktop app registration at your identity provider (public client, PKCE).
>
> **issuer** `string`
>
> HTTPS issuer with OIDC discovery. Set this, or set the authorization and token URLs instead.
>
> > [accordion] More detail
> >
> > Enter your identity provider's discovery URL without `/.well-known/openid-configuration`. End it with a slash if the `issuer` value in the discovery document ends with a slash.
>
> **authorizationUrl** `string`
>
> HTTPS authorization endpoint. Used with the token URL when no issuer is set.
>
> **tokenUrl** `string`
>
> HTTPS token endpoint. Used with the authorization URL when no issuer is set.
>
> **scopes** `string`
>
> Space-separated; the token’s audience must match what your bootstrap server validates.
>
> **redirectPort** `integer`
>
> Fixed loopback port for the sign-in redirect. Leave unset to use a free port each time.
>
> > [accordion] More detail
> >
> > Leave unset for Entra ID, which accepts any loopback port. Set it for an identity provider that requires an exact port match, such as Okta. Register `http://127.0.0.1:<port>/callback` there, or `http://localhost:<port>/callback` if `redirectHost` is `localhost`.
>
> **redirectHost** `enum`
>
> Use localhost only if your IdP’s registered redirect URI specifies it.
>
> One of: `127.0.0.1`, `localhost`
>
> **additionalRedirectReferrerHosts** `string`
>
> Space-separated hostnames also accepted as the referrer of the sign-in callback, besides the authorization URL’s host.
>
> > [accordion] More detail
> >
> > If the app rejects the sign-in callback because of its referrer, the app log names the rejected host. Add that hostname here.

***

#### `bootstrapHeaders`

object: name → value

MDM only (You can set the key only in an MDM profile or the local configuration file. Claude Desktop ignores it in a bootstrap server's response. Where a key's description says MDM profile only, you cannot set the key in the local configuration file either.)

Since 1.32885.1

**Bootstrap request headers.** HTTP headers sent on every bootstrap config fetch. Use this instead of embedding user:pass@ in the URL.

[Guide for this setting](/docs/third-party/claude-desktop/bootstrap)

[Admin Console](#the-works-with-column): Not available.

> [accordion] More detail
>
> If `bootstrapOidc` is unset, the app treats these headers as sufficient authentication and requires no per-user sign-in for the bootstrap fetch.
>
> These headers, and those of `bootstrapHeadersHelper`, also go to a plugin marketplace on this server's own origin, if its `allowedPluginMarketplaces` entry sets `credentialKind: "inferenceCredential"`.
>
> Header values are masked in diagnostics and telemetry.

***

#### `bootstrapHeadersHelper`

string

MDM only (You can set the key only in an MDM profile or the local configuration file. Claude Desktop ignores it in a bootstrap server's response. Where a key's description says MDM profile only, you cannot set the key in the local configuration file either.)

Since 1.32885.1

**Bootstrap headers helper script.** Absolute path to an executable that prints a JSON object of bootstrap request headers. Merged over the static headers; the helper wins.

[Guide for this setting](/docs/third-party/claude-desktop/bootstrap)

[Admin Console](#the-works-with-column): Not available.

> [accordion] More detail
>
> Example output: `{"Authorization": "Bearer …"}`. The app runs the helper script with no arguments and reuses its output for a few minutes.
>
> If `bootstrapOidc` is unset, the app treats these headers as sufficient authentication and requires no per-user sign-in for the bootstrap fetch. If a per-user sign-in also runs, its token takes priority for the `Authorization` header.

***

#### `trustBootstrapDelivery`

boolean

MDM only (You can set the key only in an MDM profile or the local configuration file. Claude Desktop ignores it in a bootstrap server's response. Where a key's description says MDM profile only, you cannot set the key in the local configuration file either.)

Since 1.26832.0

**Trust bootstrap-delivered settings.** Skip the consent prompt for what the bootstrap server delivers. Unset: skipped only if machine-wide device management set its URL.

[Guide for this setting](/docs/third-party/claude-desktop/bootstrap#keys-that-require-user-consent)

[Admin Console](#the-works-with-column): Not available.

> [accordion] More detail
>
> The prompt covers settings such as sign-in addresses, inference endpoints, helper scripts, and connectors.
>
> If a machine-wide device management profile sets `bootstrapUrl`, users are asked only if this key is `false`.

***

## Labels and badges

### Entry labels

The labels under a key start with its type and, where one is recorded, its default, and end with the Claude Desktop version that added the key. Between those, a label appears only where the key differs from most keys.

* **No MDM only or Admin Console only label**: You can set the key in an MDM profile or the local configuration file, or return it from a bootstrap server.
* **MDM only**: You can set the key only in an MDM profile or the local configuration file. Claude Desktop ignores it in a bootstrap server's response. Where a key's description says MDM profile only, you cannot set the key in the local configuration file either. [Read more](/docs/third-party/claude-desktop/bootstrap#response-schema).
* **Admin Console only**: Only the Enterprise Admin Console can set the key. Claude Desktop ignores it in an MDM profile, in the local configuration file and in a bootstrap server's response. [Read more](/docs/third-party/claude-desktop/admin-console).
* **Beta**: The feature that the key configures is in beta.
* **Deprecated**: On third-party deployments Claude Desktop no longer reads the key and ignores any value set for it. Remove it from your configuration.
* **Consent required**: A value that a bootstrap server delivers applies only after the user approves it, unless machine-scoped device management set that server's address. The trustBootstrapDelivery key overrides that default. A value set in an MDM profile, the local configuration file or the Enterprise Admin Console needs no approval. [Read more](/docs/third-party/claude-desktop/bootstrap#keys-that-require-user-consent).
* **Origin-pinned**: A URL that a bootstrap server delivers must share the origin of bootstrapUrl, or Claude Desktop drops it. The limit is lifted when bootstrapOidc is set, and it does not apply to a value set in an MDM profile, the local configuration file or the Enterprise Admin Console. [Read more](/docs/third-party/claude-desktop/bootstrap#origin-pinning).
* **required**: The object or list entry that holds this field is not valid without it. Depending on the key, Claude Desktop then drops that entry alone, treats the key as unset, or applies a restrictive value in its place.

### The Works with column

Unless a label in its entry says otherwise, a key can be set in an MDM profile or the local configuration file, or returned from a bootstrap server. A badge marks another kind of deployment that the key also works with.

* **Admin Console**: The key takes effect where your organization manages Claude Desktop from the Enterprise Admin Console. [Read more](/docs/third-party/claude-desktop/admin-console).

  * **No hover text**: The hosted configuration can hold the key. Set it on the console's pages or, where no page has a field for it, by importing a configuration file or through the Admin API.
  * **Set automatically** on hover and in the key's entry: Anthropic fills the key in from your organization's own settings, such as its name or its built-in browser settings, each time an app downloads the configuration. A value written for the key in the hosted configuration has no effect.
  * **No badge**, and **Not available** in the key's entry: The hosted configuration can't hold the key, so you can't set it from the console.

  The hosted configuration refuses some values of keys that it can hold, for example an API key or token in a request header, and the Claude API as the inference provider. On a device that also has an MDM profile, the app still reads a few keys from the profile, for example the network proxy keys, which the console can't set. The Enterprise Admin Console guide lists them.

## Guides

* [Configuration implementation](/docs/third-party/claude-desktop/configuration-format): how configuration differs between a device's own configuration and the Enterprise Admin Console, and how to write each value type.
* [Configuration changelog](/docs/third-party/claude-desktop/configuration-changelog): the desktop release each key first appeared in.
* [Recommended security profiles](/docs/third-party/claude-desktop/security-profiles): the Standard, Restricted, and Locked down example configurations.
* [Models and effort levels](/docs/third-party/claude-desktop/models): how the keys under **Models** work together.
* [Unified Claude](/docs/third-party/claude-desktop/unified-claude#how-unified-claude-interacts-with-other-settings): how `desktopHome` overrides `chatTabEnabled`, `chatAdvancedFileAnalysisEnabled`, and `coworkTabEnabled`.
* [Automatic deletion of idle sessions](/docs/third-party/claude-desktop/data-storage#automatic-deletion-of-idle-sessions): which key under **Session retention** covers a conversation started from the home screen.
* [Skill scanning](/docs/third-party/claude-desktop/extensions#skill-scanning): what `skillScanningEnabled` turns on, which model runs a scan, and what users and your collector see.
* [Status line](/docs/third-party/claude-desktop/status-line): where to install the program that `sessionStatusLine` runs, what the program receives, and what it can print.

### Earlier names of six keys

Before Claude Desktop 19.28495.0, use the earlier names of these six keys. Later versions read both names, and the earlier names have no end date. The diagnostic report shows the earlier names.

| Key | Earlier name |
| - | - |
| `allowedEgressHosts` | `coworkEgressAllowedHosts` |
| `taskSessionRetentionDays` | `coworkSessionRetentionDays` |
| `workspaceVmDiskSizeGB` | `coworkVmDiskSizeGB` |
| `workspaceVmIpv6Enabled` | `coworkVmIpv6Enabled` |
| `workspaceVmEdrPackagePath` | `coworkEDRIntegration` |
| `workspaceVmEdrVendorId` | `coworkEDRIntegrationVendor` |

* **Devices on an earlier version**: update every device before you change to a newer name. An earlier version leaves the setting unset, and [can turn off other settings too](/docs/third-party/claude-desktop/mdm#keys-that-an-earlier-version-does-not-recognize).
* **Both names in one source**: Claude Desktop uses the newer name's value, unless that value is blank. A macOS or Windows export from the [in-app configuration window](/docs/third-party/claude-desktop/in-app-configuration) can hold a setting under both names. If you edit the exported file, keep both values the same.
* **Claude apps gateway**: if a [Claude apps gateway](https://code.claude.com/docs/en/claude-apps-gateway) serves your Claude Desktop settings, use the earlier names there, because the gateway passes a newer name on without checking its value.

### Tool permissions for managed MCP servers

Each [`managedMcpServers`](#managedmcpservers) entry can carry a `toolPolicy` that sets the approval state per tool, by the tool's name as the server lists it. A `toolPolicy` takes these values:

* `"allow"`: in tasks, the tool runs without an approval prompt, except that some of a built-in server's [irreversible actions](/docs/third-party/claude-desktop/built-in-connectors#approvals-for-built-in-tools) need an `"allow"` under the tool's exact name.
  * In Claude Desktop 19.39161.1 or later, when a task runs in Auto mode, GitHub's irreversible actions don't need that entry: the safety classifier decides on them, and the user sees no prompt, as [Write tools in Auto mode](/docs/third-party/claude-desktop/built-in-connectors#write-tools-in-auto-mode) describes.
  * In local Code sessions and Code sessions on an SSH host, `"allow"` doesn't pre-approve the tool, so the user can see an approval prompt for it.
  * For a server that a plugin provides, see [Set tool permissions for a plugin server](/docs/third-party/claude-desktop/plugin-mcp-servers#set-tool-permissions-for-a-plugin-server).
* `"ask"`: every call that Claude makes needs approval; the prompt offers no approval that lasts for the session or longer. A plugin's [hook](/docs/third-party/claude-desktop/extensions#plugin-hooks) can answer the approval prompt in the user's place. To run only the hooks that your Claude Code managed settings provide, see [Turn off user hooks](/docs/third-party/claude-desktop/extensions#turn-off-user-hooks).
* `"blocked"`: the tool is removed from Claude's session; connector settings show it as blocked by your organization.

Managed policies take precedence over user grants, and enforcement happens in the desktop host process, not only in the prompt UI. See the [`managedMcpServers` reference](#managedmcpservers) for wildcard matching, precedence rules, and built-in connector defaults.

A deny-by-default posture, `"*": "blocked"` plus exact `"allow"` entries for approved tools, is supported, including in Code sessions. A deny-by-default posture doesn't work on a [marketplace plugin's own server](/docs/third-party/claude-desktop/plugin-mcp-servers#set-tool-permissions-for-a-plugin-server), where the wildcard `"blocked"` outranks an exact `"allow"`.

> [!WARNING]
>
> Approval prompts, and the safety classifier's review in **Auto mode**, cover calls that Claude makes. Claude Code gives neither to a call from a [mod](/docs/third-party/claude-desktop/code-mods#what-a-mod-can-do-without-approval), which is code that a plugin runs inside Claude Code. A mod's call to a tool with no policy entry, or to one set to `"allow"`, can run without the user's approval. To stop a mod's own calls to a tool, set it to `"ask"` or `"blocked"`.

#### Tool permissions in Auto mode

In [**Auto**](#automodeenabled) mode in the Claude tab, a safety classifier still reviews calls to a tool set to `"allow"`, and can block them. See [Run vetted connector tools without classifier review](/docs/third-party/claude-desktop/auto-mode#run-vetted-connector-tools-without-classifier-review). In a task or scheduled run that Claude Desktop has switched to **Manual**, for example because the task's model doesn't support Auto mode, `"allow"` still applies with no classifier review.

In [**Auto**](#automodeenabled) mode in the Claude tab on macOS and Linux, the safety classifier, not a prompt, decides whether three of Claude's own actions go ahead. They are saving a skill, opening a folder by its path, and creating, changing, or deleting a scheduled task. A scheduled run still asks before it creates, changes, or deletes a scheduled task. In Claude Desktop 20.12914.0 or later, the classifier, not a prompt, also decides whether Claude can start one of the user's scheduled tasks right away, and whether a scheduled run can pause its own task. Your `"ask"` and `"blocked"` policies still apply.

#### Resources that a server offers

In Claude Desktop 20.24353.0 or later, in tasks and chats, Claude can list and read the resources that a managed server offers beside its tools, such as documents. Claude asks the user before each list and each read. In `toolPolicy`, only the `"*"` entry covers resources, so blocking a tool by its name doesn't block them:

* **To keep Claude from the server's resources**: set `"*"` to `"blocked"` before devices update, and set each tool that Claude may use to `"ask"` or `"allow"` by its name
* **To have Claude also ask in [tasks that skip all approvals](#tasks-that-skip-all-approvals)**: set `"*"` to `"ask"`. Otherwise, Claude lists and reads resources in those tasks without asking. With `"*"` set to `"ask"`, Claude also asks before every call to a tool that has no entry of its own.

#### Tools with no policy entry

Claude's calls to a tool with no policy entry stay under the user's control, though built-in connectors apply default policies to some tools, and the [built-in web search](/docs/third-party/claude-desktop/web-tools#built-in-web-search) and [some read-only tools](#read-only-tools-that-run-without-a-prompt) run without a prompt in the Claude tab. For other tools, outside [**Auto mode**](#automodeenabled) and bypass permissions mode, the user is prompted for the call and can approve once, approve for the rest of the task (offered for tools that can modify data), or grant a standing approval unless [`mcpPersistentAlwaysAllowEnabled`](#mcppersistentalwaysallowenabled) is `false`.

In Claude Desktop 20.12914.0 or later, where Auto mode is available, users can also set a tool to **Always ask** on the server's page. Claude then asks before each call to the tool, also in Auto mode and in bypass permissions mode. A scheduled run that calls the tool waits for the user, unless the user has allowed the tool for that task.

To end standing approvals only for tools that their server doesn't mark as read-only, in the Claude tab, set [`mcpWriteToolsAlwaysAllowEnabled`](#mcpwritetoolsalwaysallowenabled) to `false`, which requires Claude Desktop 19.9903.0 or later. The user can still approve such a tool for the rest of the task. The key doesn't cover the runs of scheduled tasks, local Code sessions, or a tool that your `toolPolicy` sets to `"allow"`. For Code sessions on an SSH host, see [Saved approvals for MCP tools](/docs/third-party/claude-desktop/code-keys#saved-approvals-for-mcp-tools). In Claude Desktop 20.12914.0 or later, the key also covers the [built-in Microsoft 365 connector's write tools](/docs/third-party/claude-desktop/connectors-m365-local-permissions#approvals-that-last-for-write-tools) in local Code sessions. In **Auto mode**, the key adds no prompt, and the safety classifier still decides.

#### Read-only tools that run without a prompt

In Claude Desktop 20.3155.0 or later, Claude uses some read-only tools without asking the user in tasks, chats, and scheduled tasks in the Claude tab. This applies to a tool with no policy entry that its server marks as read-only, on these servers:

* **Microsoft 365**: the [local connector](/docs/third-party/claude-desktop/connectors-m365-local), and the [remote connector](/docs/third-party/claude-desktop/connectors-m365-remote) at `microsoft365.mcp.claude.com`
* **A Microsoft 365 server that you host**: in Claude Desktop 20.12914.0 or later, a remote server at any address, if its entry's `transport` is `http` and its `name` is `Microsoft 365`, `microsoft-365`, `microsoft_365`, or `m365`, in any letter case. This applies to up to 23 of the read-only tools in Anthropic's Microsoft 365 server, such as `outlook_email_search`, `sharepoint_search`, `chat_message_search`, and `read_resource`. If the server uses one account for everyone, Claude can read whatever that account can read
* **Google**: Google's own servers for Gmail, Calendar, Docs, Drive, Sheets, and Slides
* **Other services**: the servers that Asana, Atlassian, Box, Canva, Figma, HubSpot, Intercom, Linear, monday.com, Notion, and Slack run themselves. On Descript's and Granola's servers, this applies only to some of the read-only tools.

In Claude Desktop 20.12914.0 or later, Claude also saves drafts in the user's own Slack without asking, also in scheduled runs, if Slack's own server has no policy entry for `slack_send_message_draft`. Sending a message follows the same approval rules as any other tool. To have Claude ask before every draft, in every mode and in scheduled runs, set that tool to `"ask"`. Setting [`mcpWriteToolsAlwaysAllowEnabled`](#mcpwritetoolsalwaysallowenabled) to `false` isn't enough, because that key adds no prompt in Auto mode.

Except for a Microsoft 365 server that you host, Claude Desktop recognizes a remote server by the exact `url` in its `managedMcpServers` entry, such as `https://mcp.linear.app/mcp`. For any other server, such as one at another path on the same host or your own gateway in front of one of these services, the read-only tools follow the same approval rules as the server's other tools.

If an entry's `headers` hold a key that your users share, Claude can read whatever that key lets these tools read, without asking the user. To have Claude ask before it uses these tools, do one of the following before devices update:

* **For single tools or one server**: set the tool, or `"*"` for every tool of the server, to `"ask"` in the entry's `toolPolicy`. Claude then asks in Auto mode too, and users can't approve the tool for later runs of a scheduled task, so [each run that calls the tool waits for the user](/docs/third-party/claude-desktop/scheduled-tasks#approvals-that-last-across-runs).
* **For every server**: set [`mcpPersistentAlwaysAllowEnabled`](#mcppersistentalwaysallowenabled) to `false`. Claude then asks, except in Auto mode and bypass permissions mode. Claude also asks before built-in web searches, and stops using the standing approvals that users gave for other tools in the Claude tab. Scheduled tasks stop using them too, unless [`mcpScheduledTaskApprovalLifetimeDays`](#mcpscheduledtaskapprovallifetimedays) is `1` or more.

#### Tasks that skip all approvals

In Claude Desktop 20.3155.0 or later, you can let users run tasks in the **Skip all approvals** permission mode. In this mode, Claude uses connectors, edits files, runs shell commands, and opens web pages in a task without asking the user, and no safety classifier reviews what Claude does. This can put your organization's data at risk. Other pages call this mode bypass permissions mode.

The mode is off until you set [`skipApprovalsEnabled`](/docs/third-party/claude-desktop/configuration#skipapprovalsenabled) to `true`. Users can then choose the mode for tasks and scheduled tasks in the Claude tab. Chats and [project chats](/docs/third-party/claude-desktop/data-storage#project-chats) can't use the mode. Code sessions don't follow this key.

In this mode, tools that you set to `"blocked"` stay blocked, and Claude still asks the user before it does the following:

* **Use some tools**: a tool that you set to `"ask"` or the user set to **Always ask**, or a [built-in connector's write tool](/docs/third-party/claude-desktop/built-in-connectors#approvals-for-built-in-tools) with no policy entry
* **Change something outside the task**: add another folder to the task, delete files in a folder, save a skill, or create, change, run, or delete a scheduled task
* **Use some websites**: [certain sites in the built-in browser](/docs/third-party/claude-desktop/browser#site-approvals-and-protections-in-the-built-in-browser), and, in Claude in Chrome, sites that Anthropic rates as high-risk. Before Claude Desktop 20.24353.0, Claude can also [ask about other sites in Claude in Chrome](/docs/third-party/claude-desktop/browser#site-approvals-in-claude-in-chrome)

Each of the following turns the mode off, even where `skipApprovalsEnabled` is `true`:

* [`disableBypassPermissionsMode`](#disablebypasspermissionsmode) is `true`
* Claude Code [managed settings](/docs/third-party/claude-desktop/code#interaction-with-claude-code%E2%80%99s-own-managed-settings) on the device set `permissions.disableBypassPermissionsMode` to `"disable"`
* Your organization is [HIPAA-ready](https://support.claude.com/en/articles/13296973-hipaa-ready-enterprise-plans), if you use the [Enterprise Admin Console](/docs/third-party/claude-desktop/admin-console)

If you turned the mode on and want to end it in tasks that are already open, set `skipApprovalsEnabled` to `false` instead of removing the key.

#### Check a tool policy for mistakes

* **Tool names**: in Claude Desktop 18.19841.0 or later, while a server is connected, the [diagnostic report](/docs/third-party/claude-desktop/installation-troubleshooting#generate-a-diagnostic-report) lists each name in the server's `toolPolicy` that matches none of the server's tools. The report doesn't check an entry whose `transport` is `policy-only`.
* **Values**: the app reads a `toolPolicy` value other than `"allow"`, `"ask"`, or `"blocked"`, such as `"ask-session"`, as `"blocked"` for that tool and reports a configuration error, so write `"ask"` in place of `"ask-session"`.

### Tool approvals on scheduled tasks

On a scheduled task, the approval prompt for an MCP tool that has no [`toolPolicy`](#tool-permissions-for-managed-mcp-servers) entry can offer a standing approval: **Allow for all scheduled runs** in the Claude tab, **Always allow** in the Code tab. Later runs of the task then use the tool without asking. For a built-in connector's write tools, see [Approvals that last across runs](/docs/third-party/claude-desktop/scheduled-tasks#approvals-that-last-across-runs).

To make these approvals expire, set [`mcpScheduledTaskApprovalLifetimeDays`](#mcpscheduledtaskapprovallifetimedays) to a whole number of days from `1` to `3650`. With a value of `30`, the option reads **Allow for 30 days**, the approval lasts 30 days from the moment the user chooses it, and after that the task asks again. Set the value comfortably longer than the time between a task's runs. The key requires Claude Desktop 2.7032.0 or later. Add it after your devices run that release.

`mcpScheduledTaskApprovalLifetimeDays` takes these values:

* **Unset (default):** approvals never expire. The prompt offers the option, and stored approvals are used, only while [`mcpPersistentAlwaysAllowEnabled`](#mcppersistentalwaysallowenabled) is `true`.
* **`1` to `3650`:** each approval lasts that many days. The prompt offers the option even while `mcpPersistentAlwaysAllowEnabled` is `false`.
* **`0`:** the prompt doesn't offer the option, and stored approvals aren't used. A value that isn't a whole number from `0` to `3650` is treated as `0`. An empty value is treated as unset.

In Code sessions, an allow rule already in Claude Code's own settings files keeps allowing the tool even while `mcpPersistentAlwaysAllowEnabled` is `false`, until someone removes it. Only for the [built-in Microsoft 365 connector's write tools](/docs/third-party/claude-desktop/connectors-m365-local-permissions#approvals-that-last-for-write-tools) does Claude Desktop then ignore such a rule.

`mcpScheduledTaskApprovalLifetimeDays` also limits how long a scheduled task in the Claude tab keeps its [approval to delete files in a folder](/docs/third-party/claude-desktop/scheduled-tasks#approvals-that-last-across-runs). That approval lasts the number of days you set, or 30 days while the key is unset. At `0`, or while the key is unset and `mcpPersistentAlwaysAllowEnabled` is `false`, the prompt doesn't offer that approval and stored approvals aren't used.

The time limit doesn't cover:

* **Folder access, browser, and other built-in tool approvals:** these approvals never expire.
* **Account-wide grants in the Claude tab:** the account-wide **Always allow** and **Allow for all tasks** grants never expire. Of `mcpScheduledTaskApprovalLifetimeDays` and `mcpPersistentAlwaysAllowEnabled`, the second affects these grants. While `mcpScheduledTaskApprovalLifetimeDays` is set, scheduled runs don't use an **Allow for all tasks** approval for a [plugin's own server](/docs/third-party/claude-desktop/plugin-mcp-servers#approvals-that-users-keep-for-a-plugin-server) or for a write tool of the built-in Microsoft 365 connector.
* **Claude Code allow rules in Code sessions:** an allow rule in Claude Code's own settings files, such as one saved when a user chose **Always allow** before the key was set, keeps allowing the tool, even with a value of `0`, until someone removes it. For a scheduled task, look in the project's `.claude/settings.local.json` file. In a scheduled task's run in the Code tab, a saved rule doesn't allow the built-in Microsoft 365 connector's write tools.