# Configuration changelog
Source: https://claude.com/docs/third-party/claude-desktop/configuration-changelog

Managed configuration keys by the Claude Desktop release they first shipped in

Configuration keys by Claude Desktop release. Each section lists keys added in that release, with the MDM key name (for plist/registry deployment) and the equivalent JSON shape (for local-file or bootstrap remote configuration).

**v20.24353.0**

2027-01-05

| MDM key | Type | Description |
| - | - | - |
| [`inferenceTokenWindowPeriod`](/docs/third-party/claude-desktop/configuration#inferencetokenwindowperiod) | `enum` | Token cap resets |
| [`defaultModel`](/docs/third-party/claude-desktop/configuration#defaultmodel) | `string` | Default model |
| [`skillScanningAllowedFingerprints`](/docs/third-party/claude-desktop/configuration#skillscanningallowedfingerprints) | `string[]` | Allowed skills and plugins that failed the security scan |
| [`projectMessagingEnabled`](/docs/third-party/claude-desktop/configuration#projectmessagingenabled) | `boolean` | Allow projects to message each other |
| [`allowManagedHooksOnly`](/docs/third-party/claude-desktop/configuration#allowmanagedhooksonly) | `boolean` | Allow managed hooks only |
| [`usageLimitRequestUrl`](/docs/third-party/claude-desktop/configuration#usagelimitrequesturl) | `string` | Usage request link |
| [`organizationHelpContact`](/docs/third-party/claude-desktop/configuration#organizationhelpcontact) | `object` | Internal help contact |

**JSON (e.g. for non-MDM users or Bootstrap):**

```json theme={null}
{
  "tokenLimits": {
    "windowPeriod": "<hours|monthly>"
  },
  "models": {
    "defaultModel": "<string>"
  },
  "workspace": {
    "skillScanningAllowedFingerprints": ["<string>"],
    "projectMessagingEnabled": "<boolean>",
    "allowManagedHooksOnly": "<boolean>"
  },
  "appearance": {
    "usageLimitRequestUrl": "<string>",
    "helpContact": {
      "name": "<string>",
      "email": "<string>"
    }
  }
}
```

**Changed:**

* `managedMcpServers`: entries can set `displayName`, the name that users see. Remote entries can set `skillsEnabled`, off by default, which lets Claude use the skills that the server offers. `replacesBuiltinTools.WebSearch` names the tool of that server that runs Claude's web search.
* `allowedPluginMarketplaces`: Setup has a new Sync automatically switch for `github` and `git` sources. Turned off, it keeps users on the marketplace's current commit and stores the branch or tag for later updates in `syncRef`, which only Setup reads. Plugins from other repositories stay on a version only if they have a `sha`.
* `inferenceModelPricing`: entries can set `cacheWrite1hPerMtok`, the rate for 1-hour cache writes, and `longPrompt`, the rates for long prompts.
* `inferenceModelPricingMultiplier`: the highest value is now 10, no longer 1. Older versions ignore a value above 1 and can block WSL sessions.
* `usageTags` (beta): up to 64 tags, no longer 16. With more than 16, older versions offer no tags and can block WSL sessions.
* `isLocalDevMcpEnabled`: under `false`, local MCP servers of plugins that you require or install for all users now start in Code sessions, unless `allowedPluginMcpServers` is set. In organizations with the Enterprise Admin Console, `false` no longer stops Claude in Chrome.
* `disabledBuiltinTools`: `WebFetch(domain:…)` entries apply to web fetch in chats, tasks, and Code sessions.
* `autoModeEnabled`: unless it is `false`, new Code sessions on Claude Opus 4.6 and Sonnet 4.6 now start in Auto mode too.
* `bootstrapUrl`: on a device that also sets its own inference connection, sessions now wait for the server once it has named a different connection.
* `builtinBrowserSignInCodesEnabled`: in organizations with the Enterprise Admin Console, this now follows the One-time sign-in codes switch under **Organization settings > Desktop 3P > Capabilities**, which is off until an administrator turns it on.

**v20.12914.0**

2026-12-31

| MDM key | Type | Description |
| - | - | - |
| [`mcpFileMentionsEnabled`](/docs/third-party/claude-desktop/configuration#mcpfilementionsenabled) | `boolean` | Let members add files with @ |
| [`builtinBrowserDataImportEnabled`](/docs/third-party/claude-desktop/configuration#builtinbrowserdataimportenabled) | `boolean` | Import cookies from other browsers |

**JSON (e.g. for non-MDM users or Bootstrap):**

```json theme={null}
{
  "mcp": {
    "fileMentionsEnabled": "<boolean>"
  },
  "builtinBrowser": {
    "dataImportEnabled": "<boolean>"
  }
}
```

**Changed:**

* `sshConfigs`: an entry can set `startDirectory`, the folder on the SSH host where new Code sessions start. It begins with `/` or `~/`. Older versions ignore it.
* `builtinBrowserDefaultDomainPolicy`: under `block`, sites in `builtinBrowserAllowedDomains` now open for Claude even if `allowedEgressHosts` leaves them out. Where `allowedEgressHosts` lists hosts, their pages load pictures, files, and frames only from addresses that you allow, also when a user opens them. In the Enterprise Admin Console, the allowed and blocked sites come from the site permissions that Claude in Chrome uses too.
* `managedMcpServers`: more tools no longer ask, unless `toolPolicy` says `ask`. In Code's Auto and Bypass permissions: most write tools of built-in Microsoft 365. In chats and tasks: read tools of an `http` entry named Microsoft 365 or `m365` (also with `-`, `_`, or other capitals), and `slack_send_message_draft`.
* `inferenceModels`: a changed list now reaches a running app without a restart, unless a setting that needs one changes too. When you put another model first, it now replaces most users' earlier picks for new tasks and Code sessions, except in projects and Code folders with a pick of their own.
* `allowedWorkspaceFolders`: a folder that you add now works without an app restart, unless it's read-only or selected by default, or another changed setting needs a restart. Removing one still needs a restart.
* `relaunchEnforcementHours`: when the time is up, the restart now also waits up to 6 hours for uploads, imports, and commands in a Terminal tab, and up to 6 more while a Mac's keychain is locked, not counting sleep. With `0`, it doesn't wait for these.
* `skillScanningEnabled`: with `true`, Claude in the Claude tab now doesn't save a memory if the security check of its text couldn't be completed. A skill's previous version stays in use while the new one is scanned.
* `userPluginMarketplacesEnabled`: most plugins from marketplaces that users add in the Claude tab now also run in Code sessions on the computer, unless this is `false` or Claude Code's managed settings list allowed or blocked marketplaces.
* `disableAutoUpdates`: `true` also keeps off "Sync automatically" for plugin marketplaces that users add in the Claude tab. So does `disableNonessentialTelemetry`.
* `inferenceMaxTokensPerWindow`: when a user reaches the limit, the app now sends `custom3p_token_limit_reached` to your collector, if `otlpEndpoint` is set and `otlpDesktopLogLevel` isn't `off`.
* `sshHostAllowlist`: with Claude Models on Google Cloud, the app now gives these hosts a short-lived token from the user's Google sign-in for Code sessions. It's good only for Claude. If `inferenceVertexOAuthScopes` allows more, no token is sent.
* `artifactsDesignEnabled`, `artifactsSlidesEnabled`: `false` from a configuration server or the Enterprise Admin Console now reaches running apps without a restart.
* `claudeAiImport`: with `automatic3pImport` on, project instructions copied from the computer's earlier third-party sessions are now used at once, without the user's review.

**v20.10192.1**

2026-12-29

No configuration changes in this release.

**v20.10192.0**

2026-12-29

| MDM key | Type | Description |
| - | - | - |
| [`rateChatsEnabled`](/docs/third-party/claude-desktop/configuration#ratechatsenabled) | `boolean` | Rate chats |
| [`deniedModels`](/docs/third-party/claude-desktop/configuration#deniedmodels) | `string[]` | Disabled models |
| [`mcpAppWidgetsEnabled`](/docs/third-party/claude-desktop/configuration#mcpappwidgetsenabled) | `boolean` | Interactive content |
| [`incognitoChatsEnabled`](/docs/third-party/claude-desktop/configuration#incognitochatsenabled) | `boolean` | Allow incognito chats |
| [`locationMetadataEnabled`](/docs/third-party/claude-desktop/configuration#locationmetadataenabled) | `boolean` | Location metadata |
| [`managedProjects`](/docs/third-party/claude-desktop/configuration#managedprojects) | `object[]` | Managed projects |
| [`builtinBrowserSignInCodesEnabled`](/docs/third-party/claude-desktop/configuration#builtinbrowsersignincodesenabled) | `boolean` | One-time sign-in codes |

**JSON (e.g. for non-MDM users or Bootstrap):**

```json theme={null}
{
  "otlp": {
    "rateChatsEnabled": "<boolean>"
  },
  "models": {
    "deniedModels": ["<string>"]
  },
  "mcp": {
    "appWidgetsEnabled": "<boolean>"
  },
  "workspace": {
    "incognitoChatsEnabled": "<boolean>",
    "locationMetadataEnabled": "<boolean>",
    "managedProjects": [
      {
        "id": "<string>",
        "name": "<string>",
        "description": "<string>",
        "instructions": "<string>"
      }
    ]
  },
  "builtinBrowser": {
    "signInCodesEnabled": "<boolean>"
  }
}
```

**Changed:**

* `inferenceModels`: an entry can set `supportsFastMode` to offer fast mode in Code. If several entries name the same Claude model, set it on all of them.
* `managedMcpServers`: remote entries can set `oauth.autoConnect` (Windows) or `oauth.enterpriseManaged` (your identity provider), so that users don't have to press Connect. An entry that lacks what these need isn't loaded.
* `isDesktopExtensionEnabled`, `isDesktopExtensionSignatureRequired`: where tasks run on the user's computer, set the first to `false` (unset isn't enough) or the second to `true` to keep off MCP bundles that plugins pack, signed ones too. Elsewhere, `isLocalDevMcpEnabled` decides.
* `mcpFileUploadsEnabled`: `true` now also lets Claude attach files to Gmail messages and save files to Google Drive.
* `skillScanningEnabled`: now also scans plugins that people upload.
* `skipApprovalsEnabled`: in tasks, now also covers Claude in Chrome. Claude still asks about websites there unless `autoModeEnabled` is `true` and the model supports Auto mode.
* `disableFeatureDiscovery`: `true` now also skips the first-start question about a new user's role, and the guided setup that follows it.
* `otlpResourceAttributes`: values can now be numbers, `true`, or `false` without quotes.

**v20.3155.2**

2026-12-28

No configuration changes in this release.

**v20.3155.1**

2026-12-24

This section also covers 20.3155.0, published earlier the same day.

| MDM key | Type | Description |
| - | - | - |
| [`skipApprovalsEnabled`](/docs/third-party/claude-desktop/configuration#skipapprovalsenabled) | `boolean` | Allow “Skip all approvals” mode |
| [`artifactsDeviceAccessEnabled`](/docs/third-party/claude-desktop/configuration#artifactsdeviceaccessenabled) | `boolean` | Allow artifacts to use devices |
| [`artifactsEmbeddedVideosEnabled`](/docs/third-party/claude-desktop/configuration#artifactsembeddedvideosenabled) | `boolean` | Allow embedded videos in artifacts |

**JSON (e.g. for non-MDM users or Bootstrap):**

```json theme={null}
{
  "workspace": {
    "skipApprovalsEnabled": "<boolean>"
  },
  "artifacts": {
    "deviceAccessEnabled": "<boolean>",
    "embeddedVideosEnabled": "<boolean>"
  }
}
```

**Changed:**

* `allowedEgressHosts` (older name `coworkEgressAllowedHosts`): an entry can now be an object with `host` and at least one limit: `surfaces` (`claude`, `code`) or `tools` (`WebFetch`). `$packageManagers` stands for GitHub and common package sites. Use it as an object's `host`: as a plain entry, it also limits the built-in browser to the list's sites. With objects alone, the rest counts as unset. To keep the rest blocked, as an empty list does, also add `"none.invalid"`. Older versions skip both, so a list of these alone lets them reach no host. If the list comes from claude.ai’s admin settings, it counts as unset for them, and for Claude Code in a terminal. In a Claude apps gateway's `gateway.yaml`, don't use them under the older name, or the gateway won't start. A host that you add now works without an app restart.
* `allowedPluginMarketplaces`: `installationPreference` also takes `by_plugin`, and then `plugins` sets a level for each plugin, with `*` for all the others. Update all devices first: an older version adds no plugins from such an entry and keeps those that it has. Claude Code in a terminal doesn't read such an entry yet. Don't use `by_plugin` in a Claude apps gateway's `gateway.yaml` yet, or the gateway won't start.
* `builtinBrowserDefaultDomainPolicy`: under `block`, the policy now limits which sites Claude opens and which frames a page loads, not a page's images, styles and scripts.
* `mcpPersistentAlwaysAllowEnabled`: if it's `false`, Claude also asks before it uses read-only tools of known connectors. Otherwise, those now run without asking in chats and tasks, unless the server's `toolPolicy` sets them to `ask`.
* `skillScanningEnabled`: a skill that contains Office files, most kinds of programs, or most archives other than .zip can now be saved, with a caution.
* `otlpDesktopLogLevel`: every level but `off` now also lets people rate Claude's replies in the Claude tab. Each rating goes to your collector, with what the person typed, whatever `otlpContentCapture` says.

**v19.56994.1**

2026-12-22

This section also covers 19.56994.0, which some computers got first.

| MDM key | Type | Description |
| - | - | - |
| [`strictPluginOnlyCustomization`](/docs/third-party/claude-desktop/configuration#strictpluginonlycustomization) | `enum[]` | Block MCP servers from users’ and repositories’ Claude Code files |

**JSON (e.g. for non-MDM users or Bootstrap):**

```json theme={null}
{
  "workspace": {
    "strictPluginOnlyCustomization": ["mcp"]
  }
}
```

**Changed:**

* Four settings now show their newer names in the settings reference, the policy templates, and the Setup window's macOS and Windows exports: `allowedEgressHosts` for `coworkEgressAllowedHosts`, `taskSessionRetentionDays` for `coworkSessionRetentionDays`, `workspaceVmDiskSizeGB` for `coworkVmDiskSizeGB`, and `workspaceVmIpv6Enabled` for `coworkVmIpv6Enabled`. Both names work from 19.28495.0 on. Versions before that read only the old ones, and on Linux they can refuse a whole settings file that holds a new one.
* `autoModeEnabled`: if it's `true`, new scheduled tasks, and projects with a main chat, now start in Auto mode.
* `toolSearchEnabled`: if it's unset, tool search and Claude Code's other experimental betas are now on where the base URL of Amazon Bedrock or Vertex AI is Amazon's or Google's own host, such as a VPC endpoint.
* `mcpFileUploadsEnabled` and `mcpFileDownloadsEnabled`: Claude now asks once per server before the first file it sends, and before the first it saves. A scheduled task moves no files until a user approves.
* `mcpToolTimeoutSec`: if it's unset, calls in the Claude tab to servers that exchange files no longer count the user's approval and the file transfers toward the 180 seconds. The server still has 180 seconds to answer, and the whole call can take up to an hour.

**Removed:**

* **Breaking:** `chatAdvancedFileAnalysisEnabled`: use `desktopHome` instead. Versions from 4.16336.0 on have ignored the removed setting since December 17, 2026.

**v19.39161.8**

2026-12-28

No configuration changes in this release.

**v19.39161.7**

2026-12-21

No configuration changes in this release.

**v19.39161.4**

2026-12-18

No configuration changes in this release.

**v19.39161.1**

2026-12-17

This section also covers 19.39161.0, which some computers got first.

| MDM key | Type | Description |
| - | - | - |
| [`codeModeWithSandboxEnabled`](/docs/third-party/claude-desktop/configuration#codemodewithsandboxenabled) | `boolean` | Allow Code Mode where the sandbox is required |

**JSON (e.g. for non-MDM users or Bootstrap):**

```json theme={null}
{
  "codeSurface": {
    "codeModeWithSandboxEnabled": "<boolean>"
  }
}
```

**Changed:**

* `sshHostProgramsPreinstalled`, on third-party deployments: where an SSH host lacks the exact versions, Claude now uses older copies from the folder that you fill: Claude Code up to ten versions older, but not older than 2.1.347, and the SSH helper from the December 15, 2026 release or later.
* `autoModeEnabled`: even if it's `false`, your provider now checks the Claude tab's shell commands in Manual mode on Amazon Bedrock (except Sonnet 4.5, Opus 4.1, and older models), Vertex AI, Foundry, Claude Platform on AWS, and Claude Models on Google Cloud (Anthropic managed) too.
* `managedMcpServers`: in a task in Auto mode, the safety check, not an approval card, now decides on most write tools of built-in servers. Tools that `toolPolicy` sets to `ask` still ask.
* `blockReadsOutsideWorkingDirectories`: in Auto mode on Anthropic's API, Claude Code no longer asks about shell commands that may read outside the session's folders. Auto mode's safety check decides.
* `disableConfigDeprecationWarnings`: now also hides the new warnings about older servers and SSH methods. A final reminder still shows in the 24 hours before Claude may stop supporting them.

**v19.28495.1**

2026-12-15

This section also covers 19.28495.0, which some computers got first.

| MDM key | Type | Description |
| - | - | - |
| [`mcpFileUploadsEnabled`](/docs/third-party/claude-desktop/configuration#mcpfileuploadsenabled) | `boolean` | Allow file uploads to managed MCP servers |
| [`mcpFileDownloadsEnabled`](/docs/third-party/claude-desktop/configuration#mcpfiledownloadsenabled) | `boolean` | Allow file downloads from managed MCP servers |

**JSON (e.g. for non-MDM users or Bootstrap):**

```json theme={null}
{
  "mcp": {
    "fileUploadsEnabled": "<boolean>",
    "fileDownloadsEnabled": "<boolean>"
  }
}
```

**Changed:**

* `inferenceGatewayOidc` and `inferenceIdpOidc`: new option `browserFallback`, to continue the sign-in in the browser when the operating system's account broker is missing or fails.
* `inferenceCredentialKind`: `interactive` (Sign in with Google) now works with the provider `anthropicGoogleCloud`.
* `usageTags` (beta): new options `chatsAndSessions` (`off`, `optional`, or `required`; `off` if unset) and `header`.
* `toolSearchEnabled`: `false` now also leaves out the beta value `per-turn-control-2026-07-01`.
* `sshHostAllowlist`: removing a host also closes open connections to it and ends the work running there.
* `remoteFileDownloads`: `all` now also covers script files such as `.js`, `.ps1`, and `.bat`.
* `sshHostAllowlist`, `sshConfigs`, `sshClientPath`, `sshTransport`, `sshHostSandboxUnavailable`, `remoteFileDownloads`, and `sshHostProgramsPreinstalled`: no longer beta. Defaults are unchanged.
* `artifactsEnabled`, `artifactsDesignEnabled`, `artifactsSlidesEnabled`, `artifactsDesignSystemsEnabled`, and `artifactsDesignSystemPlugins`: no longer beta. Defaults are unchanged.

**v19.9903.1**

2026-12-10

No configuration changes in this release.

**v19.9903.0**

2026-12-10

| MDM key | Type | Description |
| - | - | - |
| [`inferenceAnthropicAwsRegion`](/docs/third-party/claude-desktop/configuration#inferenceanthropicawsregion) | `string` | Workspace region |
| [`inferenceAnthropicAwsWorkspaceId`](/docs/third-party/claude-desktop/configuration#inferenceanthropicawsworkspaceid) | `string` | Workspace ID |
| [`inferenceAnthropicAwsApiKey`](/docs/third-party/claude-desktop/configuration#inferenceanthropicawsapikey) | `string` | AWS API key |
| [`inferenceAnthropicGoogleCloudProjectId`](/docs/third-party/claude-desktop/configuration#inferenceanthropicgooglecloudprojectid) | `string` | Google Cloud project ID |
| [`inferenceAnthropicGoogleCloudWorkspaceId`](/docs/third-party/claude-desktop/configuration#inferenceanthropicgooglecloudworkspaceid) | `string` | Claude workspace ID |
| [`iosSimulatorEnabled`](/docs/third-party/claude-desktop/configuration#iossimulatorenabled) | `boolean` | Allow the iOS Simulator |
| [`mcpWriteToolsAlwaysAllowEnabled`](/docs/third-party/claude-desktop/configuration#mcpwritetoolsalwaysallowenabled) | `boolean` | Allow persistent approvals for write tools |
| [`coworkVmDiskSizeGB`](/docs/third-party/claude-desktop/configuration#coworkvmdisksizegb) | `integer` | Workspace VM disk size |
| [`artifactsDesignSystemsEnabled`](/docs/third-party/claude-desktop/configuration#artifactsdesignsystemsenabled) · Beta | `boolean` | Allow design systems |
| [`artifactsClaudeEnabled`](/docs/third-party/claude-desktop/configuration#artifactsclaudeenabled) | `boolean` | Allow Claude in artifacts |
| [`artifactsConnectorsEnabled`](/docs/third-party/claude-desktop/configuration#artifactsconnectorsenabled) | `boolean` | Allow artifact connectors |

**JSON (e.g. for non-MDM users or Bootstrap):**

```json theme={null}
{
  "inference": {
    "region": "<string>",
    "workspace": "<string>",
    "credential": {
      "apiKey": "<string>"
    },
    "projectId": "<string>"
  },
  "codeSurface": {
    "iosSimulatorEnabled": "<boolean>"
  },
  "mcp": {
    "writeToolsAlwaysAllowEnabled": "<boolean>"
  },
  "workspace": {
    "vmDiskSizeGB": "<integer>"
  },
  "artifacts": {
    "designSystems": {
      "enabled": "<boolean>"
    },
    "claudeEnabled": "<boolean>",
    "connectorsEnabled": "<boolean>"
  }
}
```

**Changed:**

* `inferenceProvider`: new values `anthropicAws` (Claude Platform on AWS) and `anthropicGoogleCloud` (Claude Models on Google Cloud, Anthropic managed).
* `disabledBuiltinTools`: an entry for `WebSearch` or `WebFetch` can now be an object with `tool` and `surfaces`, to cover only Code, or everything except Code. An entry `mcp__memory` turns off Claude's memory outside Code.
* `allowedPluginMarketplaces`: automatic entries on your own server, and for four of Anthropic's marketplaces, install without a commit SHA and follow the newest version. Set `installationPreference` to `available` to keep one from installing.
* `inferenceMaxTokensPerWindow`: it now counts all output of each model call while Claude is working, subagents' calls too.
* `builtinBrowserBlockedDomains`: it now also applies when `builtinBrowserDefaultDomainPolicy` is `block`.

**v18.57950.1**

2026-12-08

This section also covers 18.57950.0, which some computers got first. `projectCoordinatorEnabled` is new in 18.57950.1.

| MDM key | Type | Description |
| - | - | - |
| [`usageTags`](/docs/third-party/claude-desktop/configuration#usagetags) · Beta | `object[]` | Usage tags |
| [`autoUpdaterIdleRestartHours`](/docs/third-party/claude-desktop/configuration#autoupdateridlerestarthours) | `integer` | Auto-update hold while Claude is in front |
| [`liveArtifactsEnabled`](/docs/third-party/claude-desktop/configuration#liveartifactsenabled) | `boolean` | Allow Live Artifacts |
| [`projectCoordinatorEnabled`](/docs/third-party/claude-desktop/configuration#projectcoordinatorenabled) | `boolean` | Project coordinator |

**JSON (e.g. for non-MDM users or Bootstrap):**

```json theme={null}
{
  "otlp": {
    "usageTags": [
      {
        "name": "<string>",
        "values": ["<string>"],
        "required": "<boolean>"
      }
    ]
  },
  "autoUpdate": {
    "idleRestartHours": "<integer>"
  },
  "artifacts": {
    "liveEnabled": "<boolean>"
  },
  "workspace": {
    "projectCoordinatorEnabled": "<boolean>"
  }
}
```

**Changed:**

* `toolSearchEnabled`: if the key is unset, tool search is now on for most gateways. Set it to `false` to keep it off.
* `claudeAiImport.bannerBehavior`: if it is unset and import is on, Claude now shows the import prompt when it finds earlier sessions on the device. Set it to `off` to keep the prompt off.
* `toolPolicy` in `managedMcpServers`: in Chat and Cowork, `allow` for a tool's exact name takes priority over a wildcard `ask`, such as `"*"`. For the built-in Microsoft 365 connector, an `allow` that names a tool for sending mail, changing events or posting in Teams counts if it comes from device management or the Admin Console.
* `allowedPluginMarketplaces`: a marketplace in a private repository that has a credential and installs automatically no longer needs a commit SHA, and follows the newest version.

**v18.35363.2**

2026-12-04

This section also covers 18.35363.0, which many computers got first.

**Changed:**

* `managedMcpServers`: an entry's `headers` and `headersHelper` output go only to the scheme, host and port of its `url`. If a sign-in address elsewhere needs those headers, serve that address at the same scheme, host and port, or exempt it at your gateway, before computers update.
* `skillScanningEnabled`: skill scanning accepts just under 1 MB of text, in one file or several, when `inferenceModels` has Claude Opus 5.5 or Claude Sonnet 5.5, unless its entry sets `supports1m` to `false`. A model under another name needs `behavesAs`.
* `builtinBrowserEnabled`: in a Cowork task that a person attends, Claude no longer asks at each step on a private site that the person added to Allowed sites. To keep the prompts, set `mcpPersistentAlwaysAllowEnabled` to `false`, which also ends saved approvals in Chat and Cowork.

**v18.19841.1**

2026-12-01

| MDM key | Type | Description |
| - | - | - |
| [`sshHostProgramsPreinstalled`](/docs/third-party/claude-desktop/configuration#sshhostprogramspreinstalled) · Beta | `boolean` | Use preinstalled programs on SSH hosts |
| [`codeSessionRetentionIncludeSshAndWsl`](/docs/third-party/claude-desktop/configuration#codesessionretentionincludesshandwsl) | `boolean` | Delete idle SSH and WSL Code sessions |

**JSON (e.g. for non-MDM users or Bootstrap):**

```json theme={null}
{
  "codeSurface": {
    "sshHostProgramsPreinstalled": "<boolean>"
  },
  "sessionRetention": {
    "codeIncludeSshAndWsl": "<boolean>"
  }
}
```

This section also covers 18.19841.0, which some computers got first.

`sshHostProgramsPreinstalled` is new in the configuration reference, and some earlier versions already read it. It is read from device management only. A value in a local configuration file, or served by a bootstrap server or the Admin Console, is ignored. Fill each host for each release before devices update to it, or they cannot connect to it. In Windows machine policy, this key hides all per-user policy.

`codeSessionRetentionIncludeSshAndWsl` is off unless it is `true`, and it acts only where `codeSessionRetentionDays` is set. Set both keys in the same configuration. Sessions that are already past the period plus 7 days can be deleted soon after a device gets the key, and a delete cannot be undone. Files on the SSH host and inside WSL stay.

Update all devices before you put `codeSessionRetentionIncludeSshAndWsl` in a device profile. Older versions on Linux can refuse a profile with a key that they do not know, and older versions on Windows refuse a profile with only such keys. The settings made in Setup then stop applying as well.

**Changed:**

* **Breaking:** `disableEssentialTelemetry`: crash and error reports now go to `claude.ai`, not to Sentry. Blocking the Sentry hosts no longer stops them. Earlier versions still use the Sentry hosts.
* App-behavior keys, such as `disableAutoUpdates`, `egressProxyUrl` and `disableWslSessions`: an MDM profile that sets only such keys now overrides user and server values only for the keys that it names and the keys that could undo them. Other user and server values apply from the first launch of this version. A key that the profile names with an empty or unreadable value also overrides user and server values for that key. To enforce another app-behavior key, set it in the profile.
* `allowedPluginMarketplaces`: for git repositories, the app now puts a copy of each symbolic link's target in the link's place, and fetches each such marketplace again after the update, even at a pinned commit. A plugin whose folder or manifest is a submodule, or a link that the app cannot copy, is left out. Replace those with real files, then update the pin.
* `allowedWorkspaceFolders`: on a computer, or a Linux or macOS SSH host, that has Claude Code managed settings, the app refuses changes by Claude's file tools in Code to a folder whose `mode` is `ro`. To let Claude edit such a folder, set its `mode` to `rw`.
* `allowedWorkspaceFolders`: where the list holds the home folder or a folder above it, Cowork and Chat do not load `~/.claude/CLAUDE.md` or `~/.claude/rules`. On an SSH host, if a listed folder is a symbolic link and stops working, check where the link leads and list the project folders there.
* `managedMcpServers`: a local or remote entry can set `replacesBuiltinTools`, so that web fetch gets every page through a tool of that server. Set it on one server only, or web fetch turns off. The server decides what it reaches. This setting is new in the configuration reference. It works in versions from 6.28899.6, and in 6.28899.2 it only turns web fetch off.
* `scheduledTasksEnabled`: when it is `false`, Scheduled in Cowork and Routines in Code stay available while a person has tasks saved on the computer. Each page lists those tasks with only a Delete button, and they still do not run.
* `skillScanningEnabled` is no longer marked Beta. The default is unchanged.

**v7.37095.0**

2026-11-24

| MDM key | Type | Description |
| - | - | - |
| [`artifactsEnabled`](/docs/third-party/claude-desktop/configuration#artifactsenabled) · Beta | `boolean` | Allow Artifacts |
| [`artifactsDesignSystemPlugins`](/docs/third-party/claude-desktop/configuration#artifactsdesignsystemplugins) · Beta | `string[]` | Design systems |
| [`artifactsDesignEnabled`](/docs/third-party/claude-desktop/configuration#artifactsdesignenabled) · Beta | `boolean` | Allow Design |
| [`artifactsSlidesEnabled`](/docs/third-party/claude-desktop/configuration#artifactsslidesenabled) · Beta | `boolean` | Allow Slides |

**JSON (e.g. for non-MDM users or Bootstrap):**

```json theme={null}
{
  "artifacts": {
    "enabled": "<boolean>",
    "designSystemPlugins": ["<string>"],
    "design": {
      "enabled": "<boolean>"
    },
    "slides": {
      "enabled": "<boolean>"
    }
  }
}
```

These four keys are new to the configuration reference. Versions from 4.16336.0 already read `artifactsEnabled`, `artifactsDesignEnabled` and `artifactsSlidesEnabled`, and versions from 5.11492.0 already read `artifactsDesignSystemPlugins`.

**Changed:**

* `disableAutoUpdates`, `disableNonessentialTelemetry` and `userPluginMarketplacesEnabled`: local Code sessions now update plugins automatically from marketplaces that have auto-update on in Claude Code. Each of these keys also stops those updates, unless Claude Code's own settings allow them: either of the first two when it is `true`, the third when it is `false`.

**v6.28899.6**

2026-11-20

No configuration changes in this release.

**v6.28899.2**

2026-11-19

| MDM key | Type | Description |
| - | - | - |
| [`sshHostSandboxUnavailable`](/docs/third-party/claude-desktop/configuration#sshhostsandboxunavailable) · Beta | `enum` | When the sandbox cannot start on an SSH host |
| [`autoModeRules`](/docs/third-party/claude-desktop/configuration#automoderules) | `object` | Auto mode rules |

**JSON (e.g. for non-MDM users or Bootstrap):**

```json theme={null}
{
  "codeSurface": {
    "sshHostSandboxUnavailable": "<warn|refuse>"
  },
  "workspace": {
    "autoModeRules": {
      "allow": ["<string>"],
      "soft_deny": ["<string>"],
      "hard_deny": ["<string>"],
      "environment": ["<string>"],
      "classifyAllShell": "<boolean>"
    }
  }
}
```

Update all devices before you put `autoModeRules` or `sshHostSandboxUnavailable` in a device profile. Older versions on Linux can refuse a profile with any key they do not know, and older versions on Windows refuse a profile with only such keys. The settings made in Setup then stop applying as well.

In this version too, a profile with either key replaces the settings made in Setup. So put everything the device needs in it, such as its connection to your provider. As with any device profile, a computer's first one also blocks WSL sessions until `disableWslSessions` is set to `false` machine-wide (see that key's help). Where settings were made in Setup, it also cuts off network access for Code's shell commands on macOS and Linux until `coworkEgressAllowedHosts` is set in the profile.

Where a configuration server or the Admin Console sends your settings, set these keys there. In a device profile they are dropped once the served settings apply. Older versions skip a key they do not know in served settings or a local configuration file, and apply the rest. On a Claude apps gateway, set them under these names in a policy's `desktop:` block. Gateways before version 2.1.295 won't start with either key there. Later ones start, warn that they can't check the key, and send it on as written.

**Changed:**

* **Breaking:** `inferenceGatewayAutoModeServerChecks`: now on when unset. On Gateway connections, your gateway's provider runs Auto mode's safety check, and requests carry session details. If no result comes back, Code waits five minutes for someone to pick Continue, then ends the turn. A gateway that refuses these requests with a 401 or 404 fails the turn. After users relaunch, `false` keeps the built-in check until Claude Code drops it. Don't add the key to `gateway.yaml`: a Claude apps gateway won't start. See [what your gateway must pass through](/docs/third-party/claude-desktop/gateway#gateway-requirements-for-auto-mode-checks).
* **Breaking:** `userPluginMarketplacesEnabled`: when off, it now usually also stops plugins kept in skills folders, with their hooks and servers, and `/plugin-authoring`. Plain skills still load.
* `chatSessionRetentionDays`, `coworkSessionRetentionDays`: turning a connector or tool on or off, renaming, pinning and moving to a project no longer count as activity. Soon after updating, the app can permanently delete sessions kept that way. To keep them, before updating, set all three periods to 3650 days in the configuration that sets them.
* `allowedWorkspaceFolders`: in local Code sessions Claude can now read plans in Claude Code's `plans` folder, and write them there in Plan mode, even though that folder is outside the listed folders.
* `blockReadsOutsideWorkingDirectories`: in Code sessions with it on, in Auto and Bypass permissions modes, more shell commands ask first, and a command that changes folder and then deletes everything there, such as `cd build && rm -rf *`, is refused with no prompt.
* `inferenceStreamIdleTimeoutSec`: now also lengthens the wait for a gateway that sends no keep-alive pings. On the Code tab, values above 900 add nothing.
* `mcpPersistentAlwaysAllowEnabled`: when `false`, Claude now also asks again before it reads or acts on a private-network site saved for the built-in browser. It can still open that site without asking. `false` also turns off "Allow for all tasks" on tools of a plugin's remote MCP server that Claude Code runs.
* `managedMcpServers`: a person's MCP server from `claude_desktop_config.json` or an extension now stays off if its name matches a server listed here or in an organization plugin. A similar name counts, such as `Acme-Tools` and `acme_tools`, or `acme` and `acme (prod)`.
* `egressProxyPacUrl`: in local Code sessions, tools can now skip the proxy for GitHub hosts that the script answers `DIRECT` for. The key's help names them. If the script answers `DIRECT` for all of them, every `github.com` subdomain skips the proxy too. Not on the Claude API or in sessions that a Claude apps gateway manages.
* `otlpResourceAttributes`: a `service.name` set here now names Code sessions in place of `claude-code-desktop`. Dashboards that filter on the old name stop matching. Cowork and Chat keep `cowork`.
* `managedMcpServers[].toolPolicy` in a `policy-only` entry, and `orgPluginSettings[].tools[].permission`: `allow` now removes the prompt for a plugin's MCP server that Claude Code runs, only in Chat and in Cowork's Manually approve mode, scheduled tasks included. The plugin must come from `allowedPluginMarketplaces`. Use the server's exact name: `allow` then covers that name in every such plugin, and a `"*"` tool entry also covers write tools. A wildcard `ask` or `blocked` outranks it. An `allow` already set takes effect when you update.
* `managedMcpServers[].toolPolicy` and `orgPluginSettings[].tools[].permission`: an `allow` on a plugin's MCP server that Claude Code runs can still leave the prompt. If you set `allowedPluginMcpServers` or `deniedPluginMcpServers`, or set `isLocalDevMcpEnabled` to `false`, a computer's own Claude Code managed settings need `"parentSettingsBehavior": "merge"` and no MCP server settings, or the prompt stays. It also stays in tasks that were running when those two lists changed. It stays too while a served change to those two lists, or a served policy that doesn't allow the tool, waits for a relaunch.
* `mcpScheduledTaskApprovalLifetimeDays`: when set, to any value including 0, a person's "Allow for all tasks" on a tool of a plugin's remote MCP server that Claude Code runs doesn't cover scheduled Cowork tasks. When unset, it does, unless `mcpPersistentAlwaysAllowEnabled` is `false`. A choice made while the key was set still doesn't cover them after you unset it.

**v6.6395.1**

2026-11-18

No configuration changes in this release.

**v6.6395.0**

2026-11-17

**Changed:**

* `builtinToolPolicy` and `disabledBuiltinTools`: the tool name `SetGoal` takes the place of `ProposeGoal`. Entries that say `ProposeGoal` are still accepted.
* `remoteFileDownloads` (beta): when unset, it now allows all but blocked file types from SSH hosts and WSL in Code. Device policy for this app, a configuration server, Admin Console or managed Claude Code settings keep it `limited`. A script-installed file doesn't, so set `limited` in it.
* `skipWebFetchPreflight`: where `disabledBuiltinTools` lists `WebFetch`, Code sessions skip the WebFetch domain check, whatever this key says. Setup's Firewall allowlist then no longer lists `api.anthropic.com` as needed for that check.
* `mcpToolTimeoutSec`: a shell command in Chat and Cowork can now run for up to 600 seconds, or this value if it is set and lower. With the key unset it used to stop after about 3 minutes.
* `allowedWorkspaceFolders`: in local Code sessions the Read tool can now open a long tool result that its own session saved, outside the listed folders.
* `allowedWorkspaceFolders`: over SSH to Linux and Mac hosts, file work in the folders a session started with now goes on while the app is away, and a tighter list reaches a running session only when the app is back.
* `coworkEgressAllowedHosts`: while `builtinBrowserEnabled` is off, a list other than `*`, even an empty one, now limits Code-tab preview pages to listed hosts and loopback addresses. An unset list does not.

**v5.11492.5**

2026-11-13

No configuration changes in this release.

**v5.11492.2**

2026-11-13

No configuration changes in this release.

**v5.11492.0**

2026-11-12

| MDM key | Type | Description |
| - | - | - |
| [`remoteFileDownloads`](/docs/third-party/claude-desktop/configuration#remotefiledownloads) · Beta | `enum` | SSH and WSL file downloads |
| [`autoModeClassifierModel`](/docs/third-party/claude-desktop/configuration#automodeclassifiermodel) | `string` | Auto mode classifier model |
| [`builtinBrowserClientCertificateHosts`](/docs/third-party/claude-desktop/configuration#builtinbrowserclientcertificatehosts) | `string[]` | Sites allowed a client certificate in the built-in browser and preview panes |
| [`enforceConsoleSignInOrgList`](/docs/third-party/claude-desktop/configuration#enforceconsolesigninorglist) | `boolean` | Enforce Required organization for Claude Console sign-in |
| [`deploymentLogo`](/docs/third-party/claude-desktop/configuration#deploymentlogo) | `string` | Deployment logo |

**JSON (e.g. for non-MDM users or Bootstrap):**

```json theme={null}
{
  "codeSurface": {
    "remoteFileDownloads": "<all|limited|none>"
  },
  "workspace": {
    "autoModeClassifierModel": "<string>"
  },
  "builtinBrowser": {
    "clientCertificateHosts": ["<string>"]
  },
  "authentication": {
    "enforceConsoleSignInOrgList": "<boolean>"
  },
  "appearance": {
    "deploymentLogo": "<string>"
  }
}
```

`builtinBrowserClientCertificateHosts` is read at launch, from machine-wide device management only. A value in a local configuration file or in per-user Windows policy, or served by a bootstrap server or the Admin Console, is ignored.

`enforceConsoleSignInOrgList` is read from a device profile only. A value in a local configuration file, or served by a bootstrap server or the Admin Console, is ignored.

Versions 5.1231.0 and later already read `remoteFileDownloads`. It is new in the configuration reference.

Update all devices before you put any of these keys in a device profile. Older versions on Linux can refuse a profile with any key they do not know, and older versions on Windows refuse a profile with only such keys. The settings made in Setup then stop applying as well. The exception is `builtinBrowserClientCertificateHosts`: to keep sites working through the update, add it first on macOS, and in a Windows policy that sets other keys.

A profile with `autoModeClassifierModel` or `enforceConsoleSignInOrgList` replaces the settings made in Setup, in this version too. A profile with only the other three keys leaves them in place.

As with any device profile, a computer's first one also blocks WSL sessions until `disableWslSessions` is set to `false` machine-wide (see that key's help). Where settings were made in Setup, it also cuts off network access for Code's shell commands on macOS and Linux until `coworkEgressAllowedHosts` is set. If the profile leaves those settings in place, set that key in Setup. In the profile, it would replace them.

**Changed:**

* **Breaking:** the built-in browser and preview panes now send a client certificate only to sites listed in `builtinBrowserClientCertificateHosts`. Other sites that require one stop loading there. Behind a proxy that requires one, list the proxy as `host:port`, or use `*` if it asks during each site's own connection. A device with no device management can't list any site.
* `managedMcpServers`: `sensitivityLabels` on a Microsoft 365 entry is now documented. It blocks Outlook email and Word, Excel, PowerPoint, PDF and MP4 files in OneDrive and SharePoint with the Purview labels you list. Update first: versions before 5.1231.0 block only files, or nothing.
* `managedMcpServers`: the published bootstrap schemas now require `command` or `platformOverrides` on a local (`stdio`) entry. They do not look inside `platformOverrides`, so the app can still drop an entry that passes.
* `claudeAiImport`: with `automatic3pImport`, most Cowork and Chat sessions copied by this version or later continue with no prompt to confirm. A scheduled task on Auto or Skip all approvals arrives on Auto. For a Cowork task, that needs `autoModeEnabled` set to `true`. For a Code task, it needs the key not set to `false`.
* `autoUpdaterEnforcementHours` and `installedUpdateEnforcementHours`: with no number set, the restart on macOS now also waits while the keychain is locked, for up to 72 hours. With a number set, a locked keychain doesn't delay it.
* `coworkTabEnabled`, `chatTabEnabled` and `chatAdvancedFileAnalysisEnabled`: this release and later show users no in-app warning. Versions 4.16336.0 to 5.1231.2 can still show it from November 17, 2026 while one is still set. Logs and the diagnostic report still list them.

**v5.1231.2**

2026-11-10

No configuration changes in this release.

**v5.1231.0**

2026-11-10

| MDM key | Type | Description |
| - | - | - |
| [`organizationAnnouncement`](/docs/third-party/claude-desktop/configuration#organizationannouncement) | `object` | Organization announcement |

**JSON (e.g. for non-MDM users or Bootstrap):**

```json theme={null}
{
  "appearance": {
    "announcement": {
      "title": "<string>",
      "body": "<string>",
      "placement": "<inline|modal>",
      "id": "<string>"
    }
  }
}
```

Update all devices before you put `organizationAnnouncement` in a device profile. Older versions on Linux refuse a profile with any key they do not know, and older versions on Windows refuse a profile with only such keys. The settings made in Setup then stop applying as well.

As with any device profile, a computer's first one also blocks WSL sessions. Where settings were made in Setup, it also cuts off network access for Code's shell commands on macOS and Linux until `coworkEgressAllowedHosts` is set in Setup.

**Changed:**

* `desktopHome`: at launches after 12:00 PM PT on November 10, 2026, an unset key reads as `off` where `coworkTabEnabled` is `false`, `chatTabEnabled` is not `true` and Code is on, so people there keep only Code. From 12:00 PM PT on December 17, 2026, it reads as `standard` there too. Versions 4.4212.0 to 4.23118.1 read it as `standard` there at launches after 12:00 PM PT on November 10. A key set to `off` stays `off`. Where a configuration server sends the settings, set it there too.
* `managedMcpServers`: a local entry can leave out its own `command` when `platformOverrides` gives one for at least one operating system. It then runs only on those systems. The entry is dropped on every device if `win32`, `darwin` or `linux` has other values, such as `args`, but no `command`. It is also dropped if `platformOverrides` holds any other name, such as `windows`, unless all three have a `command`. Keep each server in one entry. Two entries with the same name make the whole list unreadable, so no managed server starts and plugins' MCP tools are blocked. Older versions drop an entry with no `command` of its own. If every entry in the list is dropped, the app blocks plugins' MCP tools. Update all devices first, or give the entry its own `command`, with which the server runs on every system.
* `claudeAiImport`: with `automatic3pImport`, the copy now keeps Cowork projects' descriptions and folders, and Cowork sessions' folders. The folders are connected again without asking the person, so Cowork can read and change their files as before the move.
* `mcpScheduledTaskApprovalLifetimeDays`: also sets how many days a scheduled Cowork task's approval to delete files in one of its folders lasts, and `0` turns that approval off. Where it is unset, that approval lasts 30 days, and a task's other approvals still have no limit.
* `sessionStatusLine`: the program also receives `cost.total_cost_usd` while `inferenceModelPricingEnabled` is on.

**v4.23118.1**

2026-11-09

No configuration changes in this release.

**v4.23118.0**

2026-11-05

| MDM key | Type | Description |
| - | - | - |
| [`disableDesktopLocalSessions`](/docs/third-party/claude-desktop/configuration#disabledesktoplocalsessions) | `boolean` | Disable local Code sessions |
| [`sshConfigs`](/docs/third-party/claude-desktop/configuration#sshconfigs) · Beta | `object[]` | SSH connections |
| [`disableWslSessions`](/docs/third-party/claude-desktop/configuration#disablewslsessions) | `boolean` | Block WSL sessions |
| [`claudeCodeProcessWrapperEnabled`](/docs/third-party/claude-desktop/configuration#claudecodeprocesswrapperenabled) | `boolean` | Use Claude Code’s corporate launcher |

**JSON (e.g. for non-MDM users or Bootstrap):**

```json theme={null}
{
  "codeSurface": {
    "disableDesktopLocalSessions": "<boolean>",
    "sshConfigs": [
      {
        "id": "<string>",
        "name": "<string>",
        "sshHost": "<string>",
        "sshPort": "<integer>",
        "sshIdentityFile": "<string>"
      }
    ]
  },
  "workspace": {
    "disableWslSessions": "<boolean>",
    "claudeCodeProcessWrapperEnabled": "<boolean>"
  }
}
```

`disableWslSessions` is read from an MDM profile only. A value in a local configuration file, or served by a bootstrap server or the Admin Console, is ignored.

Earlier versions already read these four keys. They are new in the configuration reference.

**Changed:**

* `claudeAiImport`: with `exportEnabled`, an export now also holds attached files, projects and their files, memory, scheduled tasks, saved skills, uploaded plugins, some app preferences and local MCP servers. Passwords or API keys in them are included. Sign-ins and the servers' variable values are not. With `enabled`, Import brings these from another device's export once the user confirms that it is their own. Tasks, plugins and skills arrive turned off.
* `disableNonessentialServices`: also stops the Code tab from reading the status of GitLab merge requests and Gerrit changes. GitHub is not affected.

**Removed:**

* **Breaking:** `organizationPluginsUrl`: plugins it installed no longer load, even where the key is still set. Use `allowedPluginMarketplaces` instead.

**v4.16336.0**

2026-11-03

| MDM key | Type | Description |
| - | - | - |
| [`inferenceGatewayAutoModeServerChecks`](/docs/third-party/claude-desktop/configuration#inferencegatewayautomodeserverchecks) | `boolean` | Server-side Auto mode checks |
| [`deploymentMode`](/docs/third-party/claude-desktop/configuration#deploymentmode) | `enum` | Deployment mode |

**JSON (e.g. for non-MDM users or Bootstrap):**

```json theme={null}
{
  "inference": {
    "autoModeServerChecks": "<boolean>"
  },
  "authentication": {
    "deploymentMode": "<any|3p|1p>"
  }
}
```

`deploymentMode` is read from device management or a local configuration file only. A value served by a bootstrap server is ignored. Setup in this version offers only `deploymentMode`, so a profile made there with `3p` still offers Claude.ai sign-in on earlier versions, which read only `disableDeploymentModeChooser`. Until all devices are updated, also set that key to `true` in the profile.

**Changed:**

* **Breaking:** `desktopHome`: at launches after 12:00 PM PT on November 10, 2026, an unset key reads as `standard` even where `chatSessionRetentionDays` is set. New conversations that are Cowork tasks are deleted by `coworkSessionRetentionDays`, not by `chatSessionRetentionDays`, so set both. Administrators see a configuration warning where the two differ.
* `sessionStatusLine`: a new member, `platformOverrides`, sets a different program for `win32`, `darwin` or `linux`. Devices on a system you leave out run the setting's own program. An older version rejects the whole setting when `platformOverrides` is present and shows no status line, so add it only after all devices are updated.
* `coworkEgressAllowedHosts`: unset no longer keeps the Code tab's shell commands off the network on a device whose only configuration is a local file, even one copied by a script, unless `blockReadsOutsideWorkingDirectories` is on. An empty list still allows no host, for shell commands where Claude Code's sandbox runs. Cowork and Chat are unchanged.
* A setting past its deprecation date, such as `organizationPluginsUrl`, is now ignored, not a configuration error. A device profile that holds only such settings now has no effect, where it locked local settings and set aside a served configuration. If the Enterprise Admin Console delivers the device's configuration, it applies again, and its retention periods then delete idle sessions for good.

**Deprecated:**

* `coworkTabEnabled`, `chatTabEnabled` and `chatAdvancedFileAnalysisEnabled`: use `desktopHome`. This release and later ignore them from 12:00 PM PT on December 17, 2026, and earlier releases go on reading them. Users see an in-app warning from November 17, 2026 while one is still set. They are no longer in the policy templates.
* `sessionRetentionHold`: this release and later ignore it from 12:00 PM PT on December 17, 2026, and retention periods then permanently delete the idle sessions it kept. To keep those sessions, first set all three retention periods to 3650 days in the configuration that sets them (with a configuration server or the Enterprise Admin Console, set them there, not in the device profile), and in each per-group policy that sets one of them, wait until devices have the new periods, then remove the key. Users see no warning in the app. The key is no longer in the configuration reference or the policy templates, so a device profile rebuilt from the new templates drops it: set the periods first.

**v4.4212.0**

2026-10-29

| MDM key | Type | Description |
| - | - | - |
| [`skillScanningEnabled`](/docs/third-party/claude-desktop/configuration#skillscanningenabled) · Beta | `boolean` | Scan user-created skills |
| [`projectsEnabled`](/docs/third-party/claude-desktop/configuration#projectsenabled) | `boolean` | Allow projects |
| [`sessionStatusLine`](/docs/third-party/claude-desktop/configuration#sessionstatusline) | `object` | Status line |

**JSON (e.g. for non-MDM users or Bootstrap):**

```json theme={null}
{
  "workspace": {
    "skillScanningEnabled": "<boolean>",
    "projectsEnabled": "<boolean>"
  },
  "appearance": {
    "sessionStatusLine": {
      "command": "<string>"
    }
  }
}
```

**Changed:**

* **Breaking:** `desktopHome`: at launches after 12:00 PM PT (20:00 UTC) on November 10, 2026, an unset key reads as `standard`: Unified Claude opens with Cowork on, even where `coworkTabEnabled` is `false`. In 4.29, an unset key did so only where Cowork was on. `chatTabEnabled` and `chatAdvancedFileAnalysisEnabled` have no effect under `standard`.
* `sshClientPath`: on Windows, a value may begin with `%LOCALAPPDATA%\`, which the app reads as the signed-in user's own local app data folder. It counts only when machine-wide policy (HKLM) itself sets it as a plain string (REG_SZ), with `sshTransport: system-openssh` set by an administrator, and only while Claude does not run with administrator rights. Otherwise SSH sessions do not connect. Where a configuration server is in use, it must repeat this value and `sshTransport`, or the device's values are not used. The user can replace a program in that folder, so with such a value that user can get around this key and `sshHostAllowlist`, and the program can see SSH passwords.

**v4.29.0**

2026-10-27

| MDM key | Type | Description |
| - | - | - |
| [`inferenceTokenWarningPercent`](/docs/third-party/claude-desktop/configuration#inferencetokenwarningpercent) | `integer` | Token limit warning |

**JSON (e.g. for non-MDM users or Bootstrap):**

```json theme={null}
{
  "appearance": {
    "tokenLimitWarningPercent": "<integer>"
  }
}
```

**Changed:**

* `desktopHome`: from November 10, 2026 (12:00 PM PT, by the device's clock), an unset key opens Unified Claude at the app's next launch. With Cowork on, it reads as `standard`, under which `chatTabEnabled` and `chatAdvancedFileAnalysisEnabled` have no effect. A deployment with Cowork on that sets `chatSessionRetentionDays`, and does not set `coworkSessionRetentionDays` to the same number of days, keeps its current view. Earlier releases are unchanged.
* `inferenceModels`: an entry accepts `behavesAs`, the Claude model behind a Model ID that Claude Desktop cannot identify, such as a gateway alias. The ID then gets that model's effort levels and limits. Once any entry sets it, sessions that Claude Desktop starts no longer read a person's own `modelPicker` setting from Claude Code's settings.
* `managedMcpServers`: a remote entry accepts `defaultState`. Set it to `"off"` and the connector stays out of each person's sessions until they turn it on under Connectors in the + menu. Adding `"off"` to a connector in use turns it off for everyone who has not switched it on.
* `managedMcpServers`: a remote entry's `oauth` accepts `omitResource`. Set it to `true` when the identity provider rejects the OAuth `resource` parameter (Microsoft Entra ID: AADSTS9010010). It needs the entry's client ID, a scope that names the API, and exactly one sign-in server: a tenant ID, one authorization server, or an authorization URL and token URL. Otherwise the server is not loaded.
* `managedMcpServers`: a local, remote or web search entry accepts `platformOverrides`, which gives it a different command, arguments, environment or helper on Windows, macOS or Linux. A setting left out keeps the entry's own. A mistake under any operating system drops the server on every device. Earlier releases use the entry's own settings on every device.
* `managedMcpServers`: a local or remote entry accepts `toolTimeoutSec`, how many seconds (5 to 3,600) Claude waits for one tool call to that server, in place of `mcpToolTimeoutSec` for that server.
* `managedMcpServers` with `server: "github"`: `pull_request_review_write` now asks before every call whatever `toolPolicy` says, and is refused where Claude can show no prompt. `toolPolicy` can still block it. The connector is updated to github-mcp-server v2.0.2, whose new tools that make changes ask before every call unless `toolPolicy` allows them by name or with `"*"`.
* `managedMcpServers` with `server: "microsoft365"`: each user's saved sign-in is now kept per `tenantId`, `clientId`, `azureCloud` and `continuousAccessEvaluation`, so a change to any of them starts users from a fresh sign-in. Users who had connected sign in again once after this update.

**v3.6556.2**

2026-10-22

No configuration changes in this release.

**v3.6556.1**

2026-10-22

| MDM key | Type | Description |
| - | - | - |
| [`installedUpdateEnforcementEnabled`](/docs/third-party/claude-desktop/configuration#installedupdateenforcementenabled) | `boolean` | Restart to apply installed updates |
| [`installedUpdateEnforcementHours`](/docs/third-party/claude-desktop/configuration#installedupdateenforcementhours) | `integer` | Installed-update enforcement window |
| [`quickEntryScreenshotsEnabled`](/docs/third-party/claude-desktop/configuration#quickentryscreenshotsenabled) | `boolean` | Allow screenshots of the screen and other apps |
| [`quickEntryFileSharingEnabled`](/docs/third-party/claude-desktop/configuration#quickentryfilesharingenabled) | `boolean` | Allow sharing files open in other apps |

**JSON (e.g. for non-MDM users or Bootstrap):**

```json theme={null}
{
  "autoUpdate": {
    "installedUpdateEnforcement": {
      "enabled": "<boolean>",
      "enforcementHours": "<integer>"
    }
  },
  "workspace": {
    "quickEntry": {
      "screenshotsEnabled": "<boolean>",
      "fileSharingEnabled": "<boolean>"
    }
  }
}
```

**Changed:**

* A `managedMcpServers` entry accepts `headersHelperArgs` (remote and web search entries) or `envHelperArgs` (local entries): arguments for its helper script. Its helpers, `oauth.clientSecretHelper` included, also get the entry's `name` in `CLAUDE_CODE_MCP_SERVER_NAME`. Earlier releases ignore the lists and run the helper with no arguments.
* `allowedPluginMarketplaces`: moving an entry to a new source keeps its installed plugins when the new entry's `expectedName`, set in the same change, is the old marketplace's name. Plugins that the marketplace takes from another repository are still uninstalled.
* `allowedWorkspaceFolders` on SSH hosts: an entry is left out, and allows nothing, unless it is a full path for that host with no `..` (`~/work`, not `work`; on Windows `C:\work`, not `\work`). A symbolic link listed inside another listed folder is left out too: list the folder it points to.
* `allowedWorkspaceFolders`: a read-only entry whose `%VAR%` is unset or unsupported on a device (any `%VAR%` on an SSH host) now makes the folder holding the variable read-only (`~/Work` for `~/Work/%X%/a`; every allowed folder if the entry starts with it) instead of being ignored. A variable that only another operating system sets (`%APPDATA%` on macOS or on an SSH host) still leaves the entry without effect there.
* `disableAutoUpdates`: when a newer version is installed while Claude is open, the app now offers to relaunch into it (macOS, Linux, and the MSIX package on Windows).
* `managedMcpServers` with `server: "github"`: nine more write tools, among them `issue_write`, `pull_request_review_write` and `label_write`, now ask before every call. A `toolPolicy` key with a tool's exact name, or `"*"`, can still allow them. `actions_run_trigger` now asks before every call whatever `toolPolicy` says, and `toolPolicy` can still block it.
* `sshClientPath` (beta) on Windows accepts Git for Windows' `ssh.exe` or another OpenSSH 8.5 or newer under Program Files, where device management, or the bootstrap server it names, sets the key and also sets `sshTransport` to `system-openssh`.
* `updateViaUpdatesHost`: where `bootstrapUrl` is on `config.claude.com` and `bootstrapEnabled` is not off, update checks use `releases.claude.com` whatever this key says. Earlier releases do so only with the key on.

**v3.1623.4**

2026-10-22

**Changed:**

* `isLocalDevMcpEnabled` set to `false`, and `allowedPluginMcpServers`: a local MCP server from Claude Code's `managed-mcp.json` that uses `${VAR}` only in its `env` values now runs. One with a variable in its command or arguments is still stopped.

**v3.1623.1**

2026-10-21

No configuration changes in this release.

**v3.1623.0**

2026-10-20

| MDM key | Type | Description |
| - | - | - |
| [`releaseChannel`](/docs/third-party/claude-desktop/configuration#releasechannel) | `enum` | Release channel |
| [`quickEntryDefaultShortcut`](/docs/third-party/claude-desktop/configuration#quickentrydefaultshortcut) | `string` | Default Quick Entry shortcut |

**JSON (e.g. for non-MDM users or Bootstrap):**

```json theme={null}
{
  "autoUpdate": {
    "releaseChannel": "<stable|staggered>"
  },
  "workspace": {
    "quickEntryDefaultShortcut": "<string>"
  }
}
```

**Changed:**

* A remote or local `managedMcpServers` entry accepts an `icon` value: a PNG or JPEG as a base64 `data:` URI of at most 4,096 characters. Any other non-blank value is ignored, with a configuration warning. Earlier releases ignore `icon` and keep the entry.
* `builtinToolPolicy` accepts every built-in tool name this release's Claude Code publishes, such as `CronCreate` or `LSP`. An earlier release drops each name it does not know with a configuration error and, if none is left, asks before each tool it knows.
* `isLocalDevMcpEnabled`: `false` now also stops local MCP servers from plugins (your organization's marketplaces included, not the org-plugins directory), from Claude Code's `managed-mcp.json` if they use `${VAR}`, and in Code from Claude Code's own configuration files.
* `relaunchEnforcementHours`: no waiting period when a device-management profile that sets more than the app-behavior keys first applies to an app that started without one, and the app will run on that profile after restarting.
* `sshHostAllowlist` (beta): a session's jump hosts (`ProxyJump`, or a `ProxyCommand` written `ssh -W %h:%p host`) must now be on the list too, by `HostName`.

**v2.42304.2**

2026-10-19

No configuration changes in this release.

**v2.42304.0**

2026-10-15

**Changed:**

* `chatAdvancedFileAnalysisEnabled` and `coworkEgressAllowedHosts`: commands in Chat's file-analysis sandbox can now reach the listed hosts. With no list, or an empty one, they have no network access.
* `mcpPersistentAlwaysAllowEnabled`: `false` now also applies to Code sessions on the device, in WSL and over SSH.
* `claudeAiImport.automatic3pImport` now also reinstalls, without asking, the optional plugins that a user had switched on from any optional `allowedPluginMarketplaces` entry with the same source in the old and new organization.

**v2.37337.1**

2026-10-13

| MDM key | Type | Description |
| - | - | - |
| [`developerModeEnabled`](/docs/third-party/claude-desktop/configuration#developermodeenabled) | `boolean` | Allow Developer Mode |

**JSON (e.g. for non-MDM users or Bootstrap):**

```json theme={null}
{
  "workspace": {
    "developerModeEnabled": "<boolean>"
  }
}
```

**Changed:**

* `coworkEgressAllowedHosts`: your inference provider's, gateway's, and OTLP collector's hosts and `api.anthropic.com` are no longer added automatically. List them if tools call them.
* `managedMcpServers[].toolPolicy`: a value other than `allow`, `ask`, or `blocked` now blocks that tool, and a `toolPolicy` that is not a map of tool names blocks every tool. The entry is kept, with a configuration error, instead of being dropped.
* `sshTransport` (beta): a value that cannot be read now counts as `builtin`.
* `disableNonessentialServices` no longer turns off Chart.js, Grid.js, and Mermaid in artifacts, which now come with the app.
* `modelCatalogEnabled`: with `false`, picker names, descriptions, and effort options now come from the catalog bundled with the app.
* `coworkTabEnabled`: with `false`, Cowork tasks now stay listed in the sidebar and open read-only instead of disappearing.
* `disabledBuiltinTools`: a `WebFetch` or bare `Bash` entry added by device management now also applies to open Cowork and Chat conversations, and a tool name spelled with underscores or hyphens raises a configuration warning.

**Removed:**

The former key names below are now unrecognized keys: the setting no longer applies and the deprecation notice no longer appears. This replaces what the v1.40609.0 entry says these names do after the cut-off.

* `isDxtEnabled`: use `isDesktopExtensionEnabled` instead. Until then extensions are off on third-party deployments and allowed on standard deployments.
* `isDxtSignatureRequired`: use `isDesktopExtensionSignatureRequired` instead. Until then unsigned extensions load.
* `enduserAttribution`: use `endUserAttribution` instead. Until then end-user attribution is on. In the Windows registry, where names ignore case, the former name still reads as `endUserAttribution`.
* `trustBootstrapLocalExec`: use `trustBootstrapDelivery` instead. Until then a `bootstrapUrl` set by device management (on Windows, machine policy only) is trusted without asking each user, and any other `bootstrapUrl` asks each user.
* `inferenceGatewayHeaders`: use `inferenceCustomHeaders` instead. Until then no custom inference headers are sent.
* The deprecation notices for these spellings, which stopped being accepted on October 7, 2026 and are listed under v1.40609.0: header maps written as a string or list, `inferenceGatewayAuthScheme: "auto"`, `ask-session`, the older `managedMcpServers` entry forms, and the `orgPluginSettings` record form. Such a value is now reported like any other invalid value.

**v2.31226.1**

2026-10-09

No configuration changes in this release.

**v2.31226.0**

2026-10-08

| MDM key | Type | Description |
| - | - | - |
| [`otlpAttrMaxChars`](/docs/third-party/claude-desktop/configuration#otlpattrmaxchars) | `integer` | Telemetry attribute length limit |
| [`desktopHome`](/docs/third-party/claude-desktop/configuration#desktophome) | `enum` | Desktop home |

**JSON (e.g. for non-MDM users or Bootstrap):**

```json theme={null}
{
  "otlp": {
    "attrMaxChars": "<integer>"
  },
  "chatSurface": {
    "desktopHome": "<standard|off>"
  }
}
```

**Changed:**

* `allowedWorkspaceFolders`: in SSH sessions Claude's file tools can no longer modify a folder marked `ro`, as in a local Code session. Not enforced on Windows hosts, or on a host with Claude Code managed settings of its own (unless they set `parentSettingsBehavior` to `merge`).
* `claudeAiImport.automatic3pImport` now also brings over Cowork artifacts, projects, memory and global instructions, scheduled tasks from Cowork and Code, uploaded plugins (unless `userPluginUploadsEnabled` is off), saved skills (unless `skillCreationEnabled` is off) and the optional plugins a user had on from the organization's plugins directory or a marketplace served from its gateway's or bootstrap server's own address, also on computers that moved under an earlier release.
* `inferenceModels[].prefer1m` and `modelPrefer1mContext` now show one model picker entry for each model that offers 1M and has the preference, and start its new sessions at 1M, whichever entry a user had picked. Earlier releases only moved the starting selection of the first model.

**v2.26454.2**

2026-10-07

No configuration changes in this release.

**v2.26454.0**

2026-10-06

| MDM key | Type | Description |
| - | - | - |
| [`microsoftAuthDefaultAccount`](/docs/third-party/claude-desktop/configuration#microsoftauthdefaultaccount) | `enum` | Microsoft 365 sign-in with the Windows account |

**JSON (e.g. for non-MDM users or Bootstrap):**

```json theme={null}
{
  "authentication": {
    "microsoftAuthDefaultAccount": "<enabled|disabled>"
  }
}
```

**Changed:**

* `claudeAiImport` accepts a new `allowedOrganizationUuids` value, a list of Claude.ai organization IDs: when set, users can import history only by signing in to Claude.ai, and only from an organization on the list; a sign-in to any other organization or to a personal account is refused, and importing from a file or from earlier sessions on this computer is turned off. The list turns nothing on by itself, and `automatic3pImport` is not affected. Earlier releases ignore the list and keep allowing every import they allowed before, so the list limits imports only on devices running this release or later.
* `disableAutoUpdates` now also decides when Cowork's workspace is downloaded: in the background, instead of at the first task, unless it is `true`.

**Deprecated** (no end date has been set; this release and later keep reading the original spelling):

* `inferenceGatewayAuthScheme: "sso"`: use `inferenceCredentialKind: "interactive"` instead. If `inferenceCredentialKind` is not set, this release and later keep reading the original spelling as `inferenceCredentialKind: "interactive"` after October 7, 2026. Earlier releases stop reading it on that date, as announced under v1.40609.0.

**v2.19675.1**

2026-10-05

**Changed:**

* `allowedWorkspaceFolders`, when set, now also limits which of a project's folders a chat can read: only those inside a listed folder.

**v2.19675.0**

2026-10-01

No configuration changes in this release.

**v2.16120.0**

2026-09-29

| MDM key | Type | Description |
| - | - | - |
| [`deniedPluginMcpServers`](/docs/third-party/claude-desktop/configuration#deniedpluginmcpservers) | `object[]` | Blocked plugin MCP servers |

**JSON (e.g. for non-MDM users or Bootstrap):**

```json theme={null}
{
  "mcp": {
    "deniedPluginServers": [
      {
        "serverUrl": "<string>"
      }
    ]
  }
}
```

**Changed:**

* `userPluginMarketplacesEnabled`: when set to `false`, plugin marketplaces your organization did not provision are now hidden in every tab, installs and updates from them are refused, and the sessions the app starts load plugins only from your organization's marketplaces, the organization plugins directory, the app's own uploads and the user's own skills folder; nothing is deleted, and removing the key or setting it to `true` restores them. Earlier releases only blocked adding marketplaces, so on devices where the key is already `false`, plugins from marketplaces users added before stop loading once the app updates.

**v2.9939.4**

2026-09-27

No configuration changes in this release.

**v2.9939.2**

2026-09-24

**Changed:**

* `autoModeEnabled` no longer defaults to `false`. Left unset, the Code tab offers Auto mode and new Code tab sessions start in it where the model supports it; `true` does the same and also offers it in Cowork (Cowork sessions still start by asking before each action unless the user last picked "Automatically approve"); `false` removes it from both tabs. Earlier releases treat an unset key as `false`, so Auto mode stays off on devices that have not updated.
* `inferenceIdpOidc` and `inferenceGatewayOidc`: `resource` accepts, besides a web address, an identifier with a scheme of its own that is not a web address, such as an AD FS relying-party identifier (`urn:…`), which is sent to the identity provider exactly as written; a value with no scheme is still sent as `https://<value>`. Earlier releases accept only a web address here and ignore the whole sign-in object, not just `resource`, when it carries such an identifier, so deploy one only once every device has updated.

**v2.7032.0**

2026-09-22

| MDM key | Type | Description |
| - | - | - |
| [`inferenceIdpAuthFlow`](/docs/third-party/claude-desktop/configuration#inferenceidpauthflow) | `enum` | Identity provider sign-in flow |
| [`inferenceIdpOidc`](/docs/third-party/claude-desktop/configuration#inferenceidpoidc) | `object` | Identity provider (OIDC) |
| [`mcpScheduledTaskApprovalLifetimeDays`](/docs/third-party/claude-desktop/configuration#mcpscheduledtaskapprovallifetimedays) | `integer` | Scheduled-task tool approval lifetime |
| [`keepAwakeEnabled`](/docs/third-party/claude-desktop/configuration#keepawakeenabled) | `boolean` | Allow keep awake |

**Set in the Claude admin console only:**

* [`disableLocalConfigCache`](/docs/third-party/claude-desktop/configuration#disablelocalconfigcache) — Keep only your organization ID and restrictions on disk

**JSON (e.g. for non-MDM users or Bootstrap):**

```json theme={null}
{
  "inference": {
    "credential": {
      "authFlow": "<browser|broker>",
      "oidc": {
        "clientId": "<string>",
        "issuer": "<string>",
        "authorizationUrl": "<string>",
        "tokenUrl": "<string>",
        "bearerTokenType": "<id_token|access_token>",
        "scopes": "<string>",
        "appendOfflineAccess": "<boolean>",
        "resource": "<string>",
        "redirectPort": "<integer>",
        "redirectHost": "<127.0.0.1|localhost>",
        "additionalRedirectReferrerHosts": "<string>"
      }
    }
  },
  "mcp": {
    "scheduledTaskApprovalLifetimeDays": "<integer>"
  },
  "workspace": {
    "keepAwakeEnabled": "<boolean>"
  }
}
```

**Changed:**

* `inferenceCredentialKind` accepts `external-idp` for the gateway and Bedrock providers: users sign in through your organization's OpenID Connect identity provider (`inferenceIdpOidc`, `inferenceIdpAuthFlow`) and the token is sent as the Bearer credential, on Bedrock to a token-validating proxy at `inferenceBedrockBaseUrl`, which that kind requires.

**Deprecated** (no end date has been set; the original spellings keep working):

* `inferenceCredentialKind: "interactive"` together with `inferenceGatewayOidc` (gateway): use `"external-idp"` instead once every desktop in the fleet is on 2.7032.0 or later; 2.7032.0 and later read the original spelling as `"external-idp"`.
* `inferenceGatewayOidc`: use `inferenceIdpOidc` with `inferenceCredentialKind: "external-idp"` instead, once every desktop in the fleet is on 2.7032.0 or later.
* `inferenceGatewayOidcAuthFlow`: use `inferenceIdpAuthFlow` together with `inferenceIdpOidc` instead, once every desktop in the fleet is on 2.7032.0 or later.

**v2.2553.13**

2026-09-21

No configuration changes in this release.

**v2.2553.1**

2026-09-18

No configuration changes in this release.

**v2.2553.0**

2026-09-17

| MDM key | Type | Description |
| - | - | - |
| [`inferenceCredentialHelperWindows`](/docs/third-party/claude-desktop/configuration#inferencecredentialhelperwindows) | `string` | Helper script (Windows) |
| [`allowedPluginMcpServers`](/docs/third-party/claude-desktop/configuration#allowedpluginmcpservers) | `object[]` | Allowed plugin MCP servers |
| [`builtinBrowserEnabled`](/docs/third-party/claude-desktop/configuration#builtinbrowserenabled) | `boolean` | Allow the built-in browser |
| [`builtinBrowserDefaultDomainPolicy`](/docs/third-party/claude-desktop/configuration#builtinbrowserdefaultdomainpolicy) | `enum` | Default site policy in the built-in browser |
| [`builtinBrowserAllowedDomains`](/docs/third-party/claude-desktop/configuration#builtinbrowseralloweddomains) | `string[]` | Allowed sites in the built-in browser |
| [`builtinBrowserBlockedDomains`](/docs/third-party/claude-desktop/configuration#builtinbrowserblockeddomains) | `string[]` | Blocked sites in the built-in browser |

**JSON (e.g. for non-MDM users or Bootstrap):**

```json theme={null}
{
  "inference": {
    "credential": {
      "commandWindows": "<string>"
    }
  },
  "mcp": {
    "allowedPluginServers": [
      {
        "serverUrl": "<string>"
      }
    ]
  },
  "builtinBrowser": {
    "enabled": "<boolean>",
    "defaultDomainPolicy": "<allow|block>",
    "allowedDomains": ["<string>"],
    "blockedDomains": ["<string>"]
  }
}
```

**Changed:**

* `inferenceFoundryResource` now requires the user's consent when delivered by a bootstrap URL the user configured themselves (`consentRequired`), as `inferenceFoundryBaseUrl` and the other providers' endpoint settings already do; declining quits the app, and because the resource name is required each such Foundry install prompts once after updating. A bootstrap URL set by device management, or covered by `trustBootstrapDelivery: true`, never prompts, and values delivered by MDM are unchanged. Earlier releases apply a served value without asking.

**v2.110.0**

2026-09-15

| MDM key | Type | Description |
| - | - | - |
| [`inferenceCredentialHelperArgs`](/docs/third-party/claude-desktop/configuration#inferencecredentialhelperargs) | `string[]` | Helper script arguments |
| [`inferenceFoundryBaseUrl`](/docs/third-party/claude-desktop/configuration#inferencefoundrybaseurl) | `string` | Azure AI Foundry base URL |
| [`defaultModelEffort`](/docs/third-party/claude-desktop/configuration#defaultmodeleffort) | `enum` | Default model effort |
| [`alwaysStartWithDefaultModel`](/docs/third-party/claude-desktop/configuration#alwaysstartwithdefaultmodel) | `boolean` | Always start with the default model |
| [`modelCatalogEnabled`](/docs/third-party/claude-desktop/configuration#modelcatalogenabled) | `boolean` | Model catalog metadata |
| [`modelCatalogUrl`](/docs/third-party/claude-desktop/configuration#modelcatalogurl) | `string` | Model catalog URL |
| [`scheduledTasksEnabled`](/docs/third-party/claude-desktop/configuration#scheduledtasksenabled) | `boolean` | Allow scheduled tasks |

**JSON (e.g. for non-MDM users or Bootstrap):**

```json theme={null}
{
  "inference": {
    "credential": {
      "args": ["<string>"]
    },
    "baseUrl": "<string>"
  },
  "models": {
    "defaultEffort": "<low|medium|high|xhigh|max>",
    "alwaysStartWithDefault": "<boolean>",
    "catalogEnabled": "<boolean>",
    "catalogUrl": "<string>"
  },
  "workspace": {
    "scheduledTasksEnabled": "<boolean>"
  }
}
```

**Changed:**

* `bootstrapOidc`, `inferenceGatewayOidc`, and `inferenceVertexWorkforceOidc` accept a new `redirectHost` value, `127.0.0.1` (the default) or `localhost`, which sets the host named in the browser sign-in's redirect URI (`http://<host>:<port>/callback`) for identity providers that only accept `localhost`; register exactly the URI you use. Earlier releases ignore the value and keep using `http://127.0.0.1:<port>/callback`, so a `localhost`-only registration still fails sign-in on them until they update.
* An `inferenceModels` entry accepts a new `maxEffort` value (`low`, `medium`, `high`, `xhigh`, or `max`): effort levels above it are hidden for that model in Chat, Cowork, and Code and never requested, and Code sessions are held to it; an unrecognized value caps that model at `low`. Earlier releases ignore the value and keep offering every effort level, so the cap holds only on devices running this release or later.
* A `managedMcpServers` entry accepts a new `transport` value, `policy-only`: the entry sets `toolPolicy` for an MCP server that an installed plugin provides, matched by `name`, without the app connecting to or launching anything, and takes precedence over `orgPluginSettings` for that server in Chat, Cowork, and Code. Earlier releases drop a `policy-only` entry (it appears under Configuration parse errors in the diagnostic report) and apply `orgPluginSettings` to that server instead; if every entry in the list is `policy-only` they cannot read `managedMcpServers` at all and, until they update, leave MCP servers that users added themselves or that a project's `.mcp.json` declares out of Code sessions. Keep the same permissions in `orgPluginSettings` while earlier releases are in use, and do not deploy a list made only of `policy-only` entries until every device has updated.

**v1.52386.6**

2026-09-13

No configuration changes in this release.

**v1.52386.3**

2026-09-11

No configuration changes in this release.

**v1.52386.0**

2026-09-10

| MDM key | Type | Description |
| - | - | - |
| [`sshTransport`](/docs/third-party/claude-desktop/configuration#sshtransport) · Beta | `enum` | SSH connection engine |
| [`chatSessionRetentionDays`](/docs/third-party/claude-desktop/configuration#chatsessionretentiondays) | `integer` | Chat retention period |
| [`coworkSessionRetentionDays`](/docs/third-party/claude-desktop/configuration#coworksessionretentiondays) | `integer` | Cowork retention period |
| [`codeSessionRetentionDays`](/docs/third-party/claude-desktop/configuration#codesessionretentiondays) | `integer` | Code retention period |
| `sessionRetentionHold` | `boolean` | Suspend session deletion |
| [`coworkVmIpv6Enabled`](/docs/third-party/claude-desktop/configuration#coworkvmipv6enabled) | `boolean` | Enable IPv6 in the workspace VM |

**JSON (e.g. for non-MDM users or Bootstrap):**

```json theme={null}
{
  "codeSurface": {
    "sshTransport": "<auto|system-openssh|builtin>"
  },
  "sessionRetention": {
    "chatDays": "<integer>",
    "coworkDays": "<integer>",
    "codeDays": "<integer>",
    "legalHold": "<boolean>"
  },
  "workspace": {
    "vmIpv6Enabled": "<boolean>"
  }
}
```

**v1.49585.0**

2026-09-08

**Changed:**

* `managedMcpServers`: the built-in Microsoft 365 server entry (`"server": "microsoft365"`) accepts a new `continuousAccessEvaluation` value, `enabled` (the default) or `disabled`. When enabled, the bundled connector requests Continuous Access Evaluation-capable Microsoft Graph tokens, which live up to about 28 hours but are cut off within minutes when an administrator revokes sessions or disables the account, or, where the tenant enforces a location or compliant-network Conditional Access policy, when the token is used from outside that network; `disabled` keeps standard one-hour tokens. A change applies to tokens issued after the connector next starts.
* `microsoftAuthBroker` accepts a new `required` value: Microsoft 365 sign-in fails when the OS sign-in broker (WAM on Windows, the Company Portal SSO extension on macOS) is unavailable instead of falling back to the browser, so the refresh token stays broker-held, and the connector removes the token cache an earlier browser sign-in left on disk. Linux has no broker, so `required` is not supported there. Earlier releases treat `required` as `disabled` (browser-only sign-in), so deploy it once every device is on this release or later.

**v1.46388.4**

2026-09-05

No configuration changes in this release.

**v1.46388.3**

2026-09-04

No configuration changes in this release.

**v1.46388.2**

2026-09-04

No configuration changes in this release.

**v1.46388.1**

2026-09-04

| MDM key | Type | Description |
| - | - | - |
| [`sshClientPath`](/docs/third-party/claude-desktop/configuration#sshclientpath) · Beta | `string` | SSH client program |
| [`configRecheckIntervalMinutes`](/docs/third-party/claude-desktop/configuration#configrecheckintervalminutes) | `integer` | Configuration re-check interval |
| [`disableBypassPermissionsMode`](/docs/third-party/claude-desktop/configuration#disablebypasspermissionsmode) | `boolean` | Disable bypass permissions mode |
| [`blockReadsOutsideWorkingDirectories`](/docs/third-party/claude-desktop/configuration#blockreadsoutsideworkingdirectories) | `boolean` | Block reads outside working directories |

**JSON (e.g. for non-MDM users or Bootstrap):**

```json theme={null}
{
  "codeSurface": {
    "sshClientPath": "<string>"
  },
  "lifecycle": {
    "configRecheckIntervalMinutes": "<integer>"
  },
  "workspace": {
    "disableBypassPermissionsMode": "<boolean>",
    "blockReadsOutsideWorkingDirectories": "<boolean>"
  }
}
```

**Changed:**

* **Breaking:** `relaunchEnforcementHours` moved in the nested served format from `bootstrap.relaunchEnforcementHours` to `lifecycle.relaunchEnforcementHours` (beside the new `lifecycle.configRecheckIntervalMinutes`). This release no longer reads the old path and earlier releases do not read the new one, so move the value under `lifecycle`; the MDM / flat key name `relaunchEnforcementHours` is unchanged. The key can now also be set from device management (availability MDM and served), and the default when no tier sets it is 24 hours (was 1).

**v1.44121.4**

2026-09-02

No configuration changes in this release.

**v1.44121.2**

2026-09-02

No configuration changes in this release.

**v1.44121.1**

2026-09-02

| MDM key | Type | Description |
| - | - | - |
| [`inferenceStreamIdleTimeoutSec`](/docs/third-party/claude-desktop/configuration#inferencestreamidletimeoutsec) | `integer` | Stream idle timeout |
| [`egressProxyUrl`](/docs/third-party/claude-desktop/configuration#egressproxyurl) | `string` | Proxy server URL |
| [`egressProxyPacUrl`](/docs/third-party/claude-desktop/configuration#egressproxypacurl) | `string` | Proxy auto-config (PAC) URL |
| [`claudeAiImport.automatic3pImport`](/docs/third-party/claude-desktop/configuration#claudeaiimport) | `boolean` | New subfield (beta): when `true` and `deploymentOrganizationUuid` is set, the app copies this computer's earlier third-party sessions stored before an organization ID was configured into that organization's session store, once per device and in the background; independent of `enabled` (default `false`). |

**JSON (e.g. for non-MDM users or Bootstrap):**

```json theme={null}
{
  "inference": {
    "streamIdleTimeoutSec": "<integer>"
  },
  "workspace": {
    "egressProxyUrl": "<string>",
    "egressProxyPacUrl": "<string>"
  },
  "claudeAiImport": {
    "automatic3pImport": "<boolean>"
  }
}
```

`egressProxyUrl` and `egressProxyPacUrl` are read from device management or a local configuration file only; a value served by a bootstrap URL is not applied.

**Changed:**

* **Breaking:** `inferenceModelPricingMultiplier` and `inferenceModelPricing` no longer turn on the Usage page's cost estimate by themselves; they apply only while `inferenceModelPricingEnabled` is `true` and are ignored otherwise. A configuration that sets either without `inferenceModelPricingEnabled: true` now shows token counts only; add that key to keep the estimate.

**v1.40609.1**

2026-08-30

No configuration changes in this release.

**v1.40609.0**

2026-08-27

| MDM key | Type | Description |
| - | - | - |
| [`sshHostAllowlist`](/docs/third-party/claude-desktop/configuration#sshhostallowlist) · Beta | `string[]` | SSH host allowlist |
| [`disableConfigDeprecationWarnings`](/docs/third-party/claude-desktop/configuration#disableconfigdeprecationwarnings) | `boolean` | Hide configuration deprecation warnings |

**JSON (e.g. for non-MDM users or Bootstrap):**

```json theme={null}
{
  "codeSurface": {
    "sshHostAllowlist": ["<string>"]
  },
  "bootstrap": {
    "relaunchEnforcementHours": "<integer>"
  },
  "appearance": {
    "disableConfigDeprecationWarnings": "<boolean>"
  }
}
```

`relaunchEnforcementHours` is read from served configuration only (a bootstrap URL); a value in a local configuration file or in device management is ignored with a warning.

**Changed:**

* `inferenceVertexProjectId` and `inferenceVertexWorkforceUserProject` now require the user's consent when delivered by a bootstrap URL the user configured themselves (`consentRequired`); a bootstrap URL set by device management, or covered by `trustBootstrapDelivery: true`, never prompts. Both keys must match the Google Cloud project format (`^[a-z0-9][a-z0-9.:-]*$`).
* `inferenceCredentialKind` accepts `interactive` for Vertex AI (Google sign-in); the Vertex `oauth` value is deprecated (below).
* `orgPluginSettings` is published as an array of `{ "serverName", "tools": [{ "toolName", "permission" }] }` entries; the `{ "mcpServers": {…} }` record form is deprecated (below).
* The published bootstrap JSON schema now rejects `authorityHost` on the Microsoft 365 entry, so a configuration that still uses it fails schema validation in tools that check against the schema; the app itself keeps mapping it to `azureCloud` until October 7, 2026.
* `allowedPluginMarketplaces` is no longer marked Beta.

**Deprecated** (each accepted until October 7, 2026, 12:00 PM Pacific Time; users see an in-app warning from September 10, 2026, which `disableConfigDeprecationWarnings` hides, and a final reminder in the 24 hours before the cut-off, which it does not):

* `inferenceGatewayHeaders`: use `inferenceCustomHeaders` instead. After the cut-off no custom inference headers are sent.
* `inferenceCustomHeaders`, `otlpHeaders`, `otlpResourceAttributes` and `bootstrapHeaders` written as a `"Name=value,…"` string or a `["Name: value", …]` list: use a JSON object such as `{"Name": "value"}` instead. After the cut-off a string or list value is rejected as malformed and no headers (or resource attributes) are sent.
* `inferenceGatewayAuthScheme: "sso"`: use `inferenceCredentialKind: "interactive"` instead. After the cut-off the value is reported as invalid and, unless another credential field says how to sign in, the gateway connection has no credential and inference does not start.
* `inferenceGatewayAuthScheme: "auto"`: use `"bearer"` instead, or remove the key (`bearer` is the default). After the cut-off the value is reported as invalid and the default applies.
* `inferenceCredentialKind: "oauth"` (Vertex AI): use `"interactive"` instead. After the cut-off `oauth` is reported as invalid and the kind is derived from the credential fields present.
* `inferenceCredentialKind: "interactive"` together with `inferenceVertexWorkforceAudience` (Vertex AI): use `"workforce"` instead, or remove the audience if Google sign-in is meant. After the cut-off the audience no longer implies Workforce Identity; `interactive` then needs `inferenceVertexOAuthClientId` or inference does not start.
* `isDxtEnabled` and `isDxtSignatureRequired`: use `isDesktopExtensionEnabled` and `isDesktopExtensionSignatureRequired` instead. After the cut-off the old names are unreadable: extensions are disabled, or only signed extensions load, until the name is updated.
* `trustBootstrapLocalExec`: use `trustBootstrapDelivery` instead. After the cut-off the key reads `false` and each user is asked to consent to bootstrap-delivered values.
* `enduserAttribution`: use `endUserAttribution` instead. After the cut-off the key reads `false` and end-user attribution stays off.
* `orgPluginSettings` as a `{ "mcpServers": {…} }` record: use the array form instead (read by desktop 1.15200.0 and later; older desktops ignore the array and enforce no tool locks). After the cut-off the record is rejected and every plugin-delivered MCP tool is blocked until the value is rewritten.
* `ask-session` in `builtinToolPolicy`, `orgPluginSettings[].tools[].permission` and `managedMcpServers[].toolPolicy`: use `ask` instead. After the cut-off it is treated as an unrecognized value: `ask` for a built-in tool, `blocked` for a plugin-delivered tool, and an invalid entry for a managed server.
* In `managedMcpServers` entries: replace `scopes` with `scope` (one space-separated string); remove `transport: "builtin"` and `source`; replace `authorityHost` with `azureCloud: "us-gov-high"` for a GCC High tenant; write `oauth` as `true` or an oauth object rather than a number or string; replace `oauth.scopes` (or `oauth.scope` as a list) with `oauth.scope` as one string; add `transport: "http"` (or `"sse"` / `"stdio"`) to an entry with no `transport` that is not a built-in server (a built-in Microsoft 365 or GitHub entry takes no `transport`). After the cut-off such an entry is rejected and that connector is unavailable until it is rewritten (`source` is ignored by the desktop but refused by a customer-run Apps Gateway).

**v1.37937.3**

2026-08-26

No configuration changes in this release.

**v1.37937.2**

2026-08-26

No configuration changes in this release.

**v1.37937.1**

2026-08-25

No configuration changes in this release.

**v1.37937.0**

2026-08-25

| MDM key | Type | Description |
| - | - | - |
| [`inferenceModelPricingEnabled`](/docs/third-party/claude-desktop/configuration#inferencemodelpricingenabled) | `boolean` | Show estimated cost |
| [`inferenceModelPricingMultiplier`](/docs/third-party/claude-desktop/configuration#inferencemodelpricingmultiplier) | `number` | Price multiplier |
| [`inferenceModelPricing`](/docs/third-party/claude-desktop/configuration#inferencemodelpricing) | `object[]` | Model pricing |
| [`userPluginMarketplacesEnabled`](/docs/third-party/claude-desktop/configuration#userpluginmarketplacesenabled) | `boolean` | Allow user-added plugin marketplaces |
| [`userPluginUploadsEnabled`](/docs/third-party/claude-desktop/configuration#userpluginuploadsenabled) | `boolean` | Allow user-added plugins |
| [`mcpToolTimeoutSec`](/docs/third-party/claude-desktop/configuration#mcptooltimeoutsec) | `integer` | MCP tool call timeout |
| [`skipWebFetchPreflight`](/docs/third-party/claude-desktop/configuration#skipwebfetchpreflight) | `boolean` | Skip WebFetch domain check |
| [`organizationInstructions`](/docs/third-party/claude-desktop/configuration#organizationinstructions) | `string` | Organization instructions |

**JSON (e.g. for non-MDM users or Bootstrap):**

```json theme={null}
{
  "models": {
    "pricing": {
      "enabled": "<boolean>",
      "multiplier": "<number>",
      "models": [
        {
          "name": "<string>",
          "inputPerMtok": "<number>",
          "outputPerMtok": "<number>",
          "cacheReadPerMtok": "<number>",
          "cacheWritePerMtok": "<number>"
        }
      ]
    }
  },
  "plugins": {
    "userPluginMarketplacesEnabled": "<boolean>",
    "userPluginUploadsEnabled": "<boolean>"
  },
  "mcp": {
    "toolTimeoutSec": "<integer>"
  },
  "workspace": {
    "skipWebFetchPreflight": "<boolean>",
    "organizationInstructions": "<string>"
  }
}
```

**Changed:**

* `builtinToolPolicy` accepts argument-scoped Claude Code permission rules such as `Bash(curl *)` or `Edit(**/*.env)` as keys, in addition to bare tool names; `WebSearch` and `WebFetch` take the bare name only, and a key that is not a usable rule is dropped with a configuration error. Deploy argument-scoped entries once your whole fleet is on this release: an older build drops an argument-scoped `ask` entry as an unknown tool, so that tool runs without a prompt.

**v1.34493.1**

2026-08-21

No configuration changes in this release.

**v1.34493.0**

2026-08-20

No configuration changes in this release.

**v1.32885.1**

2026-08-18

| MDM key | Type | Description |
| - | - | - |
| [`bootstrapHeaders`](/docs/third-party/claude-desktop/configuration#bootstrapheaders) | `object` | Bootstrap request headers |
| [`bootstrapHeadersHelper`](/docs/third-party/claude-desktop/configuration#bootstrapheadershelper) | `string` | Bootstrap headers helper script |

**JSON (e.g. for non-MDM users or Bootstrap):**

```json theme={null}
{
  "bootstrap": {
    "headers": "<object>",
    "headersHelper": "<string>"
  }
}
```

**Changed:**

* `managedMcpServers[].oauth` accepts a new `mode` value, `hosted`: the app signs in to that MCP server with an Anthropic-hosted client identity (Anthropic vouches for the client on each token request) instead of a client you register yourself, pinned to the exact issuer URL(s) you list in `authorizationServer`; it requires the Claude.ai sign-in and is available once the hosted signer is enabled for your organization.

**v1.32352.1**

2026-08-18

No configuration changes in this release.

**v1.32352.0**

2026-08-17

| MDM key | Type | Description |
| - | - | - |
| [`claudeAiImport.exportEnabled`](/docs/third-party/claude-desktop/configuration#claudeaiimport) | `boolean` | New subfield: lets users export this computer's chats, Cowork tasks, and Code sessions from Settings > Import & export as a zip that another install can import; no effect unless `enabled` is `true` (default `false`). |
| [`allowedPluginMarketplaces[].manifestSha256`](/docs/third-party/claude-desktop/configuration#allowedpluginmarketplaces) | `string` | New subfield (beta): SHA-256 of the exact hosted `marketplace.json` a `url` marketplace may serve; required when `installationPreference` is `auto_install` or `required`, and a served manifest with any other digest is refused. |

**JSON (e.g. for non-MDM users or Bootstrap):**

```json theme={null}
{
  "claudeAiImport": {
    "exportEnabled": "<boolean>"
  },
  "plugins": {
    "marketplaces": [
      {
        "source": "url",
        "url": "<string>",
        "manifestSha256": "<string>",
        "credentialKind": "<anonymous|userGit|credentialHelper|inferenceCredential>"
      }
    ]
  }
}
```

**Changed:**

* **Breaking:** Managed-config URL settings now reject values that embed credentials (`https://user:password@host…`). Configurations that relied on this fail to load until the credentials are removed; use `bootstrapHeaders` / `bootstrapHeadersHelper` (available from 1.32885.1) to send authentication instead.
* `allowedPluginMarketplaces[].source` (beta) accepts a new `url` value: a hosted `marketplace.json` whose plugins are zip archives, fetched over HTTPS with no git on the device; set `url` to the manifest address (`repo`, `ref`, and `path` do not apply).
* `allowedPluginMarketplaces[].credentialKind` (beta) accepts a new `inferenceCredential` value, for `url` marketplaces on the inference gateway's own origin: fetches carry the same bearer credential the app already sends the gateway for inference.

**v1.30096.5**

2026-08-14

No configuration changes in this release.

**v1.30096.1**

2026-08-13

| MDM key | Type | Description |
| - | - | - |
| [`otlpAuthMode`](/docs/third-party/claude-desktop/configuration#otlpauthmode) | `enum` | Collector authentication |
| [`otlpHeadersHelper`](/docs/third-party/claude-desktop/configuration#otlpheadershelper) | `string` | OpenTelemetry headers helper script |
| [`inferenceGatewayOidc.resource`](/docs/third-party/claude-desktop/configuration#inferencegatewayoidc) | `string` | New subfield: RFC 8707 resource indicator sent on gateway sign-in and token refresh so the IdP audience-restricts the access token to the gateway; leave unset for Microsoft Entra ID. |

**JSON (e.g. for non-MDM users or Bootstrap):**

```json theme={null}
{
  "otlp": {
    "authMode": "<none|inference-credential>",
    "headersHelper": "<string>"
  },
  "inference": {
    "credential": {
      "oidc": {
        "resource": "<string>"
      }
    }
  }
}
```

**Changed:**

* `inferenceBedrockBaseUrl` and `inferenceVertexBaseUrl`: only affects users who entered the bootstrap server URL themselves (in Settings or a local config file). Those users are now asked once to allow a Bedrock or Vertex endpoint that server delivers (and again if it changes) before it takes effect, the same `trustBootstrapDelivery` consent prompt `inferenceGatewayBaseUrl` already shows; the provider's default endpoint is used until they allow it. Managed deployments (bootstrap URL set by device management, or `trustBootstrapDelivery: true`) see no change.

**v1.28929.0**

2026-08-11

| MDM key | Type | Description |
| - | - | - |
| [`modelPrefer1mContext`](/docs/third-party/claude-desktop/configuration#modelprefer1mcontext) | `boolean` | Default to 1M context |
| [`claudeAiImport.enabled`](/docs/third-party/claude-desktop/configuration#claudeaiimport) | `boolean` | New subfield: turns history import on; the banner and import actions stay off until set to `true` (default `false`). |
| [`claudeAiImport.bannerBehavior`](/docs/third-party/claude-desktop/configuration#claudeaiimport) | `enum` | New subfield: when the import banner appears: `off` (default), `detect`, or `show`. |

**JSON (e.g. for non-MDM users or Bootstrap):**

```json theme={null}
{
  "models": {
    "prefer1mContext": "<boolean>"
  },
  "claudeAiImport": {
    "enabled": "<boolean>",
    "bannerBehavior": "<off|detect|show>"
  }
}
```

**Changed:**

* `inferenceGatewayBaseUrl` delivered by a bootstrap server now goes through the `trustBootstrapDelivery` consent prompt: unless the bootstrap URL came from device management or `trustBootstrapDelivery` is `true`, each user is asked once to allow the address, and again if it changes, before it takes effect.

**v1.26832.0**

2026-08-06

| MDM key | Type | Description |
| - | - | - |
| [`updateViaUpdatesHost`](/docs/third-party/claude-desktop/configuration#updateviaupdateshost) | `boolean` | Check for updates on releases.claude.com |
| [`allowedWorkspaceFolders[].mode`](/docs/third-party/claude-desktop/configuration#allowedworkspacefolders) | `enum` | New subfield: `ro` makes the folder read-only in Cowork; Code enforces file tools only. |

**JSON (e.g. for non-MDM users or Bootstrap):**

```json theme={null}
{
  "autoUpdate": {
    "viaUpdatesHost": "<boolean>"
  }
}
```

`trustBootstrapLocalExec` was renamed to `trustBootstrapDelivery`; the previous name is still accepted.

**v1.25927.0**

2026-08-04

| MDM key | Type | Description |
| - | - | - |
| [`inferenceGatewayOidcAuthFlow`](/docs/third-party/claude-desktop/configuration#inferencegatewayoidcauthflow) | `enum` | Gateway sign-in flow |
| [`inferenceVertexWorkforceAuthFlow`](/docs/third-party/claude-desktop/configuration#inferencevertexworkforceauthflow) | `enum` | Workforce Identity sign-in flow |
| [`trustBootstrapLocalExec`](/docs/third-party/claude-desktop/configuration#trustbootstrapdelivery) | `boolean` | Trust bootstrap-delivered local commands |
| [`skillCreationEnabled`](/docs/third-party/claude-desktop/configuration#skillcreationenabled) | `boolean` | Allow user-created skills |

**JSON (e.g. for non-MDM users or Bootstrap):**

```json theme={null}
{
  "inference": {
    "credential": {
      "authFlow": "<browser|broker>"
    }
  },
  "bootstrap": {
    "trustBootstrapLocalExec": "<boolean>"
  },
  "workspace": {
    "skillCreationEnabled": "<boolean>"
  }
}
```

**Changed:**

* `claudeAiImport`, `deploymentDisplayName`, and `deploymentDisplaySubtitle` now accept values from MDM and a local configuration file as well as a bootstrap server, and `disableDeepLinkRegistration`, `microsoftAuthBroker`, `userContentRendererUrl`, `inferenceFoundryTenantId`, `inferenceFoundryClientId`, `inferenceCredentialHelper` (with its TTL, timeout, and silent-refresh keys), `inferenceBedrockProfile`, `inferenceBedrockAwsDir`, `inferenceBedrockAwsCliPath`, and `inferenceVertexCredentialsFile` can now be delivered by a bootstrap server. The keys that name a local executable go through the `trustBootstrapLocalExec` consent prompt.
* `managedMcpServers` gains a built-in `github` server: set `server` to `github` and supply your own GitHub OAuth app client ID with the device flow enabled. The new `host`, `toolsets`, and `readOnly` subfields point the connector at a GitHub Enterprise Server instance, choose which toolsets load, and offer read tools only.
* `managedMcpServers[].oauth.authFlow` is a new subfield that lets a managed connector sign in through the operating system's Microsoft Entra account broker on Windows and macOS, so Conditional Access policies that require a managed device no longer block it. Devices without a broker keep using browser sign-in.
* `enduserAttribution` is renamed to the corrected spelling `endUserAttribution`. The previous spelling is still accepted and now records a configuration warning.
* `organizationPluginsUrl` is deprecated and removed from the configuration reference. The key is still honored, but organization plugins are better configured with `allowedPluginMarketplaces`.

**v1.24012.11**

2026-08-03

No configuration changes in this release.

**v1.24012.9**

2026-07-24

| MDM key | Type | Description |
| - | - | - |
| [`mcpPersistentAlwaysAllowEnabled`](/docs/third-party/claude-desktop/configuration#mcppersistentalwaysallowenabled) | `boolean` | Allow persistent tool approvals |

**JSON (e.g. for non-MDM users or Bootstrap):**

```json theme={null}
{
  "mcp": {
    "persistentAlwaysAllowEnabled": "<boolean>"
  }
}
```

**v1.24012.0**

2026-07-21

| MDM key | Type | Description |
| - | - | - |
| [`enduserAttribution`](/docs/third-party/claude-desktop/configuration#enduserattribution) | `boolean` | End-user attribution |
| [`userContentRendererUrl`](/docs/third-party/claude-desktop/configuration#usercontentrendererurl) | `string` | Artifact preview iframe origin |

**JSON (e.g. for non-MDM users or Bootstrap):**

```json theme={null}
{
  "deploymentDisplayName": "<string>",
  "deploymentDisplaySubtitle": "<string>",
  "enduserAttribution": "<boolean>",
  "userContentRendererUrl": "<string>"
}
```

**v1.22209.3**

2026-07-19

No configuration changes in this release.

**v1.22209.0**

2026-07-16

| MDM key | Type | Description |
| - | - | - |
| [`otlpTracesEnabled`](/docs/third-party/claude-desktop/configuration#otlptracesenabled) | `boolean` | Export traces (beta) |

**JSON (e.g. for non-MDM users or Bootstrap):**

```json theme={null}
{
  "otlp": {
    "tracesEnabled": "<boolean>"
  }
}
```

**v1.21459.3**

2026-07-16

No configuration changes in this release.

**v1.21459.0**

2026-07-14

| MDM key | Type | Description |
| - | - | - |
| [`disableFeatureDiscovery`](/docs/third-party/claude-desktop/configuration#disablefeaturediscovery) | `boolean` | Hide feature announcements |
| [`inferenceModels[].prefer1m`](/docs/third-party/claude-desktop/configuration#inferencemodels) | `boolean` | New subfield: make the 1M-context variant the default picker selection when this model is the default entry. |
| [`managedMcpServers[].envHelper`](/docs/third-party/claude-desktop/configuration#managedmcpservers) | `string` | New subfield: helper executable that prints environment variables as JSON for a managed stdio server. |
| [`managedMcpServers[].envHelperTtlSec`](/docs/third-party/claude-desktop/configuration#managedmcpservers) | `integer` | New subfield: maximum age in seconds of a cached `envHelper` result (default 300). |
| [`managedMcpServers[].headersHelperRefreshBufferSec`](/docs/third-party/claude-desktop/configuration#managedmcpservers) | `integer` | New subfield: how many seconds before credential expiry the `headersHelper` re-runs (default 60). |
| [`toolSearchEnabled`](/docs/third-party/claude-desktop/configuration#toolsearchenabled) | `boolean` | Enable tool search |

**JSON (e.g. for non-MDM users or Bootstrap):**

```json theme={null}
{
  "featureDiscovery": {
    "disabled": "<boolean>"
  },
  "workspace": {
    "toolSearchEnabled": "<boolean>"
  }
}
```

**Changed:**

* `chatTabEnabled` and `chatAdvancedFileAnalysisEnabled` are no longer Beta: the Chat tab and advanced file analysis are generally available. Availability and defaults are unchanged, and both remain opt-in.
* `orgPluginSettings[].tools.permission` accepts a new `ask-session` value. In this release the value is accepted but behaves as `ask` (a prompt on every use); the once-per-session approval flow is not yet enabled.

**v1.20186.9**

2026-07-14

No configuration changes in this release.

**v1.20186.0**

2026-07-09

No configuration changes in this release.

**v1.19367.0**

2026-07-07

| MDM key | Type | Description |
| - | - | - |
| [`inferenceFoundryAuthFlow`](/docs/third-party/claude-desktop/configuration#inferencefoundryauthflow) | `enum` | Entra ID sign-in flow |
| [`microsoftAuthBroker`](/docs/third-party/claude-desktop/configuration#microsoftauthbroker) | `enum` | Microsoft 365 native sign-in broker |
| [`managedMcpServers[].startupTimeoutSec`](/docs/third-party/claude-desktop/configuration#managedmcpservers) | `integer` | New subfield: maximum wait in seconds for the server to start and list its tools. |

**JSON (e.g. for non-MDM users or Bootstrap):**

```json theme={null}
{
  "inference": {
    "credential": {
      "authFlow": "<device-code|browser>"
    }
  },
  "authentication": {
    "microsoftAuthBroker": "<auto|disabled>"
  }
}
```

**Changed:**

* `isDesktopExtensionEnabled` — default changed from `true` to `false`: Desktop Extensions (`.dxt`, `.mcpb`) no longer load unless explicitly enabled.
* `allowedPluginMarketplaces` (beta) — can now be delivered per-user through the bootstrap server; previously MDM-only.

**v1.18286.2**

2026-07-07

No configuration changes in this release.

**v1.18286.0**

2026-07-02

**Removed:**

* `disableDefaultPlugins` — third-party deployments always skip the default plugin marketplaces and standard deployments always include them, so the key no longer has an effect.

**v1.17377.2**

2026-07-01

No configuration changes in this release.

**v1.17377.1**

2026-06-30

| MDM key | Type | Description |
| - | - | - |
| [`allowedPluginMarketplaces`](/docs/third-party/claude-desktop/configuration#allowedpluginmarketplaces) | `object[]` | Admin-configured plugin marketplace git URLs appear under the Directory's Organization tab. (MDM-only; not settable via bootstrap JSON.) |
| [`inferenceVertexWorkforceOidc.omitOfflineAccess`](/docs/third-party/claude-desktop/configuration#inferencevertexworkforceoidc) | `boolean` | New subfield: omit `offline_access` from the OIDC scope request. |

**JSON (Non-MDM User, Bootstrap Remote):**

```json theme={null}
{
  "inference": {
    "credential": {
      "oidc": {
        "omitOfflineAccess": "<boolean>"
      }
    }
  }
}
```

**v1.15962.2**

2026-06-30

No configuration changes in this release.

**v1.15962.1**

2026-06-26

No configuration changes in this release.

**v1.15962.0**

2026-06-25

| MDM key | Type | Description |
| - | - | - |
| [`otlpContentCapture`](/docs/third-party/claude-desktop/configuration#otlpcontentcapture) | `enum[]` | Content capture categories |
| [`disableBundledSkills`](/docs/third-party/claude-desktop/configuration#disablebundledskills) | `boolean` | Disable bundled skills and workflows |
| [`managedMcpServers[].server`](/docs/third-party/claude-desktop/configuration#managedmcpservers) | `enum` | Gained `"websearch"` — managed web search (Brave, Tavily, Exa or custom) |

**JSON (Non-MDM User, Bootstrap Remote):**

```json theme={null}
{
  "otlp": {
    "contentCapture": [
      "<userPrompts|assistantResponses|toolDetails|toolContent|rawApiBodies>"
    ]
  },
  "workspace": {
    "disableBundledSkills": "<boolean>"
  },
  "mcp": {
    "managedServers": [
      {
        "name": "Web search",
        "server": "websearch",
        "provider": "<brave|tavily|exa|custom>",
        "headers": { "<header-name>": "<string>" },
        "customUrl": "<string, provider=custom only>"
      }
    ]
  }
}
```

**v1.15200.0**

2026-06-23

No configuration changes in this release.

**v1.14271.0**

2026-06-18

| MDM key | Type | Description |
| - | - | - |
| `chatAdvancedFileAnalysisEnabled` | `boolean` | Advanced file analysis |
| `inferenceSessionLifetimeSec` | `integer` | Sign-in session lifetime |

**JSON (Non-MDM User, Bootstrap Remote):**

```json theme={null}
{
  "chatSurface": {
    "advancedFileAnalysis": "<boolean>"
  },
  "inference": {
    "sessionLifetimeSec": "<integer>"
  }
}
```

**Deprecated:**

* `betaFeaturesEnabled` — Allow beta features (added and deprecated in this release)

**v1.13576.0**

2026-06-16

| MDM key | Type | Description |
| - | - | - |
| `chatTabEnabled` | `boolean` | Allow Chat tab |
| `inferenceBedrockAwsCliPath` | `string` | AWS CLI path |

**JSON (Non-MDM User, Bootstrap Remote):**

```json theme={null}
{
  "chatSurface": {
    "enabled": "<boolean>"
  },
  "inference": {
    "awsEnv": {
      "awsCliPath": "<string>"
    }
  }
}
```

**v1.12603.0**

2026-06-11

| MDM key | Type | Description |
| - | - | - |
| `inferenceVertexOAuthLoginHint` | `string` | Vertex OAuth login hint |

**JSON (Non-MDM User, Bootstrap Remote):**

```json theme={null}
{
  "inference": {
    "credential": {
      "loginHint": "<string>"
    }
  }
}
```

**v1.10628.0**

2026-06-02

| MDM key | Type | Description |
| - | - | - |
| `inferenceVertexWorkforceAudience` | `string` | Workforce Identity audience |
| `inferenceVertexWorkforceUserProject` | `string` | Workforce Identity billing project |
| `inferenceVertexWorkforceOidc` | `object` | Workforce Identity IdP (OIDC) |
| `organizationPluginsUrl` | `string` | Organization plugins endpoint |
| `autoModeEnabled` | `boolean` | Allow Auto mode |
| `inferenceCredentialHelperSilentRefreshEnabled` | `boolean` | Re-run helper for silent refresh |
| `bootstrapEnabled` | `boolean` | Use bootstrap config |
| `bootstrapUrl` | `string` | Bootstrap config URL |
| `bootstrapOidc` | `object` | Bootstrap OIDC parameters |

**JSON (Non-MDM User, Bootstrap Remote):**

```json theme={null}
{
  "inference": {
    "credential": {
      "audience": "<string>",
      "userProject": "<string>",
      "oidc": {
        "issuer": "<string>",
        "authorizationUrl": "<string>",
        "tokenUrl": "<string>",
        "clientId": "<string>",
        "scopes": "<string>",
        "redirectPort": "<integer>"
      },
      "silentRefreshEnabled": "<boolean>"
    }
  }
}
```

**v1.9659.0**

2026-05-27

| MDM key | Type | Description |
| - | - | - |
| `coworkTabEnabled` | `boolean` | Allow Cowork tab |

**JSON (Non-MDM User, Bootstrap Remote):**

```json theme={null}
{
  "coworkSurface": {
    "enabled": "<boolean>"
  }
}
```

**v1.9255.0**

2026-05-26

| MDM key | Type | Description |
| - | - | - |
| `otlpDesktopLogLevel` | `enum` | Desktop telemetry export level |
| `inferenceFoundryTenantId` | `string` | Entra ID tenant ID |
| `inferenceFoundryClientId` | `string` | Entra ID client ID |

**JSON (Non-MDM User, Bootstrap Remote):**

```json theme={null}
{
  "otlp": {
    "desktopLogLevel": "<off|error|warn|info|debug>"
  },
  "inference": {
    "credential": {
      "tenantId": "<string>",
      "clientId": "<string>"
    }
  }
}
```

**v1.8555.0**

2026-05-21

| MDM key | Type | Description |
| - | - | - |
| `inferenceCredentialKind` | `enum` | Credential kind |

**JSON (Non-MDM User, Bootstrap Remote):**

```json theme={null}
{
  "inference": {
    "credential": {
      "kind": "<static|helper-script|interactive|vendor-profile>"
    }
  }
}
```

**v1.8089.0**

2026-05-19

| MDM key | Type | Description |
| - | - | - |
| `inferenceAnthropicApiKey` | `string` | Claude API key |
| `inferenceCustomHeaders` | `object` | Custom inference headers (renamed from `inferenceGatewayHeaders`) |
| `modelDiscoveryEnabled` | `boolean` | Model discovery |
| `orgPluginSettings` | `object` | Organization plugin settings |
| `builtinToolPolicy` | `object` | Built-in tool policy |
| `inferenceCredentialHelperTimeoutSec` | `integer` | Credential helper timeout |

**JSON (Non-MDM User, Bootstrap Remote):**

```json theme={null}
{
  "inference": {
    "credential": {
      "apiKey": "<string>",
      "timeoutSec": "<integer>"
    },
    "customHeaders": "<object>"
  }
}
```

**v1.7196.0**

2026-05-12

| MDM key | Type | Description |
| - | - | - |
| `banner` | `object` | Organization banner |

**v1.6889.0**

2026-05-08

| MDM key | Type | Description |
| - | - | - |
| `disableDeepLinkRegistration` | `boolean` | Disable claude:// deep-link handling |
| `inferenceGatewayOidc` | `object` | Gateway SSO IdP (OIDC) |

**JSON (Non-MDM User, Bootstrap Remote):**

```json theme={null}
{
  "inference": {
    "credential": {
      "oidc": {
        "issuer": "<string>",
        "authorizationUrl": "<string>",
        "tokenUrl": "<string>",
        "clientId": "<string>",
        "scopes": "<string>",
        "redirectPort": "<integer>",
        "bearerTokenType": "<id_token|access_token>",
        "appendOfflineAccess": "<boolean>"
      }
    }
  }
}
```

**v1.6259.0**

2026-05-05

| MDM key | Type | Description |
| - | - | - |
| `inferenceBedrockSsoStartUrl` | `string` | AWS SSO start URL |
| `inferenceBedrockSsoRegion` | `string` | AWS SSO region |
| `inferenceBedrockSsoAccountId` | `string` | AWS SSO account ID |
| `inferenceBedrockSsoRoleName` | `string` | AWS SSO role name |

**JSON (Non-MDM User, Bootstrap Remote):**

```json theme={null}
{
  "inference": {
    "credential": {
      "ssoStartUrl": "<string>",
      "ssoRegion": "<string>",
      "ssoAccountId": "<string>",
      "ssoRoleName": "<string>"
    }
  }
}
```

**v1.5354.0**

2026-04-29

| MDM key | Type | Description |
| - | - | - |
| `otlpResourceAttributes` | `object` | OpenTelemetry resource attributes |

**JSON (Non-MDM User, Bootstrap Remote):**

```json theme={null}
{
  "otlp": {
    "resourceAttributes": "<object>"
  }
}
```

**v1.5186.0**

2026-04-28

| MDM key | Type | Description |
| - | - | - |
| `inferenceBedrockServiceTier` | `enum` | Bedrock service tier |

**JSON (Non-MDM User, Bootstrap Remote):**

```json theme={null}
{
  "inference": {
    "serviceTier": "<flex|priority>"
  }
}
```

**v1.3834.0**

2026-04-21

| MDM key | Type | Description |
| - | - | - |
| `disableDeploymentModeChooser` | `boolean` | Disable Claude.ai sign-in |

**v1.3036.0**

2026-04-16

| MDM key | Type | Description |
| - | - | - |
| `inferenceGatewayAuthScheme` | `enum` | Gateway auth scheme |

**JSON (Non-MDM User, Bootstrap Remote):**

```json theme={null}
{
  "inference": {
    "credential": {
      "authScheme": "<auto|x-api-key|bearer|sso>"
    }
  }
}
```

**Baseline**

| MDM key | Type | Description |
| - | - | - |
| `isDesktopExtensionEnabled` | `boolean` | Allow desktop extensions (renamed from `isDxtEnabled`) |
| `isDesktopExtensionSignatureRequired` | `boolean` | Require signed extensions (renamed from `isDxtSignatureRequired`) |
| `isLocalDevMcpEnabled` | `boolean` | Allow user-added MCP servers |
| `isClaudeCodeForDesktopEnabled` | `boolean` | Allow Claude Code tab |
| `coworkEgressAllowedHosts` | `array<string>` | Allowed egress hosts |
| `otlpEndpoint` | `string` | OpenTelemetry collector endpoint |
| `otlpProtocol` | `enum` | OpenTelemetry exporter protocol |
| `otlpHeaders` | `object` | OpenTelemetry exporter headers |
| `autoUpdaterEnforcementHours` | `integer` | Auto-update enforcement window |
| `disableAutoUpdates` | `boolean` | Block auto-updates |
| `inferenceProvider` | `enum` | Inference provider |
| `inferenceGatewayBaseUrl` | `string` | Gateway base URL |
| `inferenceGatewayApiKey` | `string` | Gateway API key |
| `inferenceVertexProjectId` | `string` | GCP project ID |
| `inferenceVertexRegion` | `string` | GCP region |
| `inferenceVertexCredentialsFile` | `string` | GCP credentials file path |
| `inferenceVertexOAuthClientId` | `string` | Vertex OAuth client ID |
| `inferenceVertexOAuthClientSecret` | `string` | Vertex OAuth client secret |
| `inferenceVertexOAuthScopes` | `string` | Vertex OAuth scopes |
| `inferenceVertexBaseUrl` | `string` | Vertex AI base URL |
| `inferenceBedrockRegion` | `string` | AWS region |
| `inferenceBedrockBearerToken` | `string` | AWS bearer token |
| `inferenceBedrockBaseUrl` | `string` | Bedrock base URL |
| `inferenceBedrockProfile` | `string` | AWS profile name |
| `inferenceBedrockAwsDir` | `string` | AWS config directory |
| `inferenceFoundryResource` | `string` | Azure AI Foundry resource name |
| `inferenceFoundryApiKey` | `string` | Azure AI Foundry API key |
| `inferenceModels` | `array<string\|object>` | Model list |
| `deploymentOrganizationUuid` | `string` | Organization UUID |
| `disableEssentialTelemetry` | `boolean` | Block essential telemetry |
| `disableNonessentialTelemetry` | `boolean` | Block nonessential telemetry |
| `disableNonessentialServices` | `boolean` | Block nonessential services |
| `managedMcpServers` | `array<object\|object\|object\|null>` | Managed MCP servers |
| `disabledBuiltinTools` | `array<string>` | Disabled built-in tools |
| `allowedWorkspaceFolders` | `array<string\|object>` | Allowed workspace folders |
| `inferenceCredentialHelper` | `string` | Helper script |
| `inferenceCredentialHelperTtlSec` | `integer` | Helper script TTL |
| `inferenceMaxTokensPerWindow` | `integer` | Max tokens per window |
| `inferenceTokenWindowHours` | `integer` | Token cap window |

**Deprecated:**

* `requireCoworkFullVmSandbox` — Require full VM sandbox