# Configuration implementation
Source: https://claude.com/docs/third-party/claude-desktop/configuration-format

Compare where Claude Desktop on 3P reads configuration in each kind of deployment, and write values for a profile, the registry, or the Linux file

In every kind of deployment, you configure Claude Desktop on third-party (3P) with the keys in the [configuration reference](/docs/third-party/claude-desktop/configuration). Where you set the keys, how the keys reach the app, and how you write their values differ between a device's own configuration and the Enterprise Admin Console.

> [!NOTE]
>
> To choose how configuration reaches your devices, see [Choose a configuration delivery model](/docs/third-party/claude-desktop/installation#choose-a-configuration-delivery-model).

## How configuration differs by deployment

Each kind of deployment stores and delivers the configuration differently.

| | [Configuration on the device](#configuration-on-the-device) | [Enterprise Admin Console](#configuration-from-the-enterprise-admin-console) |
| - | - | - |
| Where the configuration lives | In an MDM profile or registry policy, in the local configuration file, or on a bootstrap server that the device points to | In your organization's settings on claude.ai, which Anthropic hosts |
| How it reaches the app | The app reads it at launch, or fetches it from your bootstrap server | Each user signs in with their work account, and the app downloads the settings that apply to them |
| What an MDM profile does | Carries the full configuration, or the bootstrap keys | You don't need one. A profile on the device can still decide some settings, or keep the device off the console. See [What an MDM profile does alongside the Enterprise Admin Console](#what-an-mdm-profile-does-alongside-the-enterprise-admin-console) |
| How you write values | Strings in a macOS profile or the Windows registry. JSON in the Linux file or a bootstrap response | Fields on the console's pages, an imported file, or JSON in an Admin API request |
| Where to go next | [Deploy with MDM](/docs/third-party/claude-desktop/mdm), [Deploy with a bootstrap server](/docs/third-party/claude-desktop/bootstrap) | [Deploy with Enterprise Admin Console](/docs/third-party/claude-desktop/admin-console) |

## Configuration on the device

> [!TIP]
>
> Most settings are easier to configure in the [in-app configuration window](/docs/third-party/claude-desktop/in-app-configuration) (**Developer → Configure Third-Party Inference…**), which validates values, shows per-provider requirements, and exports directly to `.mobileconfig` or `.reg`. To write an MDM profile, registry policy, or bootstrap response yourself, start with [Where Claude Desktop reads configuration on a device](#where-claude-desktop-reads-configuration-on-a-device).

### Where Claude Desktop reads configuration on a device

Claude Desktop reads a managed location and a local location on each platform.

| Platform | Managed (MDM) location | Local (user) location |
| - | - | - |
| macOS | `/Library/Managed Preferences/com.anthropic.claudefordesktop.plist` (machine), `/Library/Managed Preferences/<user>/com.anthropic.claudefordesktop.plist` (user) | `~/Library/Application Support/Claude-3p/configLibrary/` |
| Windows | `HKLM\SOFTWARE\Policies\Claude` (machine), `HKCU\SOFTWARE\Policies\Claude` (user) | `%LOCALAPPDATA%\Claude-3p\configLibrary\` |
| Linux | `/etc/claude-desktop/managed-settings.json` | `~/.config/Claude-3p/configLibrary/` |

The local location is a directory: `_meta.json` records which saved configuration is applied, and each configuration is a `<id>.json` file alongside it. The in-app configuration window writes to this directory. Where the app can use the device's secure storage, API keys in these files are encrypted for the OS user account that saved them (see [Unreadable saved API keys](/docs/third-party/claude-desktop/data-storage#unreadable-saved-api-keys)). The app doesn't read an exported **JSON config** file from this directory. Load that file with **Import configuration…** in the configuration window.

### Which configuration source applies on a device

* **A managed source and a local file**: when a managed source sets any key other than [app-behavior keys](/docs/third-party/claude-desktop/mdm#update-keys-and-managed-precedence), the managed configuration takes effect and locally written values are ignored.
* **A managed source that sets only [app-behavior keys](/docs/third-party/claude-desktop/mdm#update-keys-and-managed-precedence)**: the configuration stays local and user-editable, except for the keys that Claude Desktop takes from the managed source alone.
* **A bootstrap response**: when a response is available, the response is the effective configuration. Where a profile sets only app-behavior keys, the app ignores the response's values for the keys that the app takes from the profile alone. A key that the server can set and your response omits is treated as unset, not inherited from the profile. In a response, the app ignores the keys that the [configuration reference](/docs/third-party/claude-desktop/configuration) labels **MDM only**, so set those keys in the profile or the local file.
* **Two macOS managed profiles**: put every key in the machine profile.
* **Two Windows policy hives**: the hives aren't merged. When machine policy is present under `HKLM\SOFTWARE\Policies\Claude`, the app ignores `HKCU\SOFTWARE\Policies\Claude` entirely.

[Deploy the configuration](/docs/third-party/claude-desktop/mdm#4-deploy-the-configuration) has the exact rules for managed sources. For a bootstrap response, see also [Keys that require user consent](/docs/third-party/claude-desktop/bootstrap#keys-that-require-user-consent) and [Origin pinning](/docs/third-party/claude-desktop/bootstrap#origin-pinning).

> [!NOTE]
>
> Claude Desktop on 3P reads the same managed-configuration sources as standard Claude Desktop but ignores keys scoped to standard deployments, except [`forceLoginOrgUUID`](/docs/cowork/hipaa-setup#what-each-claude-desktop-key-does), as described under [Keep a device on its managed profile](/docs/third-party/claude-desktop/admin-console-sign-in#keep-a-device-on-its-managed-profile).

### When a configuration change on a device takes effect

Configuration takes effect **at launch**, so fully quit and reopen the app after any change. A running app also notices a changed managed configuration at its next re-check ([`configRecheckIntervalMinutes`](/docs/third-party/claude-desktop/configuration#configrecheckintervalminutes), 10 minutes by default). For most settings, the app then prompts the user to restart, and requires the restart after [`relaunchEnforcementHours`](/docs/third-party/claude-desktop/configuration#relaunchenforcementhours) (24 hours by default). The re-check of a managed configuration requires Claude Desktop 1.46388.1 or later. The same re-check and restart window apply to a changed bootstrap response. See [How it works](/docs/third-party/claude-desktop/bootstrap#how-it-works) and [Availability](/docs/third-party/claude-desktop/bootstrap#availability).

### Value types in a profile or registry policy

In a plist or registry source, every value can be a **string**, even booleans and arrays. The app also reads a native boolean or integer (`<true/>`, `<false/>`, or `<integer>` in a profile, `REG_DWORD` in the registry), which is what its own export writes. [The Linux file](#the-linux-configuration-file) and a [bootstrap response](/docs/third-party/claude-desktop/bootstrap#response-schema) take JSON values. Each key's entry in the [configuration reference](/docs/third-party/claude-desktop/configuration) gives the key's type and the values or fields it accepts.

| Documented type | What to write | Example |
| - | - | - |
| string | Plain string | `vertex` |
| boolean | `"true"` or `"false"` (or `1` / `0`) | `"true"` |
| enum | One of the values the key's entry lists, as a plain string | `gateway` |
| integer | Decimal string | `"3600"` |
| number | Decimal string | `"0.85"` |
| string\[] (JSON) | JSON array **encoded as a string** | `["claude-sonnet-5","claude-opus-5"]` |
| enum\[] (JSON) | JSON array of values the key's entry lists, **encoded as a string** | `["userPrompts","toolDetails"]` |
| object: name → value (JSON) | JSON object mapping name to value, as a string | `{"X-Org-Id":"team1"}` |
| object (JSON) | JSON object with the fields the key's entry lists, as a string | see [`inferenceIdpOidc`](/docs/third-party/claude-desktop/configuration#inferenceidpoidc) |
| object\[] (JSON) | JSON array of objects, as a string | see [`managedMcpServers`](/docs/third-party/claude-desktop/configuration#managedmcpservers) |

> [!NOTE]
>
> Array- and object-typed keys such as `inferenceModels`, `inferenceGatewayOidc`, `managedMcpServers`, `allowedEgressHosts`, and `otlpHeaders` are single keys whose value is a whole JSON document. The portable encoding is a JSON string, which works on every platform. In a `.mobileconfig` that is a single `<string>` element containing `[...]` or `{...}`, and on Windows a `REG_SZ` value. A macOS profile may instead carry the value as a native `<array>` or `<dict>`, which the app reads as the equivalent JSON. Separate keys with dotted names, such as `inferenceGatewayOidc.clientId`, are never read.

On Windows, write registry values as `REG_SZ`, directly under the policy key rather than nested in a subkey (the app never reads subkeys). `REG_DWORD` is also accepted for boolean and integer keys and is read as its decimal value. Avoid `REG_EXPAND_SZ`: a value of that type makes the app treat machine policy as present, but the app can't read the value. The app doesn't read `REG_QWORD`, `REG_MULTI_SZ`, or `REG_BINARY` values, and a configuration key written as one of those value types counts as unset.

### The Linux configuration file

The managed source on Linux is a single JSON file, `/etc/claude-desktop/managed-settings.json`.

To use a configuration built in the [in-app configuration window](/docs/third-party/claude-desktop/in-app-configuration#apply-locally-or-export-for-a-fleet), click **Export**, choose **JSON config**, and save that file at this path without editing it. One exception is the setup of `sshHostProgramsPreinstalled`, whose keys go at their nested places in the export, as [its instructions](/docs/third-party/claude-desktop/ssh-hosts#turn-on-sshhostprogramspreinstalled) describe. Earlier versions of Claude Desktop reject the exported file, so update the device first.

To write the file yourself, put keys at the top level exactly as named in the [reference](/docs/third-party/claude-desktop/configuration), with no wrapper object and no nesting:

```json theme={null}
{
  "inferenceProvider": "gateway",
  "inferenceGatewayBaseUrl": "https://gateway.example.com",
  "inferenceGatewayApiKey": "sk-example",
  "inferenceCustomHeaders": { "X-Tenant-Id": "acme" }
}
```

Because the file is real JSON, array- and object-typed keys use native JSON values. String-encoded values are also accepted, so a profile generated for another platform can be reused.

The file is only honored when it can't be edited by the user it configures:

* `managed-settings.json` must be a regular file (not a symlink), owned by root, readable by the users it configures, and not group- or world-writable.
* `/etc/claude-desktop` itself must be a directory (not a symlink), owned by root, and not group- or world-writable.

A file that fails these checks is rejected: none of its settings are applied, the app still treats the device as managed, and local settings are also disabled until the file is fixed and the app is relaunched. The reason is logged to `main.log` in the app's logs directory, `~/.config/Claude/logs/` (or `~/.config/Claude-3p/logs/` once the app is running in 3P mode). Search the log for `managed-settings.json`. The same log names any key that fails schema validation.

There is no per-user managed location on Linux. Per-user configuration goes through the in-app configuration window, which writes to the local `configLibrary` directory listed under [Where Claude Desktop reads configuration on a device](#where-claude-desktop-reads-configuration-on-a-device).

## Configuration from the Enterprise Admin Console

From the [Enterprise Admin Console](/docs/third-party/claude-desktop/admin-console), administrators edit the configuration in a browser, and no MDM profile or bootstrap server is needed.

* **Where you edit it**: each field in the **Desktop 3P** section of **Organization settings** on [claude.ai](https://claude.ai) sets one of the documented configuration keys. A [permission policy](/docs/third-party/claude-desktop/admin-console#per-group-permission-policies) sets the settings that differ for one group of users. The console can't set keys that Anthropic fills in from your organization's settings, such as its name. For what else it can't set, see [Keep secrets out of the console](/docs/third-party/claude-desktop/admin-console#keep-secrets-out-of-the-console) and [Limitations](/docs/third-party/claude-desktop/admin-console#limitations).
* **How the app gets it**: the app downloads the configuration from `api.anthropic.com` at every launch, and can't connect to your inference provider until the download succeeds. [Configuration kept on devices](/docs/third-party/claude-desktop/admin-console-data#configuration-kept-on-devices) covers what each device keeps of the last download and applies until the new download succeeds.
* **How you write values**: enter each value in its field, [import a configuration file](/docs/third-party/claude-desktop/admin-console-migration#start-from-an-existing-configuration-file), or replace the whole configuration as one nested JSON document with the [Admin API](/docs/third-party/claude-desktop/admin-console-api). A value set in the console needs no approval from the user.
* **When a change takes effect**: see [Configuration updates](/docs/third-party/claude-desktop/admin-console#configuration-updates)

### What an MDM profile does alongside the Enterprise Admin Console

* **A key that [restricts the deployment mode](/docs/third-party/claude-desktop/mdm#restrict-a-device-to-one-deployment-mode)**: the app ignores the console. A device that already moved to the console's configuration stops using that configuration at its next launch.
* **Only [app-behavior keys](/docs/third-party/claude-desktop/mdm#update-keys-and-managed-precedence)**: the console's configuration applies, except for the keys that Claude Desktop takes from the profile alone.
* **Any key other than [app-behavior keys](/docs/third-party/claude-desktop/mdm#update-keys-and-managed-precedence)**: the device uses the profile's configuration until its user moves the device to the console's configuration by signing in, which requires Claude Desktop 2.37337.0 or later. After the move, the app takes only a few keys from the profile, even where the console leaves a setting unset.

[Which settings apply on a device with a managed profile](/docs/third-party/claude-desktop/admin-console-migration#which-settings-apply-on-a-device-with-a-managed-profile) lists the keys that the app takes from the profile, and [Keep a device on its managed profile](/docs/third-party/claude-desktop/admin-console-sign-in#keep-a-device-on-its-managed-profile) covers the keys that prevent or limit the move.