# Connect to Box
Source: https://claude.com/docs/third-party/claude-desktop/connectors-box

Give Claude access to your organization's Box content through Box's remote MCP server, with an OAuth client a Box admin creates and a client secret helper script on each device.

When Claude Desktop is deployed on third-party inference, Claude can work with your organization's Box content through Box's remote MCP server at `https://mcp.box.com`. The device talks to Box directly. No Box data or tokens pass through Anthropic's infrastructure.

What Claude reads becomes part of the conversation, which goes to your inference provider. See [Data handling by provider](/docs/third-party/claude-desktop/overview#data-handling-by-provider).

## How the connection works

Box's MCP server requires an OAuth client that a Box admin creates, and Box's token endpoint requires that client's secret. The Enterprise Admin Console stores client secrets only for Google Desktop-app clients, so for Box each device supplies the secret through a helper script, as described under [Where the client secret goes](/docs/third-party/claude-desktop/mcp-sign-in#where-the-client-secret-goes). That page also explains each **OAuth** field.

## Set up the Box server

**1. Create the client in Box**

In the Box Admin Console, create integration credentials for the Box MCP server as described in Box's [remote MCP server guide](https://developer.box.com/guides/box-mcp/remote), with `http://127.0.0.1:53280/callback` as the redirect URI, and copy the generated client ID and client secret.

**2. Install the secret helper script on every device**

Write a script that prints the client secret as the JSON object `{"clientSecret": "…"}` and nothing else on stdout (the full contract is under [Where the client secret goes](/docs/third-party/claude-desktop/mcp-sign-in#where-the-client-secret-goes)). On macOS, save the script (for example at `/opt/corp/bin/box-mcp-secret`) and mark it executable:

```bash theme={null}
#!/bin/sh
printf '{"clientSecret":"%s"}' "YOUR_BOX_CLIENT_SECRET"
```

On Windows, save it as a `.cmd` file, for example `C:\Program Files\Corp\box-mcp-secret.cmd`:

```bat theme={null}
@echo off
echo {"clientSecret":"YOUR_BOX_CLIENT_SECRET"}
```

A secret written into the script is readable by anyone who can read the file. Where your devices have a secret store or vault CLI, have the script read the secret from there instead.

Distribute the script through your device management, in a folder that only administrators can change.

**3. Add the server in the Enterprise Admin Console**

In the Enterprise Admin Console ([claude.ai](https://claude.ai) → **Organization settings**), open the **Connectors** page under **Desktop 3P**. An entry holds one script path, so if your fleet has both macOS and Windows devices, add one entry for each operating system. Under **Managed MCP servers**, click **Add → Blank** and fill in each entry:

| Field | Value |
| - | - |
| **Name** | `Box`, or `Box-macOS` and `Box-Windows` for two entries |
| **Transport** | **Streamable HTTP** |
| **URL** | `https://mcp.box.com` |
| **OAuth** | **Bring your own client** |
| **Client ID** | The client ID from step 1 |
| **Client secret helper script** | The script's full path from step 2, for example `/opt/corp/bin/box-mcp-secret` on macOS or `C:\Program Files\Corp\box-mcp-secret.cmd` on Windows |
| **Authorization server** | `["https://api.box.com"]` |

Click **Save changes**. Users' apps pick up the new entry as described under [Configuration updates](/docs/third-party/claude-desktop/admin-console#configuration-updates). Devices need outbound HTTPS access to `mcp.box.com`, `account.box.com`, and `api.box.com`.

With two entries, use [per-group permission policies](/docs/third-party/claude-desktop/admin-console#per-group-permission-policies), so that the policy for the group of Windows users selects `Box-Windows` and the policy for the group of Mac users selects `Box-macOS`. Each policy also selects the other servers that its group needs. Put each user in the group for the operating system that they use, because a user in neither group, or in both, gets both entries.

If you manage configuration through MDM or a bootstrap server instead, the equivalent entry can carry the secret inline:

```json theme={null}
{
  "name": "Box",
  "transport": "http",
  "url": "https://mcp.box.com",
  "oauth": {
    "clientId": "YOUR_BOX_CLIENT_ID",
    "clientSecret": "YOUR_BOX_CLIENT_SECRET",
    "authorizationServer": ["https://api.box.com"]
  }
}
```

**4. Have users connect**

Each user opens **Plugins** in Claude Desktop, clicks **Add** next to the Box entry under **From your organization**, and signs in to Box in the browser.