# Connect to GitHub
Source: https://claude.com/docs/third-party/claude-desktop/connectors-github

Give Claude access to your organization's GitHub repositories, issues, and pull requests, either through GitHub's hosted MCP server or a server built into the desktop app.

When Claude Desktop is deployed on third-party inference, Claude can work with your organization's GitHub data (repositories, issues, pull requests, and more) through GitHub's open-source [github-mcp-server](https://github.com/github/github-mcp-server). With either the [remote connector](#remote-connector) or the [local connector](#local-connector), the device talks to GitHub; no GitHub data or tokens pass through Anthropic's infrastructure.

What Claude reads becomes part of the conversation, which goes to your inference provider. See [Data handling by provider](/docs/third-party/claude-desktop/overview#data-handling-by-provider).

## Choose a connector

Both connectors expose the same family of GitHub tools; they differ in where the server runs and how users authenticate.

| | Remote connector | Local connector |
| - | - | - |
| Where the server runs | GitHub's infrastructure | On the user's device, bundled in the app |
| Authentication | A personal access token you issue and distribute | OAuth device flow or, in Claude Desktop 20.10192.0 or later, the user's GitHub CLI sign-in; no tokens to issue or distribute |
| Credential handling | Token delivered through a headers helper script | User signs in; the token is acquired and stored encrypted on the device. With the GitHub CLI sign-in, GitHub CLI keeps the token. |
| GitHub Enterprise Server | Not available; github.com only | Supported; set `host` |
| Tool surface controls | Per-tool [`toolPolicy`](/docs/third-party/claude-desktop/configuration#managedmcpservers) | `toolsets`, `readOnly`, and per-tool [`toolPolicy`](/docs/third-party/claude-desktop/configuration#managedmcpservers) |

## Remote connector

GitHub hosts a copy of github-mcp-server on its own infrastructure. Claude Desktop on 3P connects to it as a standard remote [`managedMcpServers`](/docs/third-party/claude-desktop/configuration#managedmcpservers) entry, authenticated with a GitHub personal access token: the device connects to GitHub's endpoint, and the token travels only in the request headers from the user's device.

```json theme={null}
{
  "name": "GitHub",
  "url": "https://api.githubcopilot.com/mcp/",
  "transport": "http",
  "headersHelper": "/opt/org/bin/github-token"
}
```

Have the `headersHelper` executable print `{"Authorization": "Bearer GITHUB_PAT"}` to stdout, with the token in place of `GITHUB_PAT`. For where to install the helper and how to write its path on Windows, see [Short-lived credentials with a headers helper](/docs/third-party/claude-desktop/managed-mcp-servers#short-lived-credentials-with-a-headers-helper).

Use the helper to fetch a per-user fine-grained token from your secrets manager. If users share one token, every session acts as that one identity. Don't put the token in the entry's `headers` object, which is for values that aren't secret. To avoid issuing tokens, use the [local connector](#local-connector).

Check the endpoint URL, the supported authentication methods, and the token scopes your tools need against [GitHub's github-mcp-server documentation](https://github.com/github/github-mcp-server), which is the source of truth for the hosted server.

## Local connector

Claude Desktop includes a built-in copy of github-mcp-server and runs it as a local process when a `managedMcpServers` entry sets `server` to `github`. The server calls github.com, your GitHub Enterprise Cloud tenant on `ghe.com`, or your GitHub Enterprise Server instance, from the device. Behind a proxy, the server's calls go through the proxy that the app resolves for the host that serves the GitHub API. See [What is and is not routed](/docs/third-party/claude-desktop/network-proxy#what-is-and-is-not-routed).

### Set up the local connector

**1. Register a GitHub OAuth app**

In Claude Desktop 20.10192.0 or later, you can skip this step and leave `clientId` out of the entry. Users then connect with [their GitHub CLI sign-in](#sign-in-with-github-cli). Update your devices first, because an earlier version doesn't load an entry without `clientId`. Register an app in these cases:

* **You want to limit the token's access**: without an app, Claude gets all the access that the user's GitHub CLI sign-in has, within the entry's `toolsets`, `readOnly`, and `toolPolicy`
* **You want to approve or audit Claude's access separately in GitHub**: without an app, GitHub sees Claude's requests as requests from GitHub CLI
* **Your GitHub Enterprise Server address has a port**: GitHub CLI can't sign in there

In your GitHub organization, open **Settings → Developer settings → OAuth Apps → New OAuth App** and register an app for Claude Desktop:

1. Set **Application name** and **Homepage URL** to values your users will recognize on the authorization screen.
2. Enter any valid URL as the **Authorization callback URL**. The device flow does not use a redirect, but GitHub requires the field.
3. After registering, select **Enable Device Flow** on the app's settings page and save. Sign-in fails without it.
4. Note the app's **Client ID**. Do not create a client secret; the device flow does not use one, and Claude Desktop never asks for it.

A GitHub App works in place of an OAuth app: put its client ID in the entry's `clientId` field. Its permissions come from the app registration itself (the entry's `scope` field is ignored), and it must be installed where users need access.

**2. Add the managed entry**

In the Claude Desktop [in-app configuration window](/docs/third-party/claude-desktop/in-app-configuration), open **Connectors**, select **Add server**, and choose **GitHub** under **Built-in servers**. Enter the client ID from step 1, if you registered an app, select **Test this connection** to verify that the bundled server starts and lists its tools, and select **Save Changes**.

If you manage configuration through JSON or a plist directly, add an entry to [`managedMcpServers`](/docs/third-party/claude-desktop/configuration#managedmcpservers) with the `server` field set to `github`:

```json theme={null}
{
  "name": "GitHub",
  "server": "github",
  "clientId": "OAUTH_APP_CLIENT_ID_FROM_STEP_1"
}
```

| Field | Required | Description |
| - | - | - |
| `name` | Yes | Unique display name, shown to users in connector settings. |
| `server` | Yes | Must be `github`. |
| `clientId` | No | The client ID of the OAuth app (or GitHub App) from step 1. Required before Claude Desktop 20.10192.0. |
| `host` | No | Base URL of your GitHub Enterprise Server instance, for example `https://github.example.com`, or of your GitHub Enterprise Cloud tenant on `ghe.com`, for example `https://<tenant>.ghe.com`. Leave unset for github.com. HTTPS is required. An address with a port requires `clientId`. |
| `scope` | No | Space-separated OAuth scopes to request at sign-in, for example `repo read:org`. Defaults to `repo read:org read:user`. Ignored for GitHub Apps. Requires `clientId`. |
| `toolsets` | No | Comma-separated [github-mcp-server toolsets](https://github.com/github/github-mcp-server) to enable, for example `context,repos,issues,pull_requests`. Defaults to the bundled server's default toolsets. |
| `readOnly` | No | `true` starts the server with read tools only; write tools are not registered at all. |
| `toolPolicy` | No | Per-tool approval locks, the same as for any managed server. See [`toolPolicy`](/docs/third-party/claude-desktop/configuration#managedmcpservers). |

In the in-app configuration window, the GitHub form offers the client ID, GitHub Enterprise Server URL, toolsets, and read-only fields; set `scope` through exported JSON or your device-management tool if you need a non-default scope set.

**3. Allow the required network hosts**

The server and the sign-in flow call GitHub from the device, so in addition to the [base egress hosts](/docs/third-party/claude-desktop/firewall), devices need outbound HTTPS access to:

| Host | Purpose |
| - | - |
| `github.com` | OAuth device-flow sign-in |
| `api.github.com` | GitHub API calls |

GitHub Enterprise Server deployments need access to the instance's own host instead. For a GitHub Enterprise Cloud tenant on `ghe.com`, devices need `<tenant>.ghe.com` and `api.<tenant>.ghe.com` instead. No egress to any Anthropic host is needed for GitHub data.

### How users sign in

If the entry has a `clientId`, Claude Desktop shows a short code the first time that a user opens the GitHub connector, and opens GitHub's device-authorization page in the system browser. The user enters the code, reviews the requested access, and approves it. The resulting token is stored encrypted on the device and reused until it is revoked or you change the entry's `name`, `host`, `clientId`, or `scope`; **Disconnect** in connector settings deletes it. If GitHub issues your app tokens that expire, Claude Desktop renews the token without a new sign-in.

#### Sign in with GitHub CLI

In Claude Desktop 20.10192.0 or later, users sign in with [GitHub CLI](https://cli.github.com/) (`gh`) if the entry has no `clientId`:

1. On the device, the user runs `gh auth login`. For a GitHub Enterprise Server instance or a tenant on `ghe.com`, the user adds `--hostname` and the host's name.
2. The user connects the GitHub connector in Claude Desktop.
3. Claude Desktop asks **Connect with your GitHub CLI sign-in?** and names the GitHub account. The user clicks **Connect**.

Claude Desktop saves the user's answer and the name of the account, and reads the token from GitHub CLI each time the connector starts. If GitHub CLI is later signed in to another account, the user connects again. After `gh auth logout`, a running connector keeps its access until the user clicks **Disconnect** or quits Claude Desktop.

### Control what Claude can do

These fields of the entry limit what Claude can do through the local connector, from the broadest to the most specific:

* **`readOnly`** removes every write tool from the server. Claude never sees them.
* **`toolsets`** selects which github-mcp-server tool groups are registered, so you can expose repositories and pull requests without, for example, the Actions tools.
* **`toolPolicy`** locks the [approval state per tool](#approvals-for-github-write-tools).

With a client ID, the default `repo` OAuth scope grants read and write access to repositories the user can reach, so pair a broad scope with `readOnly` or a restrictive `toolPolicy` rather than relying on the scope alone to keep sessions read-only. A narrower `scope` list, or a GitHub App with minimal permissions, limits what the token itself can do.

### Files from a repository in a project

In Claude Desktop 20.12914.0 or later, users can add files from a GitHub repository to a project, unless you set [`projectCoordinatorEnabled`](/docs/third-party/claude-desktop/configuration#projectcoordinatorenabled) to `true`. With the user's sign-in to this connector, Claude Desktop copies the files to the project's folder on the device. The user gets newer versions with **Sync now**. If the user's account can no longer open the repository, the user disconnects GitHub, or you block `get_file_contents`, Claude Desktop removes the copies the next time that the user opens the project's page or Claude works in the project. Copies that somebody edited stay. All copies also stay while the user's GitHub sign-in has expired or is revoked, while GitHub can't be reached, and while your GitHub IP allow list refuses the device, even if the user has lost access to the repository. Deleting the project deletes the copies.

To turn this off, set `get_file_contents` to `"blocked"` in the entry's `toolPolicy`, which also keeps Claude from reading files in repositories.

### Approvals for GitHub write tools

To decide when Claude asks before it calls one of the local connector's write tools, set `toolPolicy` in the entry:

* **No policy**: Claude asks the user before each call to a write tool outside Auto mode, and the prompt can offer [an approval for the rest of the task](/docs/third-party/claude-desktop/built-in-connectors#approvals-for-built-in-tools).
* **An `allow` for a narrower wildcard, such as `"issue_*"`**: the rule covers no write tool, so Claude goes on asking
* **An `allow` for `"*"`**: the rule doesn't cover seven irreversible tools: `merge_pull_request`, `push_files`, `create_or_update_file`, `delete_file`, `actions_run_trigger`, `pull_request_review_write`, and `delete_repository`. The user can still approve one of them for the rest of a task, unless you set the tool to `ask`.
* **An `allow` by exact name**: in Claude Desktop 19.28495.1 or later, an `allow` that names one of the seven exactly takes effect, by [the same rules as for the Microsoft 365 send tools](/docs/third-party/claude-desktop/connectors-m365-local-permissions#approvals-for-send-tools). Such an `allow` that you set earlier takes effect when a device updates, so to have Claude ask before every call, set the tool to `ask` before devices update.

In Claude Desktop 19.39161.1 or later, a task in Auto mode can call write tools without a prompt, including the irreversible ones. To keep the prompt, follow [Write tools in Auto mode](/docs/third-party/claude-desktop/built-in-connectors#write-tools-in-auto-mode) before devices update.