# Connect to Google Cloud
Source: https://claude.com/docs/third-party/claude-desktop/connectors-google-cloud

Give Claude access to BigQuery and Google's other remote MCP servers with an OAuth client from your own Google Cloud project, set up in the Enterprise Admin Console.

When Claude Desktop is deployed on third-party inference, Claude can work with your organization's BigQuery and other Google data through Google's remote MCP servers, for example the BigQuery server at `https://bigquery.googleapis.com/mcp`. The device talks to Google directly: users' Google tokens stay on the device, and no Google data passes through Anthropic's infrastructure.

What Claude reads becomes part of the conversation, which goes to your inference provider. See [Data handling by provider](/docs/third-party/claude-desktop/overview#data-handling-by-provider).

## How the connection works

Google's remote MCP servers don't support dynamic client registration, and Google's token endpoint requires the client secret even for a client of the **Desktop app** type. Google doesn't treat a Desktop-app client secret as confidential, so the Enterprise Admin Console stores it with the entry, as described under [Where the client secret goes](/docs/third-party/claude-desktop/mcp-sign-in#where-the-client-secret-goes). That page also explains each **OAuth** field.

## Set up the BigQuery server

**1. Prepare the Google Cloud project**

In the Google Cloud project that holds your BigQuery data, enable the BigQuery MCP server and grant each user the **MCP Tool User** role (`roles/mcp.toolUser`) together with the BigQuery roles their queries need. Google's [Use the BigQuery MCP server](https://docs.cloud.google.com/bigquery/docs/use-bigquery-mcp) guide covers both.

**2. Create a Desktop-app OAuth client in Google Cloud**

If the project has no OAuth consent screen, configure one first in the Google Cloud Console under **APIs & Services → OAuth consent screen**. Choose the **Internal** user type when all users are in your Google Workspace organization. With **External**, add every user as a test user while the app is in testing, or Google blocks their sign-in.

Then open **APIs & Services → Credentials**, choose **Create credentials → OAuth client ID**, and select **Desktop app** as the application type. When Google shows the new client, copy its **Client ID** (ends in `.apps.googleusercontent.com`) and **Client secret** (begins with `GOCSPX-`). You don't add redirect URIs, because Desktop-app clients accept loopback redirects automatically.

**3. Add the server in the Enterprise Admin Console**

In the Enterprise Admin Console ([claude.ai](https://claude.ai) → **Organization settings**), open the **Connectors** page under **Desktop 3P**. Under **Managed MCP servers**, click **Add → Blank** and fill in the entry:

| Field | Value |
| - | - |
| **Name** | `BigQuery` |
| **Transport** | **Streamable HTTP** |
| **URL** | `https://bigquery.googleapis.com/mcp` |
| **OAuth** | **Bring your own client** |
| **Client ID** | The client ID from step 2 |
| **Client secret** | The client secret from step 2 |
| **Authorization server** | `["https://accounts.google.com"]` |

![Managed MCP server entry named BigQuery in the Enterprise Admin Console, with Transport set to Streamable HTTP, the BigQuery MCP URL, OAuth set to Bring your own client, and the Client ID, Client secret, and Authorization server fields filled in.](https://mintcdn.com/claude-ai/l0HgWAJ4dDJ1-I-u/images/third-party/admin-console-managed-mcp-oauth.png?fit=max\&auto=format\&n=l0HgWAJ4dDJ1-I-u\&q=85\&s=efa91a216efb8f99c1e4aefc0ed5b16a)

A BigQuery entry on the Connectors page with OAuth set to Bring your own client.

Click **Save changes**. Users' apps pick up the new entry as described under [Configuration updates](/docs/third-party/claude-desktop/admin-console#configuration-updates). Devices need outbound HTTPS access to `bigquery.googleapis.com`, `accounts.google.com`, and `oauth2.googleapis.com`.

If you manage configuration through MDM or a bootstrap server instead, the equivalent [`managedMcpServers`](/docs/third-party/claude-desktop/configuration#managedmcpservers) entry is:

```json theme={null}
{
  "name": "BigQuery",
  "transport": "http",
  "url": "https://bigquery.googleapis.com/mcp",
  "oauth": {
    "clientId": "CLIENT_ID.apps.googleusercontent.com",
    "clientSecret": "GOCSPX-YOUR_CLIENT_SECRET",
    "authorizationServer": ["https://accounts.google.com"]
  }
}
```

**4. Have users connect**

Each user opens **Plugins** in Claude Desktop, clicks **Add** next to **BigQuery** under **From your organization**, and approves Google's consent screen in the browser. Claude Desktop asks Google for offline access automatically, so the token refreshes in the background without another sign-in.

## Other Google servers

Google's other remote MCP servers take the same **Client ID**, **Client secret**, and **Authorization server** values. For the [Google Workspace servers](https://developers.google.com/workspace/guides/configure-mcp-servers) (Gmail, Drive, Calendar, Docs, Sheets, Slides, and Chat), the linked Google guide lists each server's URL and prerequisites, such as the MCP services and APIs to enable in your Google Cloud project. On the OAuth client, also select **Use this client for an AI-powered agent**, under **Google Auth Platform > Clients** in the Google Cloud console. Otherwise, Google's Workspace servers refuse Claude's requests, even after the user signs in. Also check this on a client that you created earlier.

### Open Gmail attachments

With a `managedMcpServers` entry for Google's Gmail server, Claude can open and save an email's attachments, up to 12 MB each. Claude Desktop adds a tool for this to the server, `download_gmail_attachment`. Requires Claude Desktop 19.56994.0 or later.

* **Network**: allow devices outbound HTTPS access to `gmail.googleapis.com`, where Claude Desktop reads the attachment, as well as the server's own `gmailmcp.googleapis.com`.
* **Google Cloud project**: enable the Gmail API, as [Google's guide to its Workspace servers](https://developers.google.com/workspace/guides/configure-mcp-servers) describes.
* **Tool policy**: your [`toolPolicy`](/docs/third-party/claude-desktop/configuration#tool-permissions-for-managed-mcp-servers) rule for `get_message` applies to the download too. If `download_gmail_attachment` also has a rule, the stricter of the two rules applies to the download. If your policy sets `"*"` to `"blocked"` and allows tools by name, allow both `get_message` and `download_gmail_attachment`.

### Send files to Gmail and Google Drive

In Claude Desktop 20.10192.0 or later, Claude can attach files to emails and drafts in Gmail, and upload files to Google Drive. Set [`mcpFileUploadsEnabled`](/docs/third-party/claude-desktop/configuration#mcpfileuploadsenabled) to `true`, which also lets Claude send files to your other managed servers. For size limits and approvals, see [Exchange files with managed servers](/docs/third-party/claude-desktop/managed-mcp-servers#exchange-files-with-managed-servers).

## Troubleshoot sign-in errors

These messages appear in `main.log` in the [logs directory](/docs/third-party/claude-desktop/data-storage#where-data-lives) on the user's device.

| Message | Cause | Fix |
| - | - | - |
| `client_secret is missing` after the browser sign-in succeeds | The entry has no **Client secret** | Enter the secret of the client named in **Client ID**, with **Authorization server** set to `["https://accounts.google.com"]` |
| `invalid_client` | The secret doesn't belong to the client named in **Client ID**, or was deleted in Google Cloud | In **APIs & Services → Credentials**, add a new secret to that client and update **Client secret** in the server's entry. Users then sign in to the server again on the **Plugins** page |