# Connect to Microsoft 365
Source: https://claude.com/docs/third-party/claude-desktop/connectors-m365

Give Claude access to your organization's Outlook, OneDrive, SharePoint, and Teams data through a connector you register in your own Microsoft Entra tenant.

> [!NOTE]
>
> The remote connector is hosted by Anthropic. Data in transit passes through Anthropic's infrastructure, which is based in the United States. Anthropic does not collect or store any data that transits through the server. To keep all Microsoft 365 traffic between the user's device and Microsoft instead, use the [local connector](#local-connector).
>
> What Claude reads becomes part of the conversation, which goes to your inference provider. See [Data handling by provider](/docs/third-party/claude-desktop/overview#data-handling-by-provider).

When Claude Desktop is deployed on third-party inference, Claude can read your organization's Microsoft 365 data (Outlook mail and calendar, OneDrive, SharePoint, and Teams) through a connector registered in your own Microsoft Entra tenant. Two connectors are available: a [remote connector](#remote-connector) hosted by Anthropic, and a [local connector](#local-connector) built into the desktop app.

![Diagram of two data paths. With the remote connector, Claude Desktop on the user's device calls a connector service in Anthropic's infrastructure, and that service calls Microsoft 365. With the local connector, Claude Desktop calls Microsoft 365 directly from the device.](https://mintcdn.com/claude-ai/b1TtG5z6RSJKgCt_/images/third-party/diagrams/m365-data-paths.svg?fit=max\&auto=format\&n=b1TtG5z6RSJKgCt_\&q=85\&s=83129311b6075d797cdfd85c69f0c470)

## Choose a connector

Only the local connector works with SharePoint lists, sharing links, HTML pages on SharePoint sites, and OneNote. Write actions (sending mail, managing drafts and calendar events, working with files, and sending Teams messages) depend on the write scopes approved in Microsoft Entra.

| | Remote connector | Local connector |
| - | - | - |
| Microsoft 365 data path | Transits Anthropic's infrastructure (no storage) | Stays between the user's device and Microsoft |
| App registrations you own | One desktop client app, plus tenant consent to Anthropic's connector app | One dedicated public client app |
| Token exchange | On-behalf-of exchange in Anthropic's infrastructure | Tokens acquired and stored on the device |
| Allowlisting with Anthropic | Required (two to three business days) | Not needed |
| Device egress | `login.microsoftonline.com` and the connector host | `login.microsoftonline.com`, `graph.microsoft.com`, your tenant's SharePoint and OneDrive hosts, and `*.svc.ms` |
| Device-based Conditional Access | Not supported (the server-side exchange has no device identity) | Supported on managed Windows and Mac devices through brokered sign-in |
| Write actions | Available with [write scopes on the Anthropic connector app](/docs/third-party/claude-desktop/connectors-m365-remote#control-write-actions-on-the-remote-connector) | Available with [write scopes](/docs/third-party/claude-desktop/connectors-m365-local-permissions#grant-write-scopes) |
| US Government clouds | Separate connector deployment; contact your Anthropic representative | Built in; set `azureCloud` for GCC High and DoD |
| Blocking by Microsoft Purview sensitivity label | Follows the labels that a Claude Enterprise organization blocks for your tenant. The local connector's label list doesn't apply. See [Block files and email from Claude by sensitivity label](https://support.claude.com/en/articles/18549037) | [List the labels to block](/docs/third-party/claude-desktop/connectors-m365-local-permissions#block-content-by-sensitivity-label) in the connector's configuration |

## Remote connector

> [!NOTE]
>
> The hosted Microsoft 365 server has not been evaluated for HIPAA compliance. If your organization follows HIPAA compliance, use the [local connector](#local-connector) instead. Anthropic's [BAA](/docs/third-party/claude-desktop/overview#hipaa) doesn't cover Claude Desktop on Claude Platform on AWS or Claude Models on Google Cloud (Anthropic managed), even with HIPAA readiness enabled. Keep PHI out of sessions that use these providers.

To use the remote connector:

* [Set up the remote connector](/docs/third-party/claude-desktop/connectors-m365-remote#set-up-the-remote-connector), [allow its network hosts](/docs/third-party/claude-desktop/connectors-m365-remote#allow-the-required-network-hosts), and [have users sign in](/docs/third-party/claude-desktop/connectors-m365-remote#sign-in-as-a-user)
* [Control write actions](/docs/third-party/claude-desktop/connectors-m365-remote#control-write-actions-on-the-remote-connector) in Microsoft Entra or with `toolPolicy`
* Review [how the connector handles tokens](/docs/third-party/claude-desktop/connectors-m365-remote#how-the-connection-works)
* [Troubleshoot sign-in errors](/docs/third-party/claude-desktop/connectors-m365-remote#troubleshoot-sign-in-errors)

## Local connector

The local connector runs on each user's device. No Microsoft 365 data or tokens pass through Anthropic's infrastructure. What Claude reads becomes part of the conversation, which goes to your inference provider. See [Data handling by provider](/docs/third-party/claude-desktop/overview#data-handling-by-provider).

To use the local connector:

* [Set up the local connector](/docs/third-party/claude-desktop/connectors-m365-local#set-up-the-local-connector) with your `tenantId` and `clientId`
* Choose what Claude can [read](/docs/third-party/claude-desktop/connectors-m365-local-permissions#configure-scopes) and [write](/docs/third-party/claude-desktop/connectors-m365-local-permissions#grant-write-scopes) with `scope` and `toolPolicy`
* [Block content by sensitivity label](/docs/third-party/claude-desktop/connectors-m365-local-permissions#block-content-by-sensitivity-label) with `sensitivityLabels`
* Choose [how users sign in](/docs/third-party/claude-desktop/connectors-m365-local#how-users-sign-in) with `microsoftAuthBroker`
* Review [token storage and sign-out](/docs/third-party/claude-desktop/connectors-m365-local#token-storage-and-sign-out), including `continuousAccessEvaluation`
* [Audit tool calls](/docs/third-party/claude-desktop/connectors-m365-local#audit-local-connector-tool-calls)
* [Troubleshoot the local connector](/docs/third-party/claude-desktop/connectors-m365-local#troubleshoot-the-local-connector)