# Local Microsoft 365 connector
Source: https://claude.com/docs/third-party/claude-desktop/connectors-m365-local

Set up the Microsoft 365 connector built into Claude Desktop on 3P, which calls Microsoft directly from each user's device, and troubleshoot sign-in.

The local connector is a Microsoft 365 server that Claude Desktop runs as a local process on each user's device. The user signs in to Microsoft Entra on the device, and the server calls Microsoft Graph directly from the device. No Microsoft 365 data or tokens pass through Anthropic's infrastructure.

What Claude reads becomes part of the conversation, which goes to your inference provider. See [Data handling by provider](/docs/third-party/claude-desktop/overview#data-handling-by-provider).

The server is part of the app, so nothing else needs to be installed on the device, and it activates only from managed configuration; users cannot add it themselves. To compare the local and remote connectors, see [Choose a connector](/docs/third-party/claude-desktop/connectors-m365#choose-a-connector).

## Set up the local connector

**1. Register a public client app for local mode**

> [!WARNING]
>
> Do not reuse the desktop client app you registered for the remote connector. That app is consented only for the connector's own scope, so its tokens can reach nothing but the connector service. The local-mode app needs Microsoft Graph permissions directly, and adding those to the remote connector app's client ID would let any token issued for that client ID read Microsoft 365 data directly, tenant-wide. Register a separate app dedicated to local mode.

You can register the app with one command, which the Enterprise Admin Console shows, as does the in-app configuration window in Claude Desktop 20.24353.0 or later. Start the connector's entry as the next step describes, and set **Tenant ID**, **Access**, and **Azure cloud**. Then open **Create the Microsoft Entra app with a command** under **Client ID**, and run the command in Azure Cloud Shell (Bash) as a Microsoft Entra administrator. The command registers the app, approves its permissions for everyone in your organization, and prints the tenant ID and the client ID. You still need to apply the Conditional Access policy against device-code phishing that the following list describes.

To register the app without the command:

1. In **Entra admin center → App registrations → New registration**, set **Name** to `Claude Desktop M365 Local` (or your preferred name) and set **Supported account types** to *Accounts in this organizational directory only*.
2. Under **Authentication**, add the redirect URIs:
   * **For browser sign-in**: open the **Redirect URI configuration** tab and select **Add redirect URI** (on older versions of the portal, **+ Add a platform**). Choose the **Mobile and desktop applications** card (the Windows, UWP, and Console card, not the iOS / macOS card). Leave the suggested redirect URIs unchecked, enter `http://localhost` in the **Custom redirect URIs** box, and select **Configure**. During browser sign-in, Microsoft Entra redirects to a listener on the device itself, so the response never leaves the machine.
   * **For brokered sign-in on managed devices**: also add the broker redirect URI for each operating system that you deploy to, listed under [Register the Entra ID application](/docs/third-party/claude-desktop/entra-broker#register-the-entra-id-application). On the **Mobile and desktop applications** section that now appears, select **Edit** (on older versions of the portal, use the **Add URI** row), add the URI, and select **Save** at the top. Microsoft Entra may then display the `msauth` URI under a separate **iOS / macOS** section. That placement is expected.
3. Under **Authentication**, set **Allow public client flows** to **Yes**, and select **Save**. The control is on the **Settings** tab under **Web and SPA settings** (on older versions of the portal, under **Advanced settings**). With it set to No, brokered silent token acquisition fails with `AADSTS7000218`.

   To prevent device-code phishing, apply a tenant Conditional Access policy that blocks the device-code authentication flow. Scope the policy to All resources, not to this registration.
4. Under **API permissions → Add a permission → Microsoft Graph → Delegated permissions**, add the scopes the connector will request, then select **Grant admin consent for \{your organization}**. The [default scopes](/docs/third-party/claude-desktop/connectors-m365-local-permissions#configure-scopes) are `User.Read`, `Mail.Read`, `Mail.Read.Shared`, `Calendars.Read`, `Calendars.Read.Shared`, `Files.Read.All`, `Sites.Read.All`, `Chat.Read`, `OnlineMeetings.Read`, and `offline_access`.
5. Note the **Application (client) ID** and **Directory (tenant) ID** from the overview page.

**2. Configure Claude Desktop**

Add a server in the admin console or in the app:

* **[Enterprise Admin Console](/docs/third-party/claude-desktop/admin-console)**: go to **Organization settings > Desktop 3P > Connectors**. Under **Managed MCP servers**, select **Add**.
* **[In-app configuration window](/docs/third-party/claude-desktop/in-app-configuration)**: open **Connectors** and select **Add server**.

Choose **Microsoft 365** under **Built-in servers**, and enter these values:

| Field | Value |
| - | - |
| Tenant ID | Your Directory (tenant) ID |
| Client ID | The Application (client) ID from step 1 |
| Azure cloud | `global` (default), `us-gov-high`, or `us-gov-dod` |
| Access | Leave empty for standard read access, or list scopes explicitly (see [Configure scopes](/docs/third-party/claude-desktop/connectors-m365-local-permissions#configure-scopes)) |
| Sensitivity labels | Leave empty, or list the labels to block (see [Block content by sensitivity label](/docs/third-party/claude-desktop/connectors-m365-local-permissions#block-content-by-sensitivity-label)) |

In the admin console, select **Save changes**, which deploys the configuration. In the configuration window, select **Test this connection** to verify that the server starts and lists its tools, select **Save Changes**, then deploy the configuration through your device-management tool. In Claude Desktop 20.3155.0 or later, you can also select **Test permissions** in the configuration window and sign in to Microsoft. The test lists each permission that isn't approved yet, with the tools that can't work without it. In Claude Desktop 20.10192.0 or later, the test also works on a device that gets the entry from the Enterprise Admin Console or your device management. If you open Microsoft's approval page from the link in the test's result and then return to the window, the window checks the permissions again by itself.

If you manage configuration through JSON or a plist directly, add an entry to [`managedMcpServers`](/docs/third-party/claude-desktop/configuration#managedmcpservers) with the `server` field set to `microsoft365`:

```json theme={null}
{
  "name": "Microsoft 365",
  "server": "microsoft365",
  "tenantId": "DIRECTORY_TENANT_ID",
  "clientId": "APPLICATION_CLIENT_ID_FROM_STEP_1"
}
```

For the optional fields, see [Local connector fields](#local-connector-fields).

**3. Allow the required network hosts for local mode**

The local connector calls Microsoft directly from the device, so in addition to the [base egress hosts](/docs/third-party/claude-desktop/firewall), devices need outbound HTTPS access to:

| Host | Purpose |
| - | - |
| `login.microsoftonline.com` | Microsoft Entra sign-in |
| `graph.microsoft.com` | Microsoft Graph data APIs |
| Your tenant's SharePoint and OneDrive hosts | Downloads of OneDrive and SharePoint files |
| `*.svc.ms` | PDF versions of Office documents, such as Word and PowerPoint files |

For a PDF version, the connector follows a Microsoft Graph redirect to a host that Microsoft chooses. On a commercial tenant, that host is under `*.svc.ms`. Allow `*.svc.ms` on every cloud, because Microsoft lists `*.svc.ms` with the SharePoint and OneDrive endpoints for [commercial and GCC](https://learn.microsoft.com/en-us/microsoft-365/enterprise/urls-and-ip-address-ranges), [GCC High](https://learn.microsoft.com/en-us/microsoft-365/enterprise/microsoft-365-u-s-government-gcc-high-endpoints), and [DoD](https://learn.microsoft.com/en-us/microsoft-365/enterprise/microsoft-365-u-s-government-dod-endpoints) tenants.

GCC High and DoD deployments use `login.microsoftonline.us` and `graph.microsoft.us` (or `dod-graph.microsoft.us` for `us-gov-dod`) instead of `login.microsoftonline.com` and `graph.microsoft.com`, matching the `azureCloud` setting. For a Microsoft 365 GCC tenant, leave `azureCloud` at `global`. No egress to any Anthropic host is needed for Microsoft 365 data with the local connector.

### Local connector fields

The local connector's entry in `managedMcpServers` takes these fields:

| Field | Required | Description |
| - | - | - |
| `name` | Yes | Unique display name, shown to users in connector settings. |
| `server` | Yes | Must be `microsoft365`. An entry that mixes `server` with `url`, `transport`, or `command` is rejected. |
| `clientId` | Yes | The Application (client) ID of the local-mode app from [step 1](#set-up-the-local-connector). |
| `tenantId` | Yes | Your Directory (tenant) ID. |
| `azureCloud` | No | `global` (default), `us-gov-high`, or `us-gov-dod`. Selects the Microsoft Entra and Microsoft Graph hosts for GCC High and DoD. |
| `continuousAccessEvaluation` | No | `enabled` (default) or `disabled`. How long the connector's Microsoft Graph tokens live and how fast you can revoke them. See [Token lifetime and revocation](#token-lifetime-and-revocation). |
| `scope` | No | Space-separated delegated Graph scopes to request instead of the default read set. The app rejects an entry that has a `scopes` array, so write the scopes as one string. See [Configure scopes](/docs/third-party/claude-desktop/connectors-m365-local-permissions#configure-scopes). |
| `sensitivityLabels` | No | The Microsoft Purview sensitivity labels that the connector blocks. See [Block content by sensitivity label](/docs/third-party/claude-desktop/connectors-m365-local-permissions#block-content-by-sensitivity-label). |
| `toolPolicy` | No | Per-tool approval locks, the same as for any managed server. See [`toolPolicy`](/docs/third-party/claude-desktop/configuration#managedmcpservers). |

## How users sign in

After the configuration is deployed, the connector appears on the **Plugins** page in Claude Desktop, under **From your organization**. Sign-in starts when the user selects **Add** there.

On Windows and macOS, sign-in goes through the [OS identity broker](/docs/third-party/claude-desktop/entra-broker) when the device is set up for it. Brokered sign-in shows a system account picker, and its tokens carry the device identity claim that device-based Conditional Access policies (such as *Require compliant device*) evaluate.

When the broker is unavailable, sign-in opens the system browser instead. Device-based policies block a browser sign-in unless the [browser itself provides the device identity](/docs/third-party/claude-desktop/entra-broker#why-use-the-broker).

### Set up brokered sign-in

Make sure that each device meets the requirements under [Prepare devices](/docs/third-party/claude-desktop/entra-broker#prepare-devices), and that the local-mode app has the broker redirect URI for each operating system you deploy to, listed under [Register the Entra ID application](/docs/third-party/claude-desktop/entra-broker#register-the-entra-id-application). If the app registration also lists `msauth.com.anthropic.claudefordesktop.helper://auth`, remove that entry. Claude Desktop does not use it.

The [`microsoftAuthBroker`](/docs/third-party/claude-desktop/configuration#microsoftauthbroker) configuration key controls whether sign-in uses the broker or the browser:

* **`auto` (default)**: uses the broker where it is available and the browser otherwise.
* **`disabled`**: always uses the browser.
* **`required`**: makes sign-in fail when the broker is unavailable instead of opening the browser, so the refresh token stays held by the broker. Set `required` only after every device that receives the configuration is on Claude Desktop 1.49585.0 or later, because earlier versions read `required` as `disabled` and fall back to browser-only sign-in. Linux has no broker, so `required` is not supported there.

To have the sign-in use the work account already signed in to Windows, without the account picker, set [`microsoftAuthDefaultAccount`](/docs/third-party/claude-desktop/configuration#microsoftauthdefaultaccount) to `enabled`. See the key's reference entry for the requirements and the cases where users still get the picker.

### When brokered sign-in fails

With `microsoftAuthBroker` at `auto`, if a brokered attempt fails with an error that the broker cannot recover from, the connector falls back to the system browser and stays on the browser flow until Claude Desktop restarts. On tenants that require a compliant device, tool calls then fail with `AADSTS53003`, unless the browser itself carries the device identity. Fix the broker requirement that caused the fallback, then restart the app.

The connector's log file records a fallback as a `local_auth_broker_fallback` event. A user canceling the broker dialog doesn't trigger the fallback. Other cases differ by operating system:

* **On macOS**: the connector also falls back if the broker rejects the app's sign-in request. A fallback most often comes from a missing broker redirect URI or a missing Extensible SSO configuration profile.
* **On Windows**: a missing broker redirect URI does not trigger the fallback. The broker shows Entra error `AADSTS50011` in its own sign-in dialog, and closing that dialog counts as canceling, so every sign-in attempt ends at the same error until you register the broker redirect URI. Setting `microsoftAuthBroker` to `disabled` uses the browser instead, but device-based Conditional Access policies block those tokens unless the browser provides the device identity.

## Token storage and sign-out

The connector's Entra tokens are stored on the device, encrypted by Claude Desktop using the operating system's secure storage. Each configured entry has its own token store, and tokens persist across app restarts so users are not asked to sign in again each session.

Selecting **Disconnect** in the menu on the connector's row signs the user out and deletes its stored tokens. Where the user signed in through the broker, the device's work or school account itself is managed by the operating system and remains after Disconnect. In that case, to end the user's sign-in, remove the account in Windows Settings (**Accounts → Access work or school**) or macOS Company Portal, or revoke the user's sessions in Entra.

### Token lifetime and revocation

The entry's `continuousAccessEvaluation` field sets how long Microsoft Graph tokens live and how fast you can revoke them:

* **`enabled` (default)**: the connector requests Continuous Access Evaluation-capable Microsoft Graph tokens, which live up to about 28 hours. These tokens stop working within minutes after an administrator revokes the user's sessions or disables the account in Entra. Where your tenant enforces an IP named-location or Global Secure Access compliant-network Conditional Access policy, they also stop working when they are used from outside that network.
* **`disabled`**: the connector keeps standard one-hour tokens. Revocation takes effect once the current one-hour access token expires.

The field requires Claude Desktop 1.49585.0 or later. Earlier versions ignore the field and request standard one-hour tokens, so revocation takes effect once the current token expires.

A change to the field applies to tokens issued after the connector next starts, and users sign in again. Before Claude Desktop 4.29.0, users don't sign in again, and an already-issued token stays in use until it expires (select **Disconnect**, then **Connect**, to sign in again immediately).

## Audit local connector tool calls

Claude Desktop records each approved tool call to the local Microsoft 365 connector as a `builtin_m365_call` event, and sends it to your [OTLP collector](/docs/third-party/claude-desktop/telemetry-export) under the `service.name` value `claude-desktop`.

To receive the event, set [`otlpDesktopLogLevel`](/docs/third-party/claude-desktop/configuration#otlpdesktoploglevel) to `info` or `debug` (the default is `error`), then in your collector keep the log records whose body is `builtin_m365_call`. Each record identifies the user as described under [User attribution](/docs/third-party/claude-desktop/telemetry-export#user-attribution).

Whatever [`otlpContentCapture`](/docs/third-party/claude-desktop/telemetry-export#content-capture) is set to, the event carries the tool's name but not its arguments or the text of its result. The event's attributes include:

* **`m365_tool`**: the tool's name, such as `outlook_email_search`
* **`status`**: `ok`, `error`, or `cancelled`, or, when no tool ran, `user_disconnected` (the user isn't signed in to the connector) or `respawn_failed` (the app couldn't start or reach the connector)
* **`is_write`**: `false` when the app confirms that the tool only reads, otherwise `true`

Because `true` doesn't prove a write, compare `m365_tool` with the [read and search tools](/docs/third-party/claude-desktop/connectors-m365-local-permissions#read-and-search-tools), and count every other tool as a write.

A call that the user declines produces no `builtin_m365_call` event. It appears in the session's telemetry as a [`tool_decision`](/docs/cowork/monitoring#tool-decision-event) event with `decision` set to `reject`.

## Troubleshoot the local connector

The connector writes its sign-in and Microsoft Graph errors to its own log file in the Claude Desktop logs directory (`~/Library/Logs/Claude-3p/` on macOS, `%LOCALAPPDATA%\Claude-3p\logs\` on Windows, `~/.config/Claude-3p/logs/` on Linux), named `mcp-server-office365-builtin.log`. Configuration parsing and connection lifecycle messages appear in `main.log` in the same directory.

### Sign-in errors

Step numbers refer to [Set up the local connector](#set-up-the-local-connector).

| Symptom | Cause | Fix |
| - | - | - |
| Sign-in opens the browser on a managed device where the broker was expected | macOS: Company Portal is not installed, the SSO configuration profile is not deployed, or the broker redirect URI is not registered. Windows: the device is not Entra-joined or Entra-registered, or `microsoftAuthBroker` is set to `disabled` | Re-check the requirements under [Set up brokered sign-in](#set-up-brokered-sign-in) |
| "Couldn’t reach login.microsoftonline.com through your organization’s proxy" | The proxy that your `egressProxyPacUrl` script names for that host is unreachable, blocks the host, requires a sign-in, or presents a certificate that the connector doesn't trust | Correct the problem at the proxy, or [have the script bypass the proxy](/docs/third-party/claude-desktop/network-proxy#when-a-pinned-proxy-fails) |
| `AADSTS50011` redirect mismatch | The redirect URI named in the error message (`http://localhost` for browser sign-in, or the platform's broker redirect URI for brokered sign-in) is missing from the local-mode app registration, was entered with a different value, or was added under *Web* instead of *Mobile and desktop applications* | Add or correct that URI under *Mobile and desktop applications* (step 1.2) |
| `AADSTS900971` no reply address provided | The macOS broker redirect URI is not registered on the local-mode app | Register `msauth.com.anthropic.claudefordesktop://auth` as described in step 1.2 (after you save, it appears under the **iOS / macOS** section) |
| `AADSTS65001` admin consent required | Graph delegated permissions were not admin-consented | Re-check step 1.4 |
| `AADSTS53003` blocked by Conditional Access | A device-compliance policy is evaluating a sign-in that carries no device claim | Meet the brokered sign-in requirements for the platform, then restart Claude Desktop |
| `AADSTS7000218` request body must contain client_assertion or client_secret | **Allow public client flows** is set to No on the local-mode app registration, so brokered token requests are classified as confidential | Set **Allow public client flows** to **Yes** (step 1.3) |

### Connector and tool errors

If a sensitivity label list blocks too much or too little, see [Troubleshoot label blocking](/docs/third-party/claude-desktop/connectors-m365-local-permissions#troubleshoot-label-blocking).

| Symptom | Cause | Fix |
| - | - | - |
| Connector missing from settings | The entry was rejected during configuration parsing: an unrecognized scope name in `scope`, a missing `tenantId` or `clientId`, a [`sensitivityLabels` list](/docs/third-party/claude-desktop/connectors-m365-local-permissions#block-content-by-sensitivity-label) that isn't valid, or a `url`, `transport`, or `command` field mixed into the entry. If an entry with an invalid label list was the only entry in `managedMcpServers`, the app also blocks the tools of every plugin's MCP servers until you fix it. | Check the app's main log for a line naming the dropped entry |
| Tools return a permission error or Graph `403` | A scope the tool needs is not consented on the app registration, or is excluded by an explicit `scope` list | Add the scope in both places and grant admin consent |
| Claude can't read Word or PowerPoint files, but search, mail, calendar, and Teams work | A firewall or proxy blocks the host that serves the PDF version of the file | Allow `*.svc.ms`, which the network hosts step of [Set up the local connector](#set-up-the-local-connector) lists. If Claude still can't read the files, find the blocked host in the firewall's or proxy's log and allow that host. If you set `egressProxyPacUrl`, also see [When a pinned proxy fails](/docs/third-party/claude-desktop/network-proxy#when-a-pinned-proxy-fails). |
| Write tools are missing or fail | The matching write scope is not listed in the entry's `scope` field | Add the scope to the entry and consent it on the app registration (see [Grant write scopes](/docs/third-party/claude-desktop/connectors-m365-local-permissions#grant-write-scopes)) |