# Local Microsoft 365 connector permissions
Source: https://claude.com/docs/third-party/claude-desktop/connectors-m365-local-permissions

Choose what Claude can read and change through the local Microsoft 365 connector with Microsoft Graph scopes, tool approvals, and sensitivity labels.

You control what Claude can read and change through the [local Microsoft 365 connector](/docs/third-party/claude-desktop/connectors-m365-local) in the connector's `managedMcpServers` entry. You can [change the read scopes](#configure-scopes), [grant write scopes](#grant-write-scopes), and [block content by sensitivity label](#block-content-by-sensitivity-label).

> [!NOTE]
>
> For the remote connector, see [Control write actions on the remote connector](/docs/third-party/claude-desktop/connectors-m365-remote#control-write-actions-on-the-remote-connector).

## Configure scopes

With no `scope` field, the connector requests the standard read set at sign-in:

| Scope | Purpose |
| - | - |
| `User.Read` | Read the signed-in user's profile |
| `Mail.Read`, `Mail.Read.Shared` | Read mail in the user's and shared mailboxes |
| `Calendars.Read`, `Calendars.Read.Shared` | Read events in the user's and shared calendars, and find meeting times |
| `Files.Read.All` | Read files the user can access in OneDrive and SharePoint |
| `Sites.Read.All` | Read SharePoint site content the user can access |
| `Chat.Read` | Read Teams chat messages the user can access |
| `OnlineMeetings.Read` | Read the user's online meetings |
| `offline_access` | Refresh tokens without re-prompting |

To request a different set, list scopes in the entry's `scope` field (**Access** in the admin console and the in-app configuration window). The connector then requests exactly that list (plus `User.Read` and `offline_access`, which are always included), so to add [optional read scopes](#optional-read-scopes) or [write scopes](#grant-write-scopes), also list the standard scopes that you want to keep. Whatever you list must also be consented on the [app registration](/docs/third-party/claude-desktop/connectors-m365-local#set-up-the-local-connector). Keep the two lists in sync.

Once **Access** differs from the default scopes, the form shows the link **Approve in Microsoft Entra**, with which a Microsoft Entra administrator can consent to everything under **Access** at once. To send the link to that administrator, click **Copy link**. The admin console shows the link, and so does the in-app configuration window in Claude Desktop 20.10192.0 or later.

Check these before you add a scope:

* **Admin consent**: grant admin consent for `ChannelMessage.Read.All`, `OnlineMeetingTranscript.Read.All`, `User.Read.All`, or a OneNote scope in Microsoft Entra before you list it in `scope`. While the connector requests one of these scopes without consent, Microsoft Entra refuses the whole token request (`AADSTS65001`) instead of leaving that scope out.
* **Scope name**: the `scope` field accepts only scopes the connector can use. An entry containing an unrecognized scope name is rejected as a whole at configuration load, with an error in the app's main log listing the valid names, and the connector does not appear.
* **App version**: `User.Read.All` and the four OneNote scopes (`Notes.Read`, `Notes.Read.All`, `Notes.ReadWrite`, `Notes.ReadWrite.All`) require Claude Desktop 19.9903.0 or later. An earlier version rejects the whole entry, so add these scopes once every device has updated.

> [!NOTE]
>
> Narrowing or removing `scope` shrinks what the connector requests at the next sign-in, but it does not narrow the tokens that the registration can already obtain: Microsoft Entra issues tokens carrying every scope previously consented for the app, regardless of what is requested. To revoke access, go to **Enterprise applications** in the Microsoft Entra admin center, open the connector's app, and remove the consent under **Permissions**.

### Optional read scopes

These read scopes aren't in the standard set:

| Scope | Purpose |
| - | - |
| `ChannelMessage.Read.All` | Search Teams messages, including 1:1 and group chats, and list a channel's messages. Requires tenant-admin consent |
| `OnlineMeetingTranscript.Read.All` | Read meeting transcripts. Requires tenant-admin consent |
| `MailboxSettings.Read` | Read the user's mailbox time zone so that dates in requests follow the user's local time rather than UTC |
| `People.Read` | Search for people, which resolves a name to a user before starting a Teams chat. The results include each person's phone numbers, department, office, and company |
| `User.Read.All` | Add each person's manager to the results of a people search. Has no effect without `People.Read`. Requires tenant-admin consent |
| `Notes.Read` | List the OneNote notebooks, sections, and pages in the user's own OneDrive, and read a page |
| `Notes.Read.All` | List and read the OneNote notebooks of a team, a SharePoint site, or another user, where the user can open them |
| `Team.ReadBasic.All`, `Channel.ReadBasic.All` | List the user's teams and their channels, to find the IDs that the channel-message tools take |

Until `ChannelMessage.Read.All` is granted, Teams message search returns an error with an admin consent link, including for 1:1 and group chats. Claude can still list chats (`teams_list_chats`) and read their messages (`read_resource`) with `Chat.Read`. Until `OnlineMeetingTranscript.Read.All` is granted, transcript requests return a permission error.

Claude finds a OneNote page by its notebook, section, title, and date, because OneNote has no search over page text. OneNote isn't available where `azureCloud` is `us-gov-high` or `us-gov-dod`. If the entry has a [`sensitivityLabels` list](#block-content-by-sensitivity-label), the connector refuses every OneNote page.

### Read and search tools

The connector provides these read and search tools:

| Tool | What it does |
| - | - |
| `outlook_email_search` | Search Outlook mail |
| `outlook_calendar_search` | Search calendar events |
| `find_meeting_availability` | Find free meeting times |
| `outlook_find_available_time` | Find open time slots for a meeting between the user and specific participants |
| `chat_message_search` | Search Teams messages in 1:1 chats, group chats, and channels (needs `ChannelMessage.Read.All` as well as `Chat.Read`) |
| `sharepoint_search`, `sharepoint_folder_search` | Search SharePoint and OneDrive |
| `sharepoint_find_site` | Find a SharePoint site. Requires Claude Desktop 19.39161.0 or later |
| `sharepoint_get_lists`, `sharepoint_get_list_items` | Find the lists and the pages library of a SharePoint site, and read a list's items |
| `sharepoint_list_sharing_links` | List the sharing links that a file has: what each link allows, who it works for, and when it expires. The tool doesn't return a link's address |
| `onenote_list_notebooks`, `onenote_list_pages` | List OneNote notebooks with their sections, and the pages of a section (need `Notes.Read` or `Notes.Read.All`) |
| `read_resource` | Fetch a specific item, such as a message, event, file, or OneNote page |
| `teams_list_chats` | List the user's Teams chats and their members, to find a chat to read or post in |
| `get_me` | Return the signed-in user's own profile |
| `get_granted_scopes` | List the scopes that Microsoft Entra grants the connector for the signed-in user |
| `search_people` | Search for people by name or email address, with their contact details (needs `People.Read`) |
| `teams_list_teams`, `teams_list_channels` | List the user's teams and a team's channels (need `Team.ReadBasic.All` and `Channel.ReadBasic.All`) |
| `teams_list_channel_messages` | List a channel's messages, or the replies in one conversation (needs `ChannelMessage.Read.All`) |

## Grant write scopes

With only read scopes granted, the connector is read-only. To let Claude take actions in Microsoft 365, grant write scopes: add them to the entry's [`scope` field](#configure-scopes) and consent them on the [app registration](/docs/third-party/claude-desktop/connectors-m365-local#set-up-the-local-connector).

Each write tool appears only when its scope is in the entry's list, so granting a subset of the write scopes exposes a matching subset of the tools, and removing the write scopes from the list returns the connector to read-only.

| Scope | What it enables |
| - | - |
| `Mail.Send` | Send mail, send drafts, and forward mail |
| `Mail.ReadWrite` | Create, update, and delete drafts; trash, untrash, and delete messages; apply and remove categories on messages. In Claude Desktop 19.39161.0 or later, mark messages as read or unread |
| `Calendars.ReadWrite` | Create, update, delete, and respond to calendar events |
| `Files.ReadWrite.All` | Create, update, rename, move, copy, and delete files and folders the user can edit in OneDrive and SharePoint. Make a sharing link for a file. With `Sites.Read.All`, publish an HTML page on a SharePoint site and change the page later |
| `Sites.ReadWrite.All` | Create, update, and delete items in SharePoint lists |
| `Notes.ReadWrite`, `Notes.ReadWrite.All` | Create, update, and delete OneNote pages: `Notes.ReadWrite` in the user's own notebooks, and `Notes.ReadWrite.All` in the notebooks of a team, a SharePoint site, or another user |
| `MailboxSettings.ReadWrite` | Create and delete mail filters, manage categories, and configure automatic replies |
| `ChatMessage.Send` | Post messages in existing Teams chats |
| `ChannelMessage.Send` | Post and reply to messages in Teams channels |
| `Chat.Create` | Start 1:1 and group Teams chats |

Sending drafts and forwarding mail also require a mail read scope (one of `Mail.Read`, `Mail.ReadWrite`, or `Mail.Read.Shared`) for the pre-send checks; the standard read set already includes one.

By default, Claude asks the user before each call to a write tool outside Auto mode. In a Code session in bypass permissions mode, Claude Desktop 20.12914.0 or later calls every write tool except the eleven named below without asking. The prompt can offer [an approval that lasts](#approvals-that-last-for-write-tools), except for eleven tools: `outlook_delete_event`, `outlook_respond_to_event`, `outlook_set_vacation`, and the eight [send tools](#approvals-for-send-tools). Administrators can change a tool's approval state with [`toolPolicy`](/docs/third-party/claude-desktop/configuration#managedmcpservers).

In Claude Desktop 19.39161.1 or later, a task in Auto mode can call the other write tools without a prompt. In Claude Desktop 20.12914.0 or later, so can a Code session in Auto mode. New Code sessions start in Auto mode by default, even if you never set `autoModeEnabled`. Claude still asks the user before each call to one of the eleven tools, unless your `toolPolicy` allows the tool. To keep the prompt for another write tool, follow [Write tools in Auto mode](/docs/third-party/claude-desktop/built-in-connectors#write-tools-in-auto-mode) before devices update.

> [accordion] The write tools that can run without a prompt
>
> To keep the prompt for these 31 tools, set each one to `"ask"` in the entry's `toolPolicy`. Leave out each tool that you block, because `"ask"` under a tool's exact name overrides a `"blocked"` for `"*"` or a wildcard.
>
> * **Mail**: `outlook_batch_delete_messages`, `outlook_batch_modify_labels`, `outlook_create_draft`, `outlook_create_filter`, `outlook_create_label`, `outlook_create_reply_all_draft`, `outlook_create_reply_draft`, `outlook_delete_draft`, `outlook_delete_filter`, `outlook_delete_label`, `outlook_modify_labels`, `outlook_modify_thread_labels`, `outlook_trash_thread`, `outlook_untrash_thread`, `outlook_update_draft`, and `outlook_update_label`
> * **Files and lists**: `sharepoint_copy_item`, `sharepoint_create_folder`, `sharepoint_create_list_item`, `sharepoint_create_sharing_link`, `sharepoint_delete_item`, `sharepoint_delete_list_item`, `sharepoint_move_item`, `sharepoint_rename_item`, `sharepoint_update_file`, `sharepoint_update_list_item`, and `sharepoint_upload_file`
> * **OneNote and Teams**: `onenote_create_page`, `onenote_delete_page`, `onenote_update_page`, and `teams_create_chat`

### Approvals that last for write tools

In Claude Desktop 20.12914.0 or later, the user can approve a write tool other than the eleven for more than one call. What the prompt offers depends on where Claude calls the tool:

* **A task or a chat**: **Allow for this task** covers the tool for the rest of the task. **Allow for all tasks** also covers later tasks and, unless you set [`mcpScheduledTaskApprovalLifetimeDays`](/docs/third-party/claude-desktop/configuration#mcpscheduledtaskapprovallifetimedays), the runs of scheduled tasks in the Claude tab.
* **A Code session**: **Always allow** adds an allow rule for the tool to the user's Claude Code settings, so it covers every project. On an SSH host or in WSL, an approval covers only that session. In a scheduled task's run in the Code tab, an approval covers only that run, and an **Always allow** from another session doesn't count. In bypass permissions mode, Claude calls the tool with no prompt.

In Claude Desktop 20.24353.0 or later, **Always allow** on an SSH host can also [cover later sessions on that host](/docs/third-party/claude-desktop/code-keys#saved-approvals-for-mcp-tools), instead of only that session.

> [!WARNING]
>
> After such an approval, text that Claude reads, such as an email, can lead Claude to use the tool again with nobody asked. These tools include the ones that delete mail and files, create mail filters, and make sharing links. The approval stays when the user disconnects the connector or signs in with another account.

To limit these approvals, set one of these before devices update:

* **To have Claude ask before every call, in every mode**: set the tool to `"ask"` in [`toolPolicy`](/docs/third-party/claude-desktop/configuration#tool-permissions-for-managed-mcp-servers)
* **To limit an approval to one task or Code session**: set [`mcpWriteToolsAlwaysAllowEnabled`](/docs/third-party/claude-desktop/configuration#mcpwritetoolsalwaysallowenabled) or [`mcpPersistentAlwaysAllowEnabled`](/docs/third-party/claude-desktop/configuration#mcppersistentalwaysallowenabled) to `false`. Claude Desktop then doesn't use an **Always allow** that a user already gave in a Code session. If you set only `mcpWriteToolsAlwaysAllowEnabled` after devices update, scheduled tasks in the Claude tab still use each **Allow for all tasks** that a user already gave. Neither key adds a prompt in Auto mode or bypass permissions mode

In these cases, Claude still asks before every call in a Code session:

* The session is on an SSH host that runs a Claude Code version earlier than 2.1.301.
* Your `toolPolicy` allows the tool only by a wildcard such as `outlook_*`. In a task, the prompt then offers **Allow for this task** as the longest approval.

### Approvals for send tools

The send tools are `outlook_send_mail`, `outlook_send_draft`, `outlook_forward_mail`, `outlook_create_event`, `outlook_update_event`, `teams_send_chat_message`, `teams_send_channel_message`, `teams_reply_channel_message`.

In Claude Desktop 18.57950.1 or later, these rules decide whether an `allow` for a send tool takes effect:

* **An `allow` that names the tool exactly**: in the Claude tab, Claude calls the tool without asking the user. In Code, Claude's calls to the tool then go by the user's permission mode and approvals, as for a tool with no `toolPolicy` entry. The `allow` counts only if it comes from device management (on Windows, machine policy under `HKLM` and not user policy under `HKCU`), from a bootstrap server that device management names, or from the Enterprise Admin Console
* **An `allow` for `"*"` or for a wildcard such as `outlook_*`**: resolves to `ask` for the send tools, so each call needs approval

An `allow` that you set earlier takes effect when a device updates. To keep the approval on each call, set the tool to `ask` before devices update.

### Let Auto mode decide on sends and calendar changes

By default, Claude asks the user before each call to a [send tool](#approvals-for-send-tools), `outlook_delete_event`, `outlook_respond_to_event`, or `outlook_set_vacation`. To let Auto mode's safety classifier decide instead, set those tools to `allow`. What an `allow` does depends on where Claude calls the tool:

* **A task in Auto mode**: the classifier checks each of Claude's calls. A call that passes runs without a prompt, so Claude can send an email that nobody has read. A call that doesn't pass is refused. After the classifier refuses several calls in a row, Claude asks the user.
* **A task in Manual or Accept edits, and every [Chat](/docs/third-party/claude-desktop/chat) conversation**: Claude calls the tool with no prompt and no check by the classifier. This applies to every user who gets the entry.

> [!WARNING]
>
> Tasks offer Auto mode only if [`autoModeEnabled`](/docs/third-party/claude-desktop/configuration#automodeenabled) is `true`. If it isn't, an `allow` removes the prompt and nothing checks the calls. An `allow` also lets a [mod's own calls](/docs/third-party/claude-desktop/code-mods#tool-calls-that-a-mod-makes) to the tool run with no prompt and no check, in Auto mode too.

Allow the tools by name in the connector's entry. For the send tools, the `allow` counts only from [some configuration sources](#approvals-for-send-tools). List only the tools you want this for:

```json theme={null}
{
  "toolPolicy": {
    "outlook_send_mail": "allow",
    "outlook_send_draft": "allow",
    "outlook_forward_mail": "allow",
    "outlook_create_event": "allow",
    "outlook_update_event": "allow",
    "outlook_delete_event": "allow",
    "outlook_respond_to_event": "allow",
    "outlook_set_vacation": "allow",
    "teams_send_chat_message": "allow",
    "teams_send_channel_message": "allow",
    "teams_reply_channel_message": "allow"
  }
}
```

### Sharing links and SharePoint lists

A sharing link (`sharepoint_create_sharing_link`) works only for people in your organization, after they sign in. The link is view-only unless the user asks for an edit link. Microsoft 365 refuses a link that your tenant's or the site's sharing settings don't allow.

Claude Desktop 19.9903.0 adds write tools under scopes that your entry may already list: `sharepoint_create_sharing_link` under `Files.ReadWrite.All`, and `sharepoint_create_list_item`, `sharepoint_update_list_item`, and `sharepoint_delete_list_item` under `Sites.ReadWrite.All`. The tools appear when a device updates. If the entry's `toolPolicy` sets `"*"` to `"allow"`, Claude calls them without asking the user in the Claude tab. To keep a tool off, set it to `"blocked"` before devices update.

### HTML pages on SharePoint sites

In Claude Desktop 19.9903.0 or later, Claude publishes a page by saving the file in the site's pages library with `sharepoint_upload_file` or `sharepoint_update_file`. The site's owner may first have to allow HTML files in that library.

An `"allow"` for either tool, by name or by `"*"`, also lets Claude publish without asking. An `"allow"` that you set earlier has this effect when a device updates. To limit publishing, use `toolPolicy`:

* **To have Claude ask first**: set both tools to `"ask"`.
* **To stop publishing and keep saving files**: set `sharepoint_get_lists` to `"blocked"`, which also takes away the SharePoint list tools.

### Files saved from the device

In Claude Desktop 19.9903.0 or later, Claude can save a file of up to 7 MB from the device to SharePoint or OneDrive by giving `sharepoint_upload_file` or `sharepoint_update_file` the file's path. Claude Desktop then sends the file's content. Claude can name a file in the session's folders, and in a task also a file that the user attached. Claude can't send files this way in a [HIPAA-ready](https://support.claude.com/en/articles/13296973-hipaa-ready-enterprise-plans) organization on the [Enterprise Admin Console](/docs/third-party/claude-desktop/admin-console), or in Code sessions on an SSH host. Sending files from a Code session in WSL requires Claude Desktop 20.24353.0 or later.

Claude Desktop refuses to send this way a file whose name marks it as a credential file, such as `.env`, or a file that a `Read` deny rule covers. The check covers only this way of saving: Claude can still put content that it has read into the call.

If your `toolPolicy` sets one of the two tools to `"allow"`, Claude saves the file without asking the user in the Claude tab, and can replace a shared file with content that Claude hasn't read.

## Block content by sensitivity label

You can keep Claude from reading or changing content that carries certain Microsoft Purview sensitivity labels. You add the labels to the local connector's configuration. The connector then checks the label of a file or email before the connector gives the item to Claude or changes the item, and blocks the request if the label is on your list.

The connector blocks this content when it carries a listed label:

* **Files**: Word, Excel, PowerPoint, PDF, and MP4 files in SharePoint and OneDrive. The connector identifies the file type by its extension.
* **Email**: Outlook email, including drafts. When an email is blocked, so are its attachments.
* **Attachments**: a Word, Excel, PowerPoint, or PDF attachment that carries a listed label itself, even if its email doesn't. Attachments in the older `.doc`, `.xls`, and `.ppt` formats aren't checked for a label of their own.

Once you set a list, the connector also blocks all OneNote, Loop, and Whiteboard items, and any item it checks whose label it can't read, such as a password-encrypted file. Results of a file search or a whole-mailbox search also stop showing text excerpts.

With or without a list, the connector refuses to overwrite a Word, Excel, PowerPoint, PDF, or MP4 file that Microsoft reports as labeled, because replacing the content could remove the label.

### Set up the label list

Update Claude Desktop first. Files are checked starting with version 2.37337.1, and email starting with version 5.1231.0. Versions before 2.37337.1 ignore the list. Devices on the [`staggered` release channel](/docs/third-party/claude-desktop/updates#switch-to-a-slower-release-channel) get releases later.

> [!WARNING]
>
> If a [Claude apps gateway](https://code.claude.com/docs/en/claude-apps-gateway) serves your Claude Desktop settings, upgrade every gateway replica to Claude Code v2.1.321 or later before you add `sensitivityLabels`. An earlier gateway won't start if the field is there. In the gateway's policy, write `managedMcpServers` as a YAML list, not as one quoted string. If more than one policy has a Microsoft 365 entry, add the labels to each.

**1. Find the label GUIDs**

You list each label by its GUID, not its name. Connect to [Security & Compliance PowerShell](https://learn.microsoft.com/en-us/powershell/exchange/connect-to-scc-powershell) and run this command:

```powershell theme={null}
Get-Label | Format-Table DisplayName, Name, Guid
```

Listing a parent label doesn't block its sublabels, so list each sublabel you want blocked.

**2. Add the labels to the connector's entry**

In the [in-app configuration window](/docs/third-party/claude-desktop/in-app-configuration) or the [Enterprise Admin Console](/docs/third-party/claude-desktop/admin-console#what-you-can-configure), go to **Connectors** and open your Microsoft 365 server. Under **Sensitivity labels**, click **Add** for each label. Paste the GUID into **Label GUID**, and make sure that **Effect** is set to `block`.

If you write the JSON, plist, or registry value yourself, add `sensitivityLabels` inside the Microsoft 365 entry in `managedMcpServers`:

```json theme={null}
{
  "name": "Microsoft 365",
  "server": "microsoft365",
  "tenantId": "DIRECTORY_TENANT_ID",
  "clientId": "APPLICATION_CLIENT_ID",
  "sensitivityLabels": [
    { "labelId": "LABEL_GUID_1", "effect": "block" },
    { "labelId": "LABEL_GUID_2", "effect": "block" }
  ]
}
```

You can list up to 48 labels. With a label list, the entry's `tenantId` must be your tenant's GUID, not `common`, `organizations`, or `consumers`. If you have more than one local Microsoft 365 entry, add the list to each, because a list covers only its own entry.

**3. Test the list**

In Claude Desktop 20.24353.0 or later, the list takes effect at the app's [next check of the configuration](/docs/third-party/claude-desktop/bootstrap#when-configuration-changes-take-effect), without a restart. In earlier versions, the list takes effect when Claude Desktop restarts. On one device, ask Claude to read a file that carries a listed label and a file that doesn't. If the list works, Claude can't read the first file but can read the second. The connector's log is the file `mcp-server-office365-builtin.log` in [Claude Desktop's logs directory](/docs/third-party/claude-desktop/connectors-m365-local#troubleshoot-the-local-connector) on the device. That log also has a line with `"event":"local_label_policy_loaded"`, where `"labelCount"` is the number of labels you listed.

If the list isn't valid, the connector stays turned off until you fix it. If the list is in the wrong place or its field name is misspelled, nothing is blocked and managed devices show no error. In both cases, the file `main.log` in Claude Desktop's logs directory says what is wrong. See [Troubleshoot label blocking](#troubleshoot-label-blocking).

### What label blocking doesn't cover

The list doesn't block the following:

* **Other file types**: such as text files, images, and archives, whether they're in SharePoint or OneDrive or attached to an email that isn't blocked
* **Other Microsoft 365 content**: Teams messages, SharePoint site pages and list items, meeting transcripts, and calendar events. A calendar event isn't blocked even when its invitation is blocked as an email.
* **Quoted email**: a reply or forward that quotes a blocked email, unless it carries a listed label itself
* **Names**: Claude can still see file and attachment names in listings, the names of OneNote notebooks and sections, and file names and email headers, such as the subject and sender, in search results
* **Files inside a folder**: when Claude moves, copies, or deletes a folder, the files inside aren't checked
* **Other routes to Claude**: files users upload, folders on the device, and other connectors
* **The remote Microsoft 365 connector**: if a Claude Enterprise organization has connected your tenant, a remote connector entry follows the labels that organization blocks. See [Block files and email from Claude by sensitivity label](https://support.claude.com/en/articles/18549037)
* **Claude for Excel, PowerPoint, Word, and Outlook**: see [Block documents and email by sensitivity label](/docs/office-agents/sensitivity-labels)
* **Devices without a device-management profile**: the user can edit the configuration and remove the list

When enabled, Claude is restricted from reaching files with specific Purview labels, even if the user has access to them normally. Not all files or surfaces are covered, so this setting should not replace your organization's own access controls.

### Troubleshoot label blocking

To find the logs, or if the connector is missing from settings, see [Troubleshoot the local connector](/docs/third-party/claude-desktop/connectors-m365-local#troubleshoot-the-local-connector).

#### Claude reads content that carries a listed sensitivity label

Check for these causes:

* The list is inside `toolPolicy`, on another kind of entry, or under a misspelled field name
* The device runs an earlier Claude Desktop version
* Microsoft reported no label, or a different label, for the item

Look in `main.log` for a line that names the list's field as you spelled it. Then find the `read_sensitivity_labels_observed` line (files) or the `mail_sensitivity_label_checked` line (email) in the connector's log, and compare its `observedLabelIds` with your list. If a file shows no label, check that [sensitivity labels are enabled for SharePoint and OneDrive files](https://learn.microsoft.com/en-us/purview/sensitivity-labels-sharepoint-onedrive-files).

#### The connector blocks content that carries no listed sensitivity label

The connector couldn't read the item's label. Find the `read_blocked_by_sensitivity_label` line (files) or the `mail_blocked_by_sensitivity_label` line (email) in the connector's log. Its `code` names the cause.