# Remote Microsoft 365 connector
Source: https://claude.com/docs/third-party/claude-desktop/connectors-m365-remote

Set up the Microsoft 365 connector that Anthropic hosts for Claude Desktop on 3P, and control who can take write actions through it.

The remote connector gives Claude access to your organization's Outlook, OneDrive, SharePoint, and Teams data. To compare the remote and local connectors, see [Choose a connector](/docs/third-party/claude-desktop/connectors-m365#choose-a-connector).

> [!NOTE]
>
> The remote connector is hosted by Anthropic. Data in transit passes through Anthropic's infrastructure, which is based in the United States. Anthropic does not collect or store any data that transits through the server. To keep all Microsoft 365 traffic between the user's device and Microsoft instead, use the [local connector](/docs/third-party/claude-desktop/connectors-m365-local).
>
> What Claude reads becomes part of the conversation, which goes to your inference provider. See [Data handling by provider](/docs/third-party/claude-desktop/overview#data-handling-by-provider).
>
> The hosted Microsoft 365 server has not been evaluated for HIPAA compliance. If your organization follows HIPAA compliance, use the [local connector](/docs/third-party/claude-desktop/connectors-m365-local) instead. Anthropic's [BAA](/docs/third-party/claude-desktop/overview#hipaa) doesn't cover Claude Desktop on Claude Platform on AWS or Claude Models on Google Cloud (Anthropic managed), even with HIPAA readiness enabled. Keep PHI out of sessions that use these providers.

## Set up the remote connector

Setup requires a Global Administrator or Cloud Application Administrator in your Entra tenant.

**1. Consent the Anthropic connector app into your tenant**

A tenant administrator must consent to Anthropic's multi-tenant connector app once for the organization. This creates a service principal in your tenant; no secret is exchanged.

Open the following URL after replacing `YOUR_TENANT_ID` with the Directory (tenant) ID shown in **Entra admin center → Overview**.

```text theme={null}
https://login.microsoftonline.com/YOUR_TENANT_ID/adminconsent?client_id=07c030f6-5743-41b7-ba00-0a6e85f37c17
```

The consent screen lists the delegated Microsoft Graph permissions the connector requests. The read permissions include:

| Scope | Purpose |
| - | - |
| `User.Read` | Read the signed-in user's profile |
| `Mail.Read`, `Mail.Read.Shared` | Read mail in the user's and shared mailboxes |
| `Calendars.Read`, `Calendars.Read.Shared` | Read events in the user's and shared calendars |
| `Files.Read.All` | Read files the user can access in OneDrive and SharePoint |
| `Sites.Read.All` | Read SharePoint site content the user can access |
| `Chat.Read`, `ChatMessage.Read` | Read Teams chat messages the user can access |
| `offline_access` | Allow the desktop to refresh its token without re-prompting |

The screen also lists the write permissions, such as `Mail.Send` and `Files.ReadWrite.All`. Accepting approves the whole list for every user in your tenant, which makes write actions available to every remote connector user. To keep the connector read-only or limit write actions to specific users, accept, then revoke the write scopes before you deploy the configuration in step 4. See [Control write actions on the remote connector](#control-write-actions-on-the-remote-connector).

Review the permissions and select **Accept**.

> [!NOTE]
>
> FedRAMP and GovCloud deployments use a different connector app ID and a
> different connector service hostname. Contact your Anthropic representative
> for the app ID to use in this URL and in the scope string in step 4, and for
> the connector URL to use in step 4.

**2. Register a desktop client app in your tenant**

Create the public client that Claude Desktop will sign in as. It uses PKCE and needs no secret.

1. In **Entra admin center → App registrations → New registration**, set **Name** to `Claude Desktop` (or your preferred name), set **Supported account types** to *Accounts in this organizational directory only*, and add a **Redirect URI** of platform *Mobile and desktop applications* with the value `http://127.0.0.1/callback`.
2. Select **Register**, then note the **Application (client) ID** and **Directory (tenant) ID** shown on the overview page.
3. Under **API permissions → Add a permission → APIs my organization uses**, search for `Anthropic` (or paste the connector app ID from step 1), select **Delegated permissions → access_as_user**, then **Add permissions**.
4. Select **Grant admin consent for \{your organization}**.

**3. Send Anthropic your IDs**

Anthropic maintains an allowlist of tenant and client IDs that may call the connector service. Email your Anthropic representative, or open a support ticket, with your Directory (tenant) ID and the Application (client) ID from step 2. Allowlisting is typically completed within two to three business days.

Until the allowlist is updated, sign-in will succeed but the connector returns *Client application is not authorized for this resource*.

**4. Configure Claude Desktop**

Add a server in the admin console or in the app:

* **[Enterprise Admin Console](/docs/third-party/claude-desktop/admin-console)**: go to **Organization settings > Desktop 3P > Connectors**. Under **Managed MCP servers**, select **Add**.
* **[In-app configuration window](/docs/third-party/claude-desktop/in-app-configuration)**: open **Connectors** and select **Add server**.

Choose **Microsoft 365** under **Remote templates**, and enter these values:

| Field | Value |
| - | - |
| Client ID | The Application (client) ID from step 2 |
| Tenant ID | Your Directory (tenant) ID |
| Scope | `api://07c030f6-5743-41b7-ba00-0a6e85f37c17/access_as_user offline_access` |

In the admin console, select **Save changes**, which deploys the configuration. In the configuration window, select **Save Changes**, then deploy the configuration through your device-management tool.

If you manage configuration through JSON or a plist directly, add the following entry to [`managedMcpServers`](/docs/third-party/claude-desktop/configuration#managedmcpservers).

```json theme={null}
{
  "name": "m365",
  "url": "https://microsoft365.mcp.claude.com/mcp",
  "transport": "http",
  "oauth": {
    "clientId": "APPLICATION_CLIENT_ID_FROM_STEP_2",
    "tenantId": "DIRECTORY_TENANT_ID",
    "scope": "api://07c030f6-5743-41b7-ba00-0a6e85f37c17/access_as_user offline_access"
  }
}
```

### Allow the required network hosts

In addition to the [base egress hosts](/docs/third-party/claude-desktop/firewall), Claude Desktop needs outbound HTTPS access to these hosts:

| Host | Purpose |
| - | - |
| `login.microsoftonline.com` | Microsoft Entra sign-in |
| `microsoft365.mcp.claude.com` | The connector service (substitute your deployment's hostname) |

The connector service itself calls `graph.microsoft.com` from Anthropic's infrastructure, so user devices do not need egress to Graph.

If your firewall or secure web gateway filters traffic by application, also allow Model Context Protocol (MCP) traffic to the connector service's host. Such equipment can classify the connection as MCP traffic and block it even when the host is allowed.

### Sign in as a user

After the configuration is deployed, each user opens **Plugins** in Claude Desktop and selects **Add** next to Microsoft 365 under **From your organization**. Their browser opens to your tenant's sign-in page; once they consent, the connector is ready to use in conversations.

## Control write actions on the remote connector

Claude can take a write action for a user through the remote connector once the matching write scope is approved for that user on the Anthropic connector app. The Entra admin center lists that app under **Enterprise applications** as **M365 MCP Server for Claude**.

The write scopes are `Mail.Send`, `Mail.ReadWrite`, `MailboxSettings.ReadWrite`, `Calendars.ReadWrite`, `Files.ReadWrite.All`, `ChatMessage.Send`, `ChannelMessage.Send`, and `Chat.Create`. A tenant that approved the connector before Anthropic added the write scopes stays read-only until the write scopes are approved. To see which scopes your tenant has approved, open the app's **Permissions** page as described in [Revoke write scopes on the remote connector](#revoke-write-scopes-on-the-remote-connector).

These controls apply to the connector service at `microsoft365.mcp.claude.com`. For write actions on a FedRAMP or GovCloud deployment, contact your Anthropic representative.

> [!WARNING]
>
> The Microsoft 365 connector in claude.ai uses the same connector app. When an administrator approves the write scopes for the whole tenant, for either product, write actions become available to every remote connector user in that tenant. Both the admin consent link in [Set up the remote connector](#set-up-the-remote-connector) and **Grant admin consent for \{your organization}** on the **M365 MCP Server for Claude** app's **Permissions** page approve every permission the connector requests, including the write scopes.

Choose a control by who should have write actions:

| Who gets write actions | What you do | Where it's enforced |
| - | - | - |
| Every remote connector user | Open the [admin consent link](#set-up-the-remote-connector) and select **Accept** | Microsoft Entra |
| Specific users | Revoke the write scopes for the tenant, then [grant them user by user](#limit-remote-connector-write-actions-to-specific-users) | Microsoft Entra |
| Nobody | [Revoke the write scopes](#revoke-write-scopes-on-the-remote-connector) | Microsoft Entra |
| Users on devices you choose | [Block the write tools](#block-remote-connector-write-tools-in-claude-desktop) with `toolPolicy` on the other devices | Claude Desktop managed configuration |

### Revoke write scopes on the remote connector

Revoking a write scope for the tenant turns off the matching write actions for remote connector users and for claude.ai users in the same tenant. Requires the Cloud Application Administrator or Application Administrator role in Microsoft Entra.

1. In the [Microsoft Entra admin center](https://entra.microsoft.com), go to **Enterprise applications** and remove the application type filter next to the search box.
2. Search for **M365 MCP Server for Claude** and open it.
3. Go to **Permissions** and open the **Admin consent** tab, which shows the permissions approved for the whole tenant. If no write scope is listed, none is approved for the tenant.
4. For each write scope in the Microsoft Graph list, select the scope, select **…**, select **Revoke permission**, and confirm. The scope disappears from the tab.
5. Open the **User consent** tab, which shows the permissions granted to individual users. The admin center can't revoke these grants. To remove a write scope listed here, use Microsoft Graph or PowerShell as described in Microsoft's [Review permissions granted to enterprise applications](https://learn.microsoft.com/en-us/entra/identity/enterprise-apps/manage-application-permissions).
6. If your tenant allows user consent, [require assignment on the connector app](#require-assignment-on-the-connector-app) so that only an administrator can approve its permissions.

Write tools still appear in Claude Desktop after the scopes are revoked, and calls to them fail. To remove the tools from sessions, also [block them in Claude Desktop](#block-remote-connector-write-tools-in-claude-desktop).

### Limit remote connector write actions to specific users

Microsoft Entra can record consent for a single user instead of the whole tenant. Keep the read scopes approved for the tenant, and grant the write scopes only to the users who need them. Requires at least the Cloud Application Administrator role in Microsoft Entra.

1. Follow [Revoke write scopes on the remote connector](#revoke-write-scopes-on-the-remote-connector) so that no write scope is approved for the tenant.
2. For each user, follow Microsoft's [Grant consent on behalf of a single user](https://learn.microsoft.com/en-us/entra/identity/enterprise-apps/grant-consent-single-user) procedure. Use `07c030f6-5743-41b7-ba00-0a6e85f37c17` as the client application, Microsoft Graph as the resource, and the write scopes the user needs as the permissions.
3. If a user already has a grant for the connector app on the **User consent** tab, update that grant. Microsoft's script creates a new grant and assumes none exists.

Keep the limit in place after you create the grants:

* **Fix a failed write action with a per-user grant**: add the missing scope to that user's grant. The admin consent link and the **Grant admin consent for \{your organization}** button on the **M365 MCP Server for Claude** app's **Permissions** page approve the write scopes for every user, even when a permission error points you to them.
* **Revoke again after tenant-wide consent**: if you use the admin consent link or the **Grant admin consent for \{your organization}** button to approve a permission that Anthropic adds later, repeat [Revoke write scopes on the remote connector](#revoke-write-scopes-on-the-remote-connector) afterward.
* **Use a script to change who has write actions**: each grant covers one user and can't target a group. Create a grant when a user gains write actions, and delete it with Microsoft Graph or PowerShell when they lose them.

### Require assignment on the connector app

When an app requires assignment, Microsoft Entra accepts only administrator consent for its permissions, even if your tenant's user consent settings would otherwise let users consent for themselves. Only assigned users can get a token for the app, so assign people before you turn the setting on.

1. In the [Microsoft Entra admin center](https://entra.microsoft.com), go to **Enterprise applications** and open **M365 MCP Server for Claude**.
2. Under **Users and groups**, add every user or group that uses the connector in Claude Desktop or claude.ai, including people who only read.
3. Go to **Properties** and set **Assignment required?** to **Yes**.

If people in your tenant also use the connector in claude.ai, make the same change on the **M365 MCP Client for Claude** app, as described in [Set up the Microsoft 365 connector](https://support.claude.com/en/articles/12542951-set-up-the-microsoft-365-connector).

### Block remote connector write tools in Claude Desktop

Set each write tool to `"blocked"` in the `toolPolicy` of the `m365` entry in [`managedMcpServers`](/docs/third-party/claude-desktop/configuration#tool-permissions-for-managed-mcp-servers). Find each write tool's name and the scope it needs in the [Microsoft 365 connector security guide](https://support.claude.com/en/articles/12684923-microsoft-365-connector-security-guide). For example, this entry blocks three of the write tools:

```json theme={null}
{
  "name": "m365",
  "url": "https://microsoft365.mcp.claude.com/mcp",
  "transport": "http",
  "oauth": {
    "clientId": "APPLICATION_CLIENT_ID_FROM_STEP_2",
    "tenantId": "DIRECTORY_TENANT_ID",
    "scope": "api://07c030f6-5743-41b7-ba00-0a6e85f37c17/access_as_user offline_access"
  },
  "toolPolicy": {
    "outlook_send_mail": "blocked",
    "outlook_create_event": "blocked",
    "sharepoint_upload_file": "blocked"
  }
}
```

Claude Desktop removes a blocked tool from Claude's session, and connector settings show the tool as blocked by your organization. To allow write tools for one group, deploy the entry without the blocks to that group's devices through your device-management tool.

A block doesn't change the scopes approved in Microsoft Entra. On a device without the block, the same user can still take write actions, so also use one of the Entra controls to limit the user's account.

## How the connection works

The desktop app authenticates with an app registration you create in your own Microsoft Entra tenant, and Anthropic's Microsoft 365 connector service performs the Microsoft Graph calls on the signed-in user's behalf.

Anthropic's connector service receives the desktop's delegated access token on each request and exchanges it on-behalf-of the user for a short-lived Graph token. Neither token is persisted server-side beyond the request, and Anthropic never holds your tenant's client secrets or the user's refresh token (the refresh token stays encrypted on the user's device).

## Troubleshoot sign-in errors

These errors can appear during [setup](#set-up-the-remote-connector). If the connection fails with no Microsoft sign-in page, or `main.log` shows `Unexpected content type: text/html`, see [MCP server sign-in](/docs/third-party/claude-desktop/mcp-sign-in#troubleshoot-sign-in).

| Error | Cause | Fix |
| - | - | - |
| `AADSTS50011` redirect mismatch | Redirect URI is not exactly `http://127.0.0.1/callback`, or was registered under *Web* instead of *Mobile and desktop applications* | Re-check step 2.1 |
| `AADSTS50194` multi-tenant required | Tenant ID is missing from the configuration | Add Tenant ID in step 4 |
| `AADSTS65001` admin consent required | Step 1 was not completed, or step 2.4 was skipped | Complete admin consent |
| `Client application is not authorized for this resource` | Anthropic allowlist not yet updated | Wait for confirmation from step 3 |