# Connect to Salesforce
Source: https://claude.com/docs/third-party/claude-desktop/connectors-salesforce

Give Claude access to your Salesforce org through Salesforce's plugin and hosted MCP server, set up in the Enterprise Admin Console or managed configuration.

The Salesforce plugin and Salesforce's hosted MCP server let Claude work with your organization's Salesforce records. The plugin's marketplace is one of the preconfigured [plugin marketplaces](/docs/third-party/claude-desktop/plugin-marketplaces) Claude Desktop offers.

## Set up Salesforce

> [!NOTE]
>
> If your org runs on Salesforce Government Cloud, confirm with Salesforce whether its hosted MCP servers are available there before you start.

**1. Prepare your Salesforce org**

A Salesforce admin does the following in your Salesforce org. In a production org, Salesforce requires usage-based billing first. A sandbox org doesn't need it.

1. Register Claude Desktop as an agent in Salesforce's Headless Toolkit App, following Salesforce's [Set Up Your Org](https://developer.salesforce.com/docs/platform/hosted-mcp-servers/guide/setup-overview.html) guide. Register it as an agent that runs on each user's local machine, not on a provider's server. In the **Redirect URL** field, enter `http://localhost:53280/callback`.
2. Copy the agent's **Consumer Key**. You enter it when you add the MCP server entry. An agent that runs on a local machine doesn't need the consumer secret.
3. Activate the **Salesforce** MCP server, following Salesforce's [Activate MCP Servers](https://developer.salesforce.com/docs/platform/hosted-mcp-servers/guide/activate-mcp-servers.html) guide.

**2. Add the Salesforce marketplace**

**In the Enterprise Admin Console.** Go to [claude.ai](https://claude.ai) → **Organization settings** and open the **Plugins** page under **Desktop 3P**. Under **Plugin marketplaces**, click **Add** and choose **Salesforce** under **From partners**. In the new entry, make sure that **Ref** is `claude-prod-ga`. Leave **Installation** empty and click **Save changes**.

**With MDM or a bootstrap server.** Add this entry to the [`allowedPluginMarketplaces`](/docs/third-party/claude-desktop/configuration#allowedpluginmarketplaces) key of your managed configuration or bootstrap response:

```json theme={null}
{
  "source": "github",
  "repo": "salesforce/salesforce-skills",
  "ref": "claude-prod-ga"
}
```

Either way the marketplace stays **available**, and each user installs the plugin once, as described in step 4. To install the plugin on every device without user action instead, set the ref to a full 40-character commit SHA and the installation preference to `auto_install`. [Marketplace installation preferences](/docs/third-party/claude-desktop/plugin-marketplaces#marketplace-installation-preferences) explains why the SHA is required, and [Roll out marketplace updates](/docs/third-party/claude-desktop/plugin-marketplaces#roll-out-marketplace-updates) explains how to move to a newer release.

**3. Add the Salesforce MCP server**

**In the Enterprise Admin Console.** Go to [claude.ai](https://claude.ai) → **Organization settings** and open the **Connectors** page under **Desktop 3P**. Under **Managed MCP servers**, click **Add → Blank**, fill in the entry as below, and click **Save changes**. [Set up sign-in for managed MCP servers](/docs/third-party/claude-desktop/mcp-sign-in) explains each **OAuth** field, and users' apps pick up console changes as described under [Configuration updates](/docs/third-party/claude-desktop/admin-console#configuration-updates).

| Field | Value |
| - | - |
| **Name** | `salesforce` |
| **Transport** | **Streamable HTTP** |
| **URL** | `https://api.salesforce.com/platform/mcp/v1/platform/headless` |
| **OAuth** | **Bring your own client** |
| **Client ID** | The Consumer Key from step 1 |
| **Authorization server** | `["https://login.salesforce.com"]` |
| **Callback host** | `localhost` |

**With MDM or a bootstrap server.** Add this entry to the [`managedMcpServers`](/docs/third-party/claude-desktop/configuration#managedmcpservers) key of your managed configuration or bootstrap response:

```json theme={null}
{
  "name": "salesforce",
  "transport": "http",
  "url": "https://api.salesforce.com/platform/mcp/v1/platform/headless",
  "oauth": {
    "clientId": "YOUR_CONSUMER_KEY",
    "authorizationServer": ["https://login.salesforce.com"],
    "callbackHost": "localhost"
  }
}
```

Keep the name exactly as shown. The Salesforce plugin defines an MCP server with this name, and Claude Desktop matches your entry to that server by name and connects the server with your client ID. Without the entry, users get the plugin's skills but not its Salesforce tools.

Enter exactly one URL as the authorization server. To send users to your org's My Domain login page instead of the shared Salesforce login page, enter that URL, for example `["https://yourorg.my.salesforce.com"]`.

For a Salesforce sandbox org, complete step 1 in the sandbox and enter the sandbox's login URL as the authorization server, for example `["https://test.salesforce.com"]`. Set the URL to `https://api.salesforce.com/platform/mcp/v1/sandbox/platform/headless`.

Before Claude Desktop 20.12914.0, devices need Git installed to fetch the marketplace. On every version, they need outbound HTTPS access to `github.com`, `api.salesforce.com`, and your Salesforce login host.

**4. Have users install the plugin and connect**

Each user opens **Plugins** in Claude Desktop. In the section that has your marketplace's name, the user selects the Salesforce plugin and clicks **Add** to install it. The user then goes back to **Plugins**, clicks **Add** next to **salesforce** under **From your organization**, and signs in to Salesforce in the browser.

## Move from the Salesforce beta

If your MCP server entry's URL ends in `headless-360`, you set up Salesforce's beta. Salesforce retires that server on March 8, 2027. To move before then:

1. Complete all of step 1 of [Set up Salesforce](#set-up-salesforce). You get a new **Consumer Key**.
2. Change your marketplace entry and your MCP server entry, including any copies in a group's [permission policy](/docs/third-party/claude-desktop/admin-console#per-group-permission-policies), to the values in steps 2 and 3.
3. Have each user install and connect the new Salesforce plugin. The beta's plugin stops working once you change the entries.