# Write a credential helper
Source: https://claude.com/docs/third-party/claude-desktop/credential-helper

Supply Claude Desktop on 3P with a short-lived inference token by running an executable you provide

A credential helper is an executable on the user's machine that prints an inference token to stdout. Claude Desktop on 3P runs the helper whenever the app needs a credential for the configured inference provider, caches the result for a configurable time, and re-runs the helper when the credential expires. Use a helper when your token comes from an internal secret broker, a CLI, or an SSO flow that the built-in interactive sign-in options don't cover.

Configure the helper with the `inferenceCredentialHelper` key. The [Configuration reference](/docs/third-party/claude-desktop/configuration#inferencecredentialhelper) lists every helper-related key.

Install the helper on every device in a folder that only administrators can change, and set the key to the helper's full path. [Use a different helper path on Windows](#use-a-different-helper-path-on-windows) shows a Windows path, and how one configuration serves Windows devices and macOS or Linux devices.

> [!NOTE]
>
> `inferenceCredentialHelper` supplies credentials for the inference connection only. An MCP server deployed through [`managedMcpServers`](/docs/third-party/claude-desktop/configuration#managedmcpservers) uses the separate per-server `headersHelper` key. See [Short-lived credentials with a headers helper](/docs/third-party/claude-desktop/managed-mcp-servers#short-lived-credentials-with-a-headers-helper).

## What the helper must do

Claude Desktop runs the executable at the configured path and reads stdout. The executable receives no arguments unless you set [`inferenceCredentialHelperArgs`](#pass-arguments-to-the-helper). The exit code must be `0`. Anything written to stderr is logged for diagnostics but otherwise ignored.

Stdout must contain exactly one of the following, with no banners, prompts, or log lines mixed in:

* **A single bare token.** The whole trimmed stdout becomes the bearer token.
* **A JSON object**, when the helper also supplies request headers:

  ```json theme={null}
  { "token": "...", "headers": { "X-Org-Route": "prod" } }
  ```

  Headers from the JSON object are merged over [`inferenceCustomHeaders`](/docs/third-party/claude-desktop/configuration#inferencecustomheaders); the helper's value wins on a conflict.

## Pass arguments to the helper

Set [`inferenceCredentialHelperArgs`](/docs/third-party/claude-desktop/configuration#inferencecredentialhelperargs) to a JSON array of strings to pass arguments to the helper. Claude Desktop passes each entry to the executable as one argument, in order and exactly as written. One installed script can then serve users whose configurations differ, for example by environment or tenant. This configuration runs `/opt/corp/bin/corp-cred-helper --environment production`:

```json theme={null}
{
  "inferenceCredentialHelper": "/opt/corp/bin/corp-cred-helper",
  "inferenceCredentialHelperArgs": ["--environment", "production"]
}
```

In a macOS configuration profile or the Windows registry, write the array as a JSON string, as with the other [array-typed keys](/docs/third-party/claude-desktop/configuration-format#value-types). A [bootstrap server](/docs/third-party/claude-desktop/bootstrap) can deliver `inferenceCredentialHelperArgs` too, under the same [user-consent rule](/docs/third-party/claude-desktop/bootstrap#keys-that-require-user-consent) as the helper path. In the nested response format ([`bootstrap-config-v2`](/docs/third-party/claude-desktop/bootstrap#response-schema)), set `args` next to `command` in `inference.credential`.

On Windows, a `.cmd` or `.bat` helper receives each argument wrapped in double quotes, so read the values with `%~1`, `%~2`, and so on to remove the quotes. A `.ps1` helper, a `.exe` helper, and helpers on macOS and Linux receive each value as written.

An entry cannot be empty and cannot contain a double quote (`"`), a percent sign (`%`), or a control character. If any entry breaks these rules, Claude Desktop does not run the helper and tells the user that the configuration can't be used until you fix the entry.

Keep secrets out of the arguments. The arguments appear in the diagnostic report and are visible to other processes on the device, so have the helper fetch any secret itself.

## Use a different helper path on Windows

When one configuration serves both Windows devices and macOS or Linux devices, set `inferenceCredentialHelper` to the macOS and Linux path and [`inferenceCredentialHelperWindows`](/docs/third-party/claude-desktop/configuration#inferencecredentialhelperwindows) to the Windows path, for example `C:\Program Files\Corp\cred-helper.exe`. Windows devices run that executable with the same arguments, timeout, cache time, and environment variables as the main helper, and macOS and Linux devices ignore the key. A [bootstrap server](/docs/third-party/claude-desktop/bootstrap) can deliver it under the same [user-consent rule](/docs/third-party/claude-desktop/bootstrap#keys-that-require-user-consent) as the helper path; in the nested response format, set `commandWindows` next to `command` in `inference.credential`.

## When the helper runs

Claude Desktop sets the `CLAUDE_HELPER_CONTEXT` environment variable on every invocation so the script can decide whether interactive authentication (opening a browser, prompting for a device code) is appropriate.

| Value | Meaning |
| - | - |
| `interactive` | The user started a session and is present. Interactive sign-in is acceptable. |
| `mid-session-refresh` | A running session's credential expired. Prefer a silent refresh; the user is waiting on a turn. |
| `scheduled-task` | A scheduled task started with no user present. |
| `setup-test` | The in-app configuration window's connection test. |
| `background` | A background probe or health check. |

A well-behaved helper should attempt its silent path (cached token, refresh-token grant) for any value other than `interactive`, and exit non-zero rather than block on user input when the silent path fails. Claude Desktop treats a non-zero exit as a refresh failure and shows the failure to the user.

The legacy variable `CLAUDE_HELPER_MANUAL_RUN=1` is also set when `CLAUDE_HELPER_CONTEXT` is `setup-test`, for scripts written before the context variable existed. New scripts should branch on `CLAUDE_HELPER_CONTEXT` instead.

The helper runs with a `PATH` that includes the user's login-shell `PATH` and standard install locations in addition to the app's launch environment, so a script can invoke tools such as `aws` or `gcloud` by name even when the app was launched from the Dock or Finder rather than a terminal.

> [!NOTE]
>
> Use the full path of each file that the helper reads or writes. A relative path resolves against the helper's working directory, which can be a system folder that users can't write to, such as `/` on macOS and Linux or `System32` on Windows.

## Timeouts and caching

The helper's output is cached for `inferenceCredentialHelperTtlSec` seconds (default 3600). Claude Desktop checks the cached credential's expiry before each turn. When the credential has expired or is about to expire, Claude Desktop re-runs the helper before sending the turn, with no sign-in prompt and no app relaunch. With a TTL of 120 seconds or less, Claude Desktop skips the per-turn check; the helper then re-runs at the next session start, or mid-session when the provider rejects the credential (see [Turn off mid-session re-runs](#turn-off-mid-session-re-runs)).

Each run is bounded by `inferenceCredentialHelperTimeoutSec` seconds (default 60, maximum 600). When Claude Desktop re-runs the helper to recover a session mid-turn (`CLAUDE_HELPER_CONTEXT=mid-session-refresh`), the timeout is also capped at 20 seconds so a slow helper can't stall the turn. A helper's silent path should comfortably finish within that window.

## Turn off mid-session re-runs

By default, when a running session's credential is rejected, Claude Desktop re-runs the helper with `CLAUDE_HELPER_CONTEXT=mid-session-refresh` to recover without interrupting the user. If your helper can't run safely outside the `interactive` context, set `inferenceCredentialHelperSilentRefreshEnabled` to `false`. Claude Desktop then keeps the cached credential until the next session start and shows an expiry prompt instead of re-running the helper mid-session.

## Install the helper for Claude Code in the terminal

If you [manage Claude Code in the terminal from the Enterprise Admin Console](/docs/third-party/claude-desktop/admin-console-claude-code), Claude Code can also run the **Helper script** on your **Connection** page and the **OTLP headers helper script** on your **Telemetry & updates** page. Claude Code checks each script before running it:

* **On macOS and Linux**: the script runs only if the developer's account can't change any of these: the script, the interpreter on its `#!` line, any file that an argument names, and every folder above those files. For example, make them all owned by root with mode `755`. Start the script with the full path of its interpreter, such as `#!/bin/bash`, not `#!/usr/bin/env`. The script doesn't run when Claude Code runs as root.
* **On Windows**: install the script, and any file that an argument names, under `C:\Program Files`, not `C:\Program Files (x86)`. Give the full path of each file. Claude Code checks only where the files are, so keep that folder's default permissions.

Claude Code doesn't check the programs that your script starts, or code that its interpreter loads from the developer's folders.

If your **Helper script** fails these checks, Claude Code in the terminal doesn't use your gateway or base URL. Claude Code [uses the provider and credentials that are set on the computer](/docs/third-party/claude-desktop/admin-console-claude-code-reference#credentials-and-gateways) instead, or doesn't start if no provider is set. For a cloud provider without a base URL, the developer needs their own credentials. To see why the script didn't run, the developer runs `/status` in Claude Code.

Your **Helper script** also doesn't run on a computer whose Claude Code managed settings set a credential for your cloud provider, such as `AWS_PROFILE`. If you set a base URL, also see [Managed settings that conflict with the console](/docs/third-party/claude-desktop/admin-console-claude-code-reference#managed-settings-that-conflict-with-the-console).

If your **OTLP headers helper script** doesn't run, Claude Code sends telemetry without its headers. To see why, the developer runs `/status` in Claude Code.