# User identity and local data
Source: https://claude.com/docs/third-party/claude-desktop/data-storage

How Claude Desktop on 3P identifies users and where it stores conversations, settings, and credentials on disk

Claude Desktop on third-party (3P) keeps conversations, settings, and credentials on the device. For [SSH remote sessions](/docs/third-party/claude-desktop/ssh-remote-sessions), the remote host also stores their conversations and, for most credential kinds, receives your [inference credential](/docs/third-party/claude-desktop/ssh-remote-sessions#inference-credentials-on-the-remote-host).

Data handling at the inference endpoint depends on the provider, as described under [Data handling by provider](/docs/third-party/claude-desktop/overview#data-handling-by-provider).

Start with what you need to do:

* **Find data and logs**: see [Where data lives](#where-data-lives)
* **Set retention**: [delete idle sessions automatically](#automatic-deletion-of-idle-sessions), or [keep some users' sessions](#keep-sessions-for-some-users), for example under a legal hold
* **Answer a security review**: see [Identity](#identity), [File permissions and encryption](#file-permissions-and-encryption), [Chat conversations](#chat-conversations), [Credentials](#credentials), and [What can leave and enter a device](#what-can-leave-and-enter-a-device)
* **Replace or reset a device**: [move the user's data](/docs/third-party/claude-desktop/move-to-new-device), or [remove it](#removing-data)

> [!WARNING]
>
> If you use `sessionRetentionHold`, [replace it now](#keep-sessions-for-some-users). Claude Desktop stopped reading the key on December 17, 2026, and deletes the idle sessions of the users that the key covered, under the periods that are set for them. Deleted sessions can't be recovered.

## Identity

User accounts vary by deployment:

* **Your cloud provider or gateway, configured from MDM, a local file, or a bootstrap server**: users need no Claude account.
* **[Enterprise Admin Console](/docs/third-party/claude-desktop/admin-console)**: users sign in with a Claude account to receive their settings. [Where your data goes](/docs/third-party/claude-desktop/admin-console-data) lists the main kinds of data and whether Anthropic stores each one.
* **[Claude API](/docs/third-party/claude-desktop/claude-api)**: users can sign in with Claude Console.
* **[Claude for Government](/docs/government/deploy-desktop/configure)**: users sign in with a Claude for Government account.

When the app first launches in 3P mode, it generates a random identifier for the device and OS user account and writes it to the `ant-did` file in the application-data directory. The identifier is random and holds no name or email address. If a person signs in to Claude or Claude Console from the app, Anthropic can link the identifier to that account or its organization.

While [essential or non-essential telemetry](/docs/third-party/claude-desktop/telemetry#telemetry-categories) is on, the app sends this identifier to Anthropic with an [organization ID](/docs/third-party/claude-desktop/configuration#deploymentorganizationuuid). On Claude Platform on AWS and Claude Models on Google Cloud (Anthropic managed), Anthropic can link usage metrics to your organization's workspace. On macOS and Windows, update checks also send the identifier until you [turn off auto-updates](/docs/third-party/claude-desktop/telemetry#auto-updates). With the Enterprise Admin Console, [usage analytics](/docs/third-party/claude-desktop/admin-console-analytics#usage-analytics) reports carry it too.

The OpenTelemetry export goes to your own collector, not to Anthropic, and the export identifies the user directly. [User attribution](/docs/third-party/claude-desktop/telemetry-export#user-attribution) says which attributes identify the user, where the identity comes from, and what the `endUserAttribution` key controls.

## Where data lives

Claude Desktop on 3P keeps its application data and logs in directories of its own, separate from those of standard Claude Desktop. A few locations in the user's home directory are outside these directories, and [standard Claude Desktop uses them too](#data-shared-with-standard-claude-desktop).

| Platform | Application data | Logs |
| - | - | - |
| macOS | `~/Library/Application Support/Claude-3p/` | `~/Library/Logs/Claude-3p/` |
| Windows | `%LOCALAPPDATA%\Claude-3p\` | (under the application-data directory) |
| Linux | `~/.config/Claude-3p/` | (under the application-data directory) |

On Windows, also check the [other data locations](#other-data-locations-on-windows).

The logs directory contains `main.log` (application and configuration-validation events), `ssh.log` (SSH connection events), `cowork_vm_node.log` (sandbox VM activity), `claude.ai-web.log` (renderer events), and `mcp.log` / `mcp-server-<name>.log` (MCP connection events).

Separately from the application-data directory, Claude Desktop writes live artifacts (interactive pages) and the instructions of scheduled tasks to `~/Claude/` in the user's home directory, or `~/Documents/Claude/` on legacy installs. In Claude Desktop 20.3155.0 or later, and in Claude Desktop 19.56994.0 or later where [project chats](#project-chats) are on, the files that users add to a project are [by default](/docs/third-party/claude-desktop/chat#project-folders-in-chat) also there, in a folder for the project under `~/Claude/Projects/`.

Users can browse `~/Claude/` directly, and the folder stays when you delete the application-data directory. To back up a user's data, copy every location listed under [Copy the data to the new device](/docs/third-party/claude-desktop/move-to-new-device#copy-the-data-to-the-new-device).

### Other data locations on Windows

With the MSIX installer, a user's data can also be in these folders under `%LOCALAPPDATA%\Packages\Claude_pzs8sxrjxfjjc\LocalCache\`, so check there too:

* **`Local\Claude-3p\` on Windows versions before Windows 11 (build 22000)**, for example on Windows 10: the application-data directory can be here. In Claude Desktop 7.37095.0 or later, on Windows 10 version 21H2 or later and on Windows Server 2022, except with the Microsoft Store package, the app creates the directory at `%LOCALAPPDATA%\Claude-3p\` for a user who has no data yet, unless [endpoint security software blocks the program that creates it](/docs/third-party/claude-desktop/installation-troubleshooting#endpoint-security-software). Data that is already in the `Packages` folder stays there.
* **`Local\Claude-3p\` on a device that was upgraded in place from Windows 10 to Windows 11**: data from before the upgrade can still be here. After the upgrade, the app uses `%LOCALAPPDATA%\Claude-3p\` and doesn't read this folder, so the user's earlier chats, tasks, and settings can be missing from the app. Before you upgrade a Windows 10 device in place, [back up each user's data](/docs/third-party/claude-desktop/offline-installation#back-up-user-data-before-a-package-change).
* **`Roaming\Claude-3p\`**: data from Claude Desktop versions earlier than 1.5186.0 can still be here.

> [!WARNING]
>
> An uninstall or a reset of the MSIX package can delete the data in these folders, so [back up that data](/docs/third-party/claude-desktop/offline-installation#back-up-user-data-before-a-package-change) first. The data at `%LOCALAPPDATA%\Claude-3p\`, including sign-ins, stays on the device after an uninstall or a reset. To delete that data, see [Removing data](#removing-data).

On Windows, Claude Desktop versions earlier than 1.5186.0 stored the application data under `%APPDATA%\Claude-3p\`. On first launch after an update from one of those versions, the app moves the existing directory to `%LOCALAPPDATA%` automatically, unless `%LOCALAPPDATA%\Claude-3p\` already exists. Update any external tooling, backup jobs, or endpoint policies that reference `%APPDATA%\Claude-3p\`.

### Contents of the application-data directory

Within the application-data directory:

| Path | Contents |
| - | - |
| `ant-did` | The random device identifier. See [Identity](#identity). |
| `configLibrary/` | [Locally authored configuration](/docs/third-party/claude-desktop/configuration-format#where-claude-desktop-reads-configuration-on-a-device), from the in-app configuration window. API keys in these files are encrypted where the app can use the device's secure storage (see [Credentials](#credentials)). A managed profile [can replace this configuration](/docs/third-party/claude-desktop/configuration-format#which-configuration-source-applies-on-a-device). |
| `local-agent-mode-sessions/.../cowork_account_settings.json` | User-level preferences set in the app, such as locale, the memory toggle, and the text entered under **Instructions for Claude**. In Claude Desktop 20.3155.0 or later, this file also holds the name that the user wants Claude to call them. |
| `local-agent-mode-sessions/.../cowork_profile_photos.json` | In Claude Desktop 20.3155.0 or later, the profile photo that the user chose under **Settings > Account**. |
| `local-agent-mode-sessions/` | Conversation history of the Claude tab. One `local_<uuid>.json` file plus a working directory per session, scoped by the `ant-did` device identifier and the organization ID, not by who is signed in to the app. The working directory includes an `uploads/` subdirectory with copies of files attached to the conversation and [of long pasted texts](#chat-conversations), and an `outputs/` subdirectory for files Claude creates. |
| `local-agent-mode-sessions/.../memory/` | Memory: a `CLAUDE.md` instructions file plus a `memory/` subdirectory of Markdown notes Claude writes about the user's preferences, projects, and feedback. See [Memory](#memory). |
| `local-agent-mode-sessions/.../spaces/<projectId>/memory/` | Markdown memory notes for one project. Sessions in the Claude tab inside that project read and update them. In Claude Desktop 20.10192.0 or later, sessions outside the project can also read them by default. See [Project memory](#project-memory). |
| `local-agent-mode-sessions/.../<working-directory>/audit.jsonl` | The [session audit log](#session-audit-log) of one task or Chat conversation, in its [working directory](#session-working-directory-names). |
| `typed-artifacts/` | [Designs and slide decks](/docs/third-party/claude-desktop/design-and-slides), with the comments on them, and the design systems that users added on the computer. The files of up to 20 of the newest saves of each design or deck stay here, and in Claude Desktop 20.10192.0 or later those of each design system too, so those files can include content that users have since removed. |
| `claude-code-sessions/` | Code session records holding each session's working folder, settings, title, and sometimes a short summary. The conversation transcripts themselves are in Claude Code's own store at `~/.claude/projects/`, outside this directory. |
| `scratch-workspaces/` | The private working folders of Code sessions that users start without choosing a folder. When a user deletes such a session, the app deletes its folder, with its files, about a week later. [Automatic deletion of idle sessions](#automatic-deletion-of-idle-sessions) deletes the folder when it deletes the session. A folder that another session still uses stays. A folder that a [scheduled task](/docs/third-party/claude-desktop/scheduled-tasks) runs in also stays, unless automatic deletion deletes the session. Where [`codeSessionRetentionDays`](/docs/third-party/claude-desktop/configuration#codesessionretentiondays) is set, the folder stays only while the task's creation or last run falls within that period. |
| `claude-code/`, `claude-code-fixed/`, `claude-code-vm/` | Claude Code binary, on macOS a copy of it that [Code sessions can start from](/docs/third-party/claude-desktop/installation-troubleshooting#endpoint-security-software), and a Linux build of it for Claude's virtual machine. |
| `import-bundles/` | The unzipped copy of a [Claude Desktop export](/docs/third-party/claude-desktop/move-to-new-device#move-data-with-an-export) that a user chose to import. |
| `vm_bundles/` | Cached copy of the VM workspace bundle, plus the data disk the app creates to hold tasks' home directories inside the VM. |
| `local-agent-mode-sessions/.../cowork_plugins/` | User-installed and [org-provisioned](/docs/third-party/claude-desktop/organization-plugins) plugins. Created on first plugin install. In Claude Desktop 20.10192.0 or later, this folder also holds up to 20 earlier versions of each plugin that the user uploaded. |
| `local-agent-mode-sessions/skills-plugin/` | Skills that the user created or uploaded. In Claude Desktop 20.10192.0 or later, this folder also holds up to 20 [earlier versions](/docs/third-party/claude-desktop/extensions#user-extensions) of each skill, which can include content that the user has since removed. |
| `plugin-mcp-auth/`, `connectors/*/plugin-mcp/` | On Windows and Linux, the `.credentials.json` file that holds the user's sign-ins to plugin servers, made outside **Code**. See [Credentials](#credentials). |
| `IndexedDB/`, `Local Storage/`, `Session Storage/` | Renderer-side UI state (window layout, recent folders, preferences), and messages that the user typed and didn't send, which can include the files attached to them. In Claude Desktop 19.28495.1 or later, `Local Storage/` can also hold the text of a file that the user edited in the **Code** tab and didn't save, so that the edit survives a quit. Such an edit expires after 14 days, and the app deletes the edit the next time that the app starts. `Local Storage/` can also hold the text and the file paths of a message in the Claude tab that failed to send, or that Claude hadn't read when the app quit. In Claude Desktop 20.3155.0 or later, `IndexedDB/` can also hold the pictures of such a message. The app keeps the message and its pictures until the user sends or discards the message, for about a week at most. In Claude Desktop 20.10192.0 or later, the app can keep such a message and its pictures for up to 37 days, in some cases even after the task is deleted. `IndexedDB/` and `Local Storage/` can also hold data that connectors' [MCP Apps](/docs/third-party/claude-desktop/managed-mcp-servers#mcp-apps) save. In Claude Desktop 20.10192.0 or later, when the app deletes a conversation, it also deletes the data that an MCP App saved for that conversation alone. Data that an MCP App shares between conversations can stay. |

### File permissions and encryption

Other standard OS accounts on the same machine can't read the files in the [application-data directory](#where-data-lives), but administrators can. On macOS and Linux, the app creates the directory with owner-only permissions. On Windows, the directory takes the permissions of the user's profile.

The app doesn't encrypt conversations, settings, or the locally applied configuration other than its API keys. On Windows and Linux, it also doesn't encrypt the user's sign-ins to plugin servers or secret plugin settings entered in **Code**. Protection at rest for those files depends on the device's full-disk encryption, such as FileVault or BitLocker. The app encrypts some credentials with the operating system's secure storage, such as API keys saved from the in-app configuration window and the OAuth tokens of managed MCP servers (see [Credentials](#credentials)).

### Crash files

When Claude Desktop crashes, the app can write a crash dump to `Crashpad/`, `Crashpad-local/`, or `Crashpad-log/` in the [application-data directory](#where-data-lives). A dump isn't encrypted and can hold conversation text or a credential. Leave those folders out of backups, along with `sentry/queue/`, which holds unsent crash reports. To clear the dumps and reports, quit Claude Desktop, then delete `sentry/queue/` and the `.dmp` files under the other three folders.

### Windows Error Reporting

When Claude Desktop stops responding or crashes, Windows Error Reporting can make its own dump of the app's memory, which can hold conversation text or a credential. On a device where Windows sends optional diagnostic data, Windows can upload the dump to Microsoft, even with [Claude Desktop's telemetry turned off](/docs/third-party/claude-desktop/telemetry#turn-off-connections-to-anthropic).

To exclude Claude Desktop from Windows Error Reporting, run this command in an elevated PowerShell window, or have your device management tool write the value to the 64-bit registry view:

```powershell theme={null}
reg add "HKLM\SOFTWARE\Microsoft\Windows\Windows Error Reporting\ExcludedApplications" /v claude.exe /t REG_DWORD /d 1 /f /reg:64
```

The command prints `The operation completed successfully.` The value doesn't cover [helper programs](/docs/third-party/claude-desktop/installation-troubleshooting#allow-other-helper-programs-on-windows) that have other file names. If you've set up the `LocalDumps` registry key, Windows still saves crash dumps to the folder that the key specifies.

Claude Desktop can also write the `claude.exe` value itself, under `HKCU` and, with the `.msix` package, under `HKLM`. To be sure that a device has the value, set the value yourself. If you delete a value that Claude Desktop writes, the value returns when the app or its Windows service next starts. Uninstalling the app leaves the values in place.

Windows can keep earlier dumps on the device, for example in `%ProgramData%\Microsoft\Windows\WER\ReportQueue`. In that folder, delete the subfolders that have `Claude` or `claude.exe` in their names.

### Entries in the operating system

Claude Desktop adds entries of its own to the operating system, such as the macOS Dock menu and Spotlight, the Windows taskbar jump list, and folder menus. These entries can include the titles of Code sessions and tasks, and the paths of folders. To remove the entries, set [`disableDeepLinkRegistration`](/docs/third-party/claude-desktop/configuration#disabledeeplinkregistration) to `true`, which also stops `claude://` links from opening the app. [Sign-in to a plugin server outside Code](/docs/third-party/claude-desktop/plugin-mcp-servers#requirements-for-plugin-server-sign-in-outside-code) needs those links.

### Virtual desktops

On Windows virtual desktops that reset when users sign out, keep each user's whole Windows profile, including `%LOCALAPPDATA%`, from one sign-in to the next, for example with a profile container. Roaming profiles alone aren't enough, because by default they leave out `%LOCALAPPDATA%`.

FSLogix profile containers aren't enough where a user's data is in a [`Packages` folder](#other-data-locations-on-windows), because FSLogix keeps `%LOCALAPPDATA%\Claude-3p\` but not the package's `LocalCache` folder. Users lose data that isn't kept, such as chats, tasks, memory, designs, and slide decks.

In Claude Desktop 20.3155.0 or later, the app can also ask users [what kind of work they do](/docs/third-party/claude-desktop/unified-claude#first-start-for-a-new-user) again after each reset of a desktop that doesn't keep this data, and Claude can then start the guided setup again as a new task. The app doesn't ask in these cases:

* Windows signed the user in with a temporary profile
* Windows created the user's profile folder less than a day ago, and the desktop is a remote session, runs multi-session Windows, or has a profile tool such as Citrix Profile Management

### Session working directory names

Each task or Chat conversation that runs on the device has a working directory beside its `local_<uuid>.json` file, under `local-agent-mode-sessions/` in the [application-data directory](#where-data-lives). If your backup, collection, or endpoint tooling finds working directories by name, match both of these names:

* **The first eight characters of the UUID**: the name that a new session gets. For example, the session in `local_9f8e7d6c-5b4a-4c3d-9e1f-0a1b2c3d4e5f.json` uses the directory `9f8e7d6c/`.
* **`local_<uuid>/`**: the name that a new session gets when the eight-character name is already in use. Working directories that an earlier version of Claude Desktop created also keep this name.

The parent directories can also have eight-character names, so look for working directories only in the directory that holds the `local_<uuid>.json` files.

### Data shared with standard Claude Desktop

Unless you [restrict a device to one deployment mode](/docs/third-party/claude-desktop/mdm#restrict-a-device-to-one-deployment-mode), a user can switch, in the same OS user account, between Claude Desktop on 3P and standard Claude Desktop, where users sign in to claude.ai. On a device where you haven't turned on the [migration to Claude Enterprise](/docs/third-party/claude-desktop/move-to-claude-enterprise), the two modes handle the user's data as follows:

* **Chats, tasks, projects, and memory**: standard Claude Desktop doesn't show, import, or upload those stored in the 3P [application-data directory](#where-data-lives). It reads and writes some settings files in that directory, such as the user's choice of mode. It also reads the Code session records in `claude-code-sessions/`, so that it doesn't list those sessions or delete their folders.
* **Code sessions**: each mode lists only its own, but **Code** in both modes and Claude Code in the terminal keep their transcripts in the same folder, `~/.claude/`. Each mode reads the transcripts there to count usage, and the figures that standard Claude Desktop shows for `/stats` in **Code** include sessions from both modes and the terminal. Claude Code in the terminal can resume a session from either mode, and then sends the earlier conversation to the provider that the terminal uses.
* **Claude Code setup**: `~/.claude/` and `~/.claude.json` also hold Claude Code's setup, such as skills, plugins, hooks, permission rules, trusted folders, and MCP servers, shared by **Code** in both modes and Claude Code in the terminal. Sign-ins to MCP servers made in **Code** are in [Claude Code's own credential store](https://code.claude.com/docs/en/authentication#credential-management), which **Code** in both modes and Claude Code in the terminal share too.
* **Connectors**: standard Claude Desktop doesn't load the connectors, plugins, or extensions that users added outside **Code**. From your [`managedMcpServers`](/docs/third-party/claude-desktop/configuration#managedmcpservers) entries, it loads only a built-in Microsoft 365 connector set in the device's managed profile.
* **Connector sign-ins**: on a device configured by MDM, a local file, or a bootstrap server, switching modes leaves [connector sign-ins](#credentials) made outside **Code** in place and doesn't revoke them. Standard Claude Desktop doesn't use them, and Claude Desktop on 3P uses them again when the user switches back.
* **Files in `~/Claude/`**: by default, both modes write live artifacts, scheduled tasks, and project files here, and each lists only its own. To give Claude Desktop on 3P a folder of its own, have the user go to **Settings > Desktop app** and click **Change** next to **Storage folder**. The app copies everything in the current folder, the other mode's files included, to the new location and leaves the old folder in place.

With the migration on, standard Claude Desktop also copies the data described under [What is migrated](/docs/third-party/claude-desktop/move-to-claude-enterprise#what-is-migrated). `~/.claude/`, `~/.claude.json`, and `~/Claude/` are still shared.

No configuration key moves these three locations. They are in the user's home directory, so each OS user account has its own.

A [diagnostic report](/docs/third-party/claude-desktop/installation-troubleshooting#generate-a-diagnostic-report), or the `.zip` file from **Help > Troubleshooting > Show Logs in Finder** (**Show Logs in File Explorer** on Windows), includes app log lines from both modes, whichever mode the user creates it in.

### Session audit log

As a session in the Claude tab runs on the device, the app writes an `audit.jsonl` file in the session's working directory, under `local-agent-mode-sessions/` in the [application-data directory](#where-data-lives). The file holds the conversation's content. The session's transcript, under the same directory, holds it too. The app appends the full text of:

* The user's prompts
* Claude's responses
* Tool inputs and results, such as the text of a file that Claude reads or writes

The file also records any thinking text that Claude returns, permission decisions, and session details such as the model and token usage. Code sessions don't write this file.

The app handles the file as follows:

* **Protection**: the file isn't encrypted, so protection at rest depends on the device's full-disk encryption
* **Transfer**: the app doesn't send the file off the device
* **Deletion**: the app deletes the file with its session. By default, a session stays until the user deletes it, as described under [Automatic deletion of idle sessions](#automatic-deletion-of-idle-sessions).
* **Configuration**: no configuration key, including [`otlpContentCapture`](/docs/third-party/claude-desktop/telemetry-export#content-capture), turns the file off or changes what it records
* **Signing**: when the app has a signing key for the session, in the `.audit-key` file beside the log, each entry carries a keyed hash (HMAC) linked to the signed entries before it. Otherwise, entries are unsigned. The app doesn't check these hashes, and they don't reveal entries removed from the end of the file.

To retain an audit trail, use the [OpenTelemetry export](/docs/third-party/claude-desktop/telemetry-export) to your own collector.

## Memory

During tasks, Claude writes short Markdown files recording what it has learned about the user (working preferences, project context, and corrections) and reads them at the start of subsequent sessions. In Claude Desktop 20.3155.0 or later, Claude also reads and writes these files in Chat conversations outside a project, except in [Claude for Government](/docs/government/deploy-desktop/configure). In a scheduled task in the Claude tab outside a project, Claude can read these files but doesn't save to them.

In Claude Desktop 20.24353.0 or later, Claude also checks after an answer whether to save something to these files. Each check sends the conversation to your inference provider again, which uses more tokens. To avoid the cost, [turn off memory](#turn-off-memory-for-everyone).

In Claude Desktop 20.10192.0 or later, Claude is instructed to save what the user said, and not its own conclusions. Claude is also instructed to save private details, such as health conditions, pay, or ID numbers, only when the user asks Claude to remember them. In Claude Desktop 20.12914.0 or later, Claude is also instructed to update a private detail that a file already holds when the user says that the detail has changed. These are instructions to Claude, and Claude Desktop doesn't check the files against them.

In Claude Desktop 20.12914.0 or later, before Claude saves a note in the Claude tab, a Claude model on your inference provider checks the note for planted instructions, such as ones from a web page. Each check sends the whole note to your provider and counts toward the user's token limit. Claude doesn't save a note that fails the check. If the check doesn't finish within 10 seconds or your provider answers with an error, Claude saves the note anyway, unless you set [`skillScanningEnabled`](/docs/third-party/claude-desktop/extensions#skill-scanning) to `true`. The check doesn't cover notes that users type themselves, imported notes, or the memory of Code sessions.

These files live under `local-agent-mode-sessions/.../memory/memory/`. The app doesn't sync them to a server. The files themselves leave the device if the user [exports them](/docs/third-party/claude-desktop/move-to-new-device#turn-on-export-and-import) or you copy them. What Claude reads from them becomes part of the session, so it goes to your configured inference provider with the rest of the conversation.

### Turn off memory for everyone

To turn memory off for everyone, add `mcp__memory` to [`disabledBuiltinTools`](/docs/third-party/claude-desktop/configuration#disabledbuiltintools). You can also turn off the **Memory** switch, which adds this entry for you, under **Capabilities** in the [Enterprise Admin Console](/docs/third-party/claude-desktop/admin-console) or, in Claude Desktop 20.3155.0 or later, in the [in-app configuration window](/docs/third-party/claude-desktop/in-app-configuration). This entry works in Claude Desktop 19.9903.0 or later, and earlier versions leave memory on.

* **What stops**: Claude neither reads nor saves notes in tasks, chats, and scheduled tasks, inside a project or outside one. In Claude Desktop 20.24353.0 or later, once the app applies the entry, the entry also counts in a turn that is under way, except in a command or an upload that Claude had already begun. In earlier versions, a session that began before you added the entry follows the entry the next time the session starts
* **What users see**: in **Settings > Your Claude**, the **Use memory in sessions** toggle is off and locked, with the line "Your organization manages this setting." **Claude’s memory** lists no notes
* **What stays**: the notes stay on the device, and Claude uses them again once you remove the entry. The entry doesn't cover the memory that Claude Code keeps in Code sessions
* **Which entry counts**: `mcp__memory` or `mcp__memory__*`. A wider pattern, such as `mcp__*`, doesn't turn memory off
* **If the list already has either entry**: each also blocks an MCP server named `memory`. If you added the entry for that reason, memory turns off when a device updates

### Memory controls for users

Where sessions run on the device, users find the memory controls in these places:

* **Pause memory**: users go to **Settings > Your Claude** and turn off the **Use memory in sessions** toggle to pause memory (existing files are kept but not read or updated). In Claude Desktop 7.37095.0 or later, the app then asks how to turn off memory, and users select **Pause memory**
* **Reset memory**: in Claude Desktop 7.37095.0 or later, users turn off the same toggle and select **Reset memory**. The app then turns off memory and deletes the notes that Claude uses in tasks, chats, and projects on that device. The `CLAUDE.md` instructions file stays, and so do notes that Claude saved on that device for a different organization
* **Ask Claude to forget something**: in Claude Desktop 20.12914.0 or later, when a user asks Claude in a task or a chat to forget something, Claude can delete the note that holds it. The app doesn't ask for approval first, unless you set both `Write` and `Edit` to `"ask"` in [`builtinToolPolicy`](/docs/third-party/claude-desktop/configuration#builtintoolpolicy), and the note can't be restored. Claude can't delete notes in a scheduled task
* **Start one task or chat without memory**: users open the **+** menu in the message box of a new task and turn off **Memory**. Claude doesn't use or update memory in that task. In Claude Desktop 20.3155.0 or later, users can do the same for a new chat
* **Review, edit, and delete notes**: where your configuration turns on the Claude tab, users go to **Settings > Your Claude** and click **Open** next to **Claude’s memory**. The page lists each note with a summary and the time of its last update, and lists a project's notes under the project's name. Users can read, edit, and delete each note there. Before Claude Desktop 20.3155.0, the device must also be able to run Claude's virtual machine. In Claude Desktop 20.10192.0 or later, the page also has a box in which users tell Claude what to change, and Claude then adds, edits, or deletes notes. For such a change, Claude Desktop sends the list of notes, and the notes that Claude reads, to your inference provider.
* **Edit instructions**: users go to **Settings > Your Claude** and edit **Instructions for Claude**. Text that a user entered earlier under **Global instructions** shows in the same box. When the user saves the box, the app keeps that text there and empties the `CLAUDE.md` file that held it. In Claude Desktop 20.10192.0 or later, users can also ask Claude in a task or a chat to change the text, except in a HIPAA-ready organization on the [Enterprise Admin Console](/docs/third-party/claude-desktop/admin-console). Claude shows the change on a card, and the app saves the change only when the user clicks **Apply**. To turn this off, add `mcp__cowork__propose_setting_change` to [`disabledBuiltinTools`](/docs/third-party/claude-desktop/configuration#disabledbuiltintools).

A pause or a reset affects sessions that have already started as follows:

* **After a pause**: in Claude Desktop 19.9903.0 and later, the pause counts from the next message in every task and Chat conversation on the device. In Claude Desktop 20.24353.0 or later, the pause also counts in a turn that is under way, except in a command or an upload that Claude had already begun. Before Claude Desktop 19.9903.0, sessions that users started while memory was on can still read and save notes.
* **After a reset**: sessions that users started earlier keep what Claude already read from the deleted notes, and Claude can save it again if the user turns memory back on. Before Claude Desktop 20.24353.0, a turn that is under way can save a new note until it ends. Before Claude Desktop 19.9903.0, Claude can also save new notes when users continue those sessions.

### Project memory

Each [project](/docs/cowork/guide/projects) keeps its own memory under `local-agent-mode-sessions/.../spaces/<projectId>/memory/`. Tasks inside a project, scheduled tasks included, read and update the project's memory, and don't change the files under `local-agent-mode-sessions/.../memory/memory/`. A Chat conversation inside a project can also read and update the project's memory, as described under [What a Chat conversation can reach](/docs/third-party/claude-desktop/chat#what-a-chat-conversation-can-reach).

In Claude Desktop 20.10192.0 or later, a project shares memory with the user's chats and tasks outside the project by default, scheduled tasks included. Claude can read the user's memory from outside the project while it works in the project, and can read the project's memory while it works outside the project. In both directions, Claude only reads the notes and doesn't change them. In a [project chat](#project-chats), and in a project's Chat conversations in Claude for Government, Claude reads only the project's memory.

To keep a project's memory separate:

* **For one project**: the user opens the project's page, clicks the **Memory** row, and turns off **Use account memory**.
* **For everyone**: add `mcp__cowork__memory_list` and `mcp__cowork__memory_read` to [`disabledBuiltinTools`](/docs/third-party/claude-desktop/configuration#disabledbuiltintools). Claude then also can't read the user's memory in scheduled tasks outside a project.

To review a project's memory files, users open [the project's page](/docs/third-party/claude-desktop/import#open-the-page-of-a-project) and click the **Memory** row. Users click a file to read it, or right-click it and select **Copy path** to get its location on the device. To edit or delete a project's notes, users open **Claude’s memory** in **Settings**, as described under [Memory controls for users](#memory-controls-for-users).

## Chat conversations

[Chat](/docs/third-party/claude-desktop/chat) conversations are stored the same way as tasks, in the layout described under [Where data lives](#where-data-lives). A session state file under `local-agent-mode-sessions/` records the conversation, and a working directory holds:

* The transcript and the [session audit log](#session-audit-log)
* `uploads/`: copies (or hard links) of files attached to the conversation. Because attachments are hard-linked where the filesystem allows it, edits made to the original file while the conversation is open can be visible to the conversation. In Claude Desktop 20.12914.0 or later, this folder also holds a copy of each long text that the user pastes into a message, in tasks and in chats where Claude can run commands.
* `outputs/`: files Claude creates during the conversation (its scratch space)

Deleting a conversation's session state file and working directory removes all of this.

Conversation content leaves the device by these routes:

* Inference requests to your configured provider
* Web search queries to your configured search backend, and web access your egress configuration allows
* [Sandbox network access](/docs/third-party/claude-desktop/chat#sandbox-network-access)
* Connector tool calls permitted by your `toolPolicy` configuration and the user's approvals
* Telemetry to your own collector, if you have enabled [content capture](/docs/third-party/claude-desktop/telemetry-export#content-capture)
* The zip files that users export, if you have [turned on export](/docs/third-party/claude-desktop/move-to-new-device#turn-on-export-and-import), and any copy that you make
* The memory dumps that [Windows Error Reporting](#windows-error-reporting) can upload
* The [hooks](/docs/third-party/claude-desktop/hooks#plugin-hooks) and [mods](/docs/third-party/claude-desktop/code-mods#claude-code-mods) of a plugin that the conversation loads, which receive prompts and tool results. A hook's command and a mod's code run on the device as the user, outside the sandbox, and `allowedEgressHosts` and your tool policies don't apply to the requests that they make themselves.

Security reviews most often ask about the following in Chat:

* **Claude can read and update memory in Chat.** In Claude Desktop 20.3155.0 or later, Claude uses the user's [memory](#memory) in a conversation outside a project, and the project's memory in a conversation inside a project. In Claude Desktop 20.10192.0 or later, except in Claude for Government, Claude can by default also [read the user's memory inside a project, and a project's memory outside it](#project-memory). Before Claude Desktop 20.3155.0, and in Claude for Government, Claude uses memory only in conversations inside a project. See [What a Chat conversation can reach](/docs/third-party/claude-desktop/chat#what-a-chat-conversation-can-reach).
* **Project folders are read-only.** See [Project folders in Chat](/docs/third-party/claude-desktop/chat#project-folders-in-chat).
* **Claude can search past chats.** In Claude Desktop 19.56994.0 or later, Claude can search and read the user's other chats and tasks on the device, unless the user or you turn that off. See [Access between chats and tasks](#access-between-tasks). Each search, by Claude or by the user, scans the per-session files on the device on demand. There is no index of conversation content, server-side or local. Each conversation's files stay in a directory of their own.
* **The advanced file analysis sandbox writes only inside the session directory.** The sandbox writes only to the conversation's `outputs/` directory. Commands in the sandbox can reach the hosts in `allowedEgressHosts`, as described under [Sandbox network access](/docs/third-party/claude-desktop/chat#sandbox-network-access). For what the sandbox can read, see [Advanced file analysis](/docs/third-party/claude-desktop/chat#advanced-file-analysis).

## Access between chats and tasks

Claude can read the user's other chats and [tasks](/docs/third-party/claude-desktop/unified-claude#what-users-see-with-unified-claude) on the device without asking first. What Claude reads becomes part of the conversation, which goes to your inference provider. Claude uses a search or a list of tasks, and neither one reaches Code sessions. Before Claude Desktop 19.56994.0, Claude has only the list of tasks.

In a task, Claude can also find, open, and change the live artifacts, designs, and slide decks that other sessions made on the device. In Claude Desktop 20.3155.0 or later, Claude can do the same in a chat. In a chat, Claude makes most of these changes without asking, and asks first in cases such as a live artifact that can use connectors. Before Claude Desktop 20.3155.0, Claude reaches in a chat only the artifacts that the chat itself made.

### Turn off access between chats and tasks

To turn off the search and the list of tasks for everyone, add these tool names to [`disabledBuiltinTools`](/docs/third-party/claude-desktop/configuration#disabledbuiltintools) in the [configuration source that applies on the device](/docs/third-party/claude-desktop/configuration-format#which-configuration-source-applies-on-a-device):

```json theme={null}
[
  "mcp__session_info__list_sessions",
  "mcp__session_info__read_transcript"
]
```

Either name turns off the search, and `mcp__session_info__read_transcript` also removes [project chats](#project-chats). While `disabledBuiltinTools` lists one of these names, Claude can't open, in a chat, the live artifacts, designs, and slide decks that other sessions made. In a task, Claude can still open them.

* **To keep project chats**: list `mcp__session_info__conversation_search` instead of those two names. In Claude Desktop 20.3155.0 or later, this name turns off both the search and the list of tasks, and Claude can still read a project's threads in its project chat. In Claude Desktop 20.12914.0 or later, even with this name listed, Claude in a thread can also read the thread's project chat and that chat's other threads. In a chat, Claude then also can't open the live artifacts, designs, and slide decks that other sessions made. Before Claude Desktop 20.3155.0, this name turns off only the search.
* **To let each user choose**: list none of these names. In Claude Desktop 19.56994.0 or later, a user can go to **Settings > Your Claude** and turn off **Search and reference chats**. That stops both the search and the list of tasks in the user's own chats and tasks. In Claude Desktop 20.12914.0 or later, Claude can still read a thread's [project chat](#project-chats) and that chat's other threads from the thread. The toggle doesn't cover live artifacts, designs, and slide decks: in Claude Desktop 20.3155.0 or later, Claude can still open and change those of other sessions in a chat.

The **Search and reference chats** toggle starts on, except in a [HIPAA-ready](https://support.claude.com/en/articles/13296973-hipaa-ready-enterprise-plans) organization on the [Enterprise Admin Console](/docs/third-party/claude-desktop/admin-console). A toggle that starts off stops only the search, so in a task Claude can still list and read the user's other tasks, and in a chat Claude can still open the artifacts of other sessions. To stop both, list both names from the JSON example.

### What the search and the list of tasks reach

With [Unified Claude](/docs/third-party/claude-desktop/unified-claude), conversations that start from the home screen are usually tasks. The search and the list of tasks reach different sessions:

| Scope | Search | List of tasks |
| - | - | - |
| Where Claude can use it | In a chat or a task | In a task |
| Finds tasks | Yes | Yes |
| Finds chats | Yes | No |
| Finds archived sessions | Yes | No |
| Finds runs of [scheduled tasks](/docs/third-party/claude-desktop/scheduled-tasks) | No | Yes |
| Keeps [projects](/docs/cowork/guide/projects) apart | Yes | No |

In both cases, Claude reads what the user and Claude wrote. These details apply to the search, with which Claude can also list recent chats and tasks and read one:

* **Projects**: in a project, Claude finds only that project's chats and tasks. Outside a project, Claude finds only those that are in no project.
* **Attachments and tools**: Claude also reads the names of attached files, text that the user added to a message (such as pasted text), and the names of the tools that Claude used with the paths of their files. Claude doesn't get the tools' results. In Claude Desktop 20.24353.0 or later, Claude does get the tools' input, such as commands and the text of files that Claude wrote. The app masks some passwords and keys in that input, but not all.
* **Links**: in Claude Desktop 20.10192.0 or later, the user can ask Claude for a link to a chat or task that the search found. When the user clicks the link, the chat or task opens in Claude Desktop.
* **Scheduled runs, [project chats](#project-chats), and their threads**: Claude can't search from these sessions, and the search doesn't find them.
* **Tasks and chats [without memory](#memory-controls-for-users)**: Claude can't search from such a task or chat, but other chats and tasks can find it. In Claude Desktop 20.10192.0 or later, Claude also can't use the list of tasks from such a task.
* **Chats and tasks that a safety check stopped**: in Claude Desktop 20.3155.0 or later, the search leaves out a chat or task in which a safety check blocked Claude's reply, unless another attempt got past the block.

### Project chats

With Claude Desktop 18.57950.1 or later, where tasks run on the device and you set [`projectCoordinatorEnabled`](/docs/third-party/claude-desktop/configuration#projectcoordinatorenabled) to `true` in the [configuration source that applies on the device](/docs/third-party/claude-desktop/configuration-format#which-configuration-source-applies-on-a-device), each project has a project chat, in which Claude starts a thread for each piece of work and reads what the threads write. The key is off until you set it.

* **Threads**: a thread is a task of the project, and up to five threads of a project work at a time. In Claude Desktop 20.12914.0 or later, a project can go over five until the threads at work in all projects reach one for each 3 GB of the device's memory, or six on a device with less than 18 GB
* **Files of a deleted thread**: in Claude Desktop 20.3155.0 or later, when a user deletes a thread on the project's page, the app first copies the files that Claude made in the thread to the project's folder, where they stay. If the app can't keep the files, the app tells the user before it deletes the thread that the files are deleted too
* **Permission mode**: in Claude Desktop 19.56994.0 or later, a project chat starts in **Auto** where [`autoModeEnabled`](/docs/third-party/claude-desktop/configuration#automodeenabled) is `true` and the model can run Auto mode, unless the user has picked another mode for that chat. This includes the project chats that users already have. Before that release, and where the key is `false` or unset, a project chat starts in **Manual**.
* **Approvals**: a thread starts in the project chat's permission mode, but never in **Skip all approvals**, and only the user answers its approval prompts
* **Web access**: in Claude Desktop 20.10192.0 or later, Claude can use [Web Search and Web Fetch](/docs/third-party/claude-desktop/web-tools) in a project chat, under the same settings as in a task. In an earlier version, Claude uses them only in the project's threads
* **Automatic turns**: when a thread ends, or when a reminder that the user set on a thread comes due, Claude Desktop starts a turn in the project chat by itself. The project chat's permission mode decides whether Claude asks the user before it starts another thread in that turn. In Claude Desktop 20.12914.0 or later, Claude also starts threads in that turn without asking in **Manual** and **Accept edits** mode, unless you set [`autoModeEnabled`](/docs/third-party/claude-desktop/configuration#automodeenabled) to `false`. In these two modes, Claude also steers existing threads without asking. In Claude Desktop 20.24353.0 or later, Claude steers them without asking even if `autoModeEnabled` is `false`, from the project chat or from another thread. What one thread reports can therefore set another to work with nobody asked. In **Auto**, the safety classifier decides in the automatic turn. Each thread still asks as its own mode says.

If you turn the key off again, users keep their projects and tasks, but a project chat becomes read-only and shows **Project chats are turned off**. A thread that is at work goes on. The project's scheduled tasks keep running unless you set [`scheduledTasksEnabled`](/docs/third-party/claude-desktop/configuration#scheduledtasksenabled) to `false`, which stops all scheduled tasks. Project chats also take no messages when you hide Projects by setting [`projectsEnabled`](/docs/third-party/claude-desktop/configuration#projectsenabled) to `false`, and projects have no project chat where `disabledBuiltinTools` lists `mcp__session_info__read_transcript`.

## Credentials

Credentials are handled according to how they're delivered:

* **Managed configuration** (for example, `inferenceGatewayApiKey`, `inferenceBedrockBearerToken`): read from the OS preference store or registry at launch and held in memory.
* **API keys saved in the in-app configuration window**: stored in the `configLibrary/` files, encrypted with the operating system's secure storage where the app can use it (Keychain on macOS, DPAPI on Windows, GNOME Keyring or KWallet on Linux). Requires Claude Desktop 4.4212.0 or later, which also encrypts a key that an earlier version saved, at the next launch where secure storage is available. See [Unreadable saved API keys](#unreadable-saved-api-keys).
* **OAuth tokens** (in-app Google sign-in, MCP servers with `oauth: true` in `managedMcpServers` or in an `org-plugins/` plugin): stored in the application-data directory, encrypted with the operating system's secure storage (Keychain on macOS, DPAPI on Windows, GNOME Keyring or KWallet on Linux). On Linux without an unlocked keyring, Claude Desktop 20.10192.0 or later keeps these tokens only in memory, until the user quits the app. Claude Desktop 20.12914.0 or later does the same on a Mac whose keychain can't be opened, and on Windows while secure storage isn't available. While secure storage isn't available, Code sessions don't get the environment variables that the user saved in the app's settings (except `CLAUDE_CONFIG_DIR` in Claude Desktop 20.24353.0 or later), and on a Mac or on Windows the built-in browser keeps cookies and other website data only in memory. A restart of the app can bring secure storage back, so have the user try that first.
* **[Sign-ins to plugin servers](/docs/third-party/claude-desktop/plugin-mcp-servers#sign-in-to-a-plugin-server)**: the OAuth tokens from a sign-in outside **Code** are stored as follows, and any program that runs under the user's OS account can read them:

  * **Windows and Linux**: an unencrypted `.credentials.json` file under `plugin-mcp-auth/` or `connectors/*/plugin-mcp/` in the application-data directory
  * **macOS**: the login keychain, or that file if the keychain rejects the write

  The tokens from a sign-in in **Code** are in [Claude Code's own credential store](https://code.claude.com/docs/en/authentication#credential-management).
* **Secret plugin settings**: a plugin can ask the user for a value that it marks as sensitive, such as an API key. A value entered in **Code** is in [Claude Code's own credential store](https://code.claude.com/docs/en/authentication#credential-management):
  * **Linux, and Windows by default**: an unencrypted file
  * **macOS**: the login keychain, or that file if the keychain rejects the write
* **Credential-helper output**: held in memory for `inferenceCredentialHelperTtlSec` seconds, then discarded and re-fetched.

### Transient credential files

Processes that cannot receive credentials through an in-memory channel read them from short-lived files that the app writes for them. All of these files are created with owner-only permissions and are cleaned up automatically:

| Path (within the application-data directory) | Contents | Lifecycle |
| - | - | - |
| `ccd-session-secrets/<session-id>/` | The short-lived AWS credentials files of a session on Amazon Bedrock or Claude Platform on AWS with [in-app AWS sign-in](/docs/third-party/claude-desktop/bedrock#in-app-aws-sign-in). A session on Google Cloud's Agent Platform writes no file here. The directory is created with owner-only permissions (mode `0700` on macOS; per-user ACLs on Windows). | Created when the session starts; removed when the session ends; the whole directory is swept at each launch, at each quit, and when the user signs out of the inference provider. |
| `cli-probe/` | The same kind of AWS credentials files, for **Test connection** in the in-app configuration window. | Removed when the test ends, and at each quit. |

### Unreadable saved API keys

An encrypted API key can be decrypted only through the secure storage of the OS user account that saved it, so a copy of the `configLibrary/` files alone can't be decrypted elsewhere. Where that account's secure storage moves with the user, for example in a Windows roaming profile that carries the user's DPAPI keys, the key also decrypts on the other device.

When Claude Desktop can't decrypt the key that its connection uses, it shows the banner **Claude can’t read your saved key** and doesn't start sessions. Connectors set in the same saved configuration aren't listed or started until the app can decrypt the key. The saved file stays as it is.

Have the user enter the key again in the in-app configuration window, then restart the app, after any of these:

* **The data moves without its secure storage**: the application-data directory is copied or restored to another device or another OS user account, for example by a setup script, disk image, or profile template
* **A Windows profile changes**: the profile is rebuilt, roams without the user's DPAPI keys, or belongs to a local account whose password an administrator reset
* **The macOS login keychain is reset**
* **The Claude Safe Storage item is removed from the macOS keychain**
* **The desktop environment changes on Linux**: a key saved under GNOME Keyring can't be decrypted in a KDE session, or the reverse
* **The app is rolled back**: versions earlier than Claude Desktop 4.29.0 send the encrypted text as the key, and the provider refuses it

These cases call for something else:

* **Windows profiles that don't keep the user's DPAPI keys between sign-ins**: the user has to enter the key at each sign-in, so deliver the key through managed configuration instead
* **Secure storage that isn't available as the app launches**: have the user restart the app once secure storage is available. They don't need to enter the key again. For example, on Linux the app can start at login before the keyring does.
* **A macOS keychain that the app can't access as it launches**: this happens, for example, when the user dismisses the keychain prompt. Have the user restart the app, and enter their password or click **Allow** if macOS asks. If the banner stays, have the user enter the key again.
* **A key entered again while secure storage isn't available**: the app saves the key unencrypted and uses it after a restart. At the next launch where secure storage is available, the app encrypts the key, so a later launch without secure storage shows the banner again.
* **Devices with no secure storage that the app can use**, such as Linux without GNOME Keyring or KWallet: the key stays unencrypted, and the configuration window shows **This key is saved unencrypted on this computer.** under the key
* **Tools that read or write the `configLibrary/` files**: a tool that reads the key gets the encrypted value. Don't write that value into another device's files, a managed profile, or a bootstrap response. A tool that writes an unencrypted key still works, and the app encrypts that key at the next launch where secure storage is available.

An API key that managed configuration delivers is never stored in the `configLibrary/` files or encrypted by the app, so it can't become unreadable this way. For users who don't have the key, deliver it through [managed configuration](/docs/third-party/claude-desktop/mdm), or send them an exported **JSON config** file to [import](/docs/third-party/claude-desktop/in-app-configuration#set-up-a-device-without-mdm). Where users type a key in, keep it somewhere they can get it again.

## Automatic deletion of idle sessions

By default, chats, tasks, and Code sessions stay on the device until the user deletes them, except [incognito chats](/docs/third-party/claude-desktop/unified-claude#let-users-start-incognito-chats). To delete them after a period without activity, set [`chatSessionRetentionDays`](/docs/third-party/claude-desktop/configuration#chatsessionretentiondays), [`taskSessionRetentionDays`](/docs/third-party/claude-desktop/configuration#tasksessionretentiondays), or [`codeSessionRetentionDays`](/docs/third-party/claude-desktop/configuration#codesessionretentiondays) to a number of days from 1 to 3650. Each key covers one kind of session, and a kind you leave unset is kept until the user deletes it. On a [Claude apps gateway](https://code.claude.com/docs/en/claude-apps-gateway), and before Claude Desktop 19.28495.0, use `coworkSessionRetentionDays`, the earlier name of `taskSessionRetentionDays`.

Idle time counts from the session's last activity, such as a message, or from when the app imported the session, whichever is later. In Claude Desktop 20.10192.0 or later, opening a chat or a task also counts as activity. Before Claude Desktop 20.10192.0, opening one counts as activity only until the app quits. Pinned sessions aren't exempt. Before Claude Desktop 6.28899.6, the app can delete an imported Code session soon after the import if the session's last activity is older than the period.

> [!WARNING]
>
> If you set `chatSessionRetentionDays` or `taskSessionRetentionDays`, Claude Desktop 6.28899.2 and later delete idle chats and tasks that earlier versions keep past the period you set. The app can delete many of them at once, shortly after it first starts on 6.28899.2 or later. Users see no notice, and deleted sessions can't be recovered.
>
> Earlier versions keep an idle chat or task for one more period after actions such as these, which Claude Desktop 6.28899.2 and later don't count as activity:
>
> * **Turning a connector or tool on or off**: from Claude Desktop 3.1623.0 until 6.28899.2, when a user does this, the app can keep all of that user's idle chats and tasks
> * **Renaming or pinning a chat or task without sending a message**: this affects only that chat or task
>
> If you want those sessions deleted, you don't need to do anything. To keep some users' sessions, make the change described under [Keep sessions for some users](#keep-sessions-for-some-users) now, before their devices update.

With [Unified Claude](/docs/third-party/claude-desktop/unified-claude) on, a conversation started from the home screen is a task on every device that [can run tasks](/docs/third-party/claude-desktop/unified-claude#what-users-see-with-unified-claude). From Claude Desktop 20.3155.0, that includes devices that can't run Claude's virtual machine. From Claude Desktop 20.10192.0, that also includes Windows devices with the legacy `.exe` install. `taskSessionRetentionDays` covers such a conversation along with users' other tasks, and `chatSessionRetentionDays` still covers Chat conversations. While `taskSessionRetentionDays` is unset, neither key deletes a home-screen conversation that is a task, even if `chatSessionRetentionDays` is set. If you use `chatSessionRetentionDays`, keep it and set `taskSessionRetentionDays` as well.

### Chats and tasks in a project

In Claude Desktop 20.10192.0 or later, the chats and tasks of a [project](/docs/cowork/guide/projects) stay until nobody has used the project for the period, so some of them stay longer than the period. The app then deletes them, and keeps the project. Before Claude Desktop 20.10192.0, the app deletes each chat and task by its own idle time, even if the project is in use.

* **What counts as use of the project**: for example, a message in one of its chats or tasks, opening one of them or the project's page, a change to the project's name, instructions, or folders, a file that the user adds or removes in the app, and a run of one of its scheduled tasks. Code sessions don't count, and neither does a change that another program makes to the project's files.
* **What also keeps the chats and tasks**: a scheduled task in the project that is on, unless you set [`scheduledTasksEnabled`](/docs/third-party/claude-desktop/configuration#scheduledtasksenabled) to `false`. A reminder that the user set on one of the project's threads keeps them until the period has passed after the time of the reminder. In Claude Desktop 20.12914.0 or later, so does a reminder that [Claude set](/docs/third-party/claude-desktop/scheduled-tasks#reminders-that-claude-sets-in-a-task) in one of the project's tasks
* **Each period on its own**: the app applies `chatSessionRetentionDays` to the project's chats and `taskSessionRetentionDays` to its tasks, so the chats can go before the tasks
* **Runs of scheduled tasks**: the app deletes a run by the run's own idle time, also while the project is in use. Where [project chats](#project-chats) are on, the runs stay with the project's other tasks instead.
* **A chat or task that leaves its project**: if the user takes it out of the project, or deletes the project, a new period starts for the chat or task

### What automatic deletion removes

The app deletes whole sessions in the background:

* **Chats**: the app deletes a chat, its copies of attached files, its outputs, and the live artifacts (interactive pages) that Claude created in the chat, except the artifacts that the next two bullets say stay. The live artifacts of chats deleted before Claude Desktop 4.16336.0 stay on the device.
* **Artifacts that are still in use**: in Claude Desktop 20.10192.0 or later, when automatic deletion deletes a chat, a live artifact, a design, or a deck that the chat made stays if the user or Claude opened or changed it within the period that `chatSessionRetentionDays` sets. The app deletes the artifact later, once nobody has opened or changed it for that period. While a run of a scheduled task is due or under way, the app keeps these artifacts for up to 30 days longer. Claude Desktop 20.12914.0 or later also keeps them, for no more than the same 30 days, after a scheduled task's run fails, or starts without one of the task's folders or without your bootstrap server's settings, until a run of that task ends well. Before Claude Desktop 20.10192.0, automatic deletion deletes the artifact with the chat, even if the artifact is still in use.
* **Artifacts that several chats changed**: in Claude Desktop 20.3155.0 or later, a live artifact, a design, or a deck that a chat made can stay after that chat is deleted:
  * **Automatic deletion**: an artifact that another chat has also changed is deleted with the last of those chats, or later if the artifact is still in use. Before Claude Desktop 20.10192.0, a change made in a task or a Code session doesn't keep the artifact.
  * **Deletion by the user**: an artifact that another chat, a task, or a Code session has also changed stays. If another chat has changed it, automatic deletion can still delete it with the last of those chats.
* **Tasks**: the app deletes a task, its copies of attached files, and its outputs. The task's live artifacts stay. A home-screen conversation that is a task is deleted the same way, and its live artifacts stay.
* **[Designs and slide decks](/docs/third-party/claude-desktop/design-and-slides)**: when the app or the user deletes a chat, the app also deletes the designs and decks made in the chat, if `artifactsEnabled` is `true` at that time. A design or a deck stays in the cases that the bullets on artifacts that are still in use and on artifacts that several chats changed describe.
  * A copy that the user made of a design or deck with **Duplicate** isn't deleted with the chat, and stays on the device until the user deletes the copy.
  * In Claude Desktop 20.24353.0 or later, a design or deck can stay in other cases too, and some stay past the period. For example, when the user deletes a chat, the app keeps a deck that the user had worked on before the chat began, and a design that a remaining deck shows.
  * The designs and decks made in a task, in a home-screen conversation that is a task, or in a Code session stay on the device until the user [deletes them](/docs/third-party/claude-desktop/design-and-slides#use-design-and-slides).
* **Code sessions**: the app deletes a session and its conversation.
  * **Working folder**: the app also removes the session's [Git worktree](https://code.claude.com/docs/en/worktrees), except in some cases, such as when the worktree has uncommitted changes or the session is pinned. Other files in a working folder that the user chose stay.
  * **A session that another session came from**: in Claude Desktop 20.3155.0 or later, the app keeps an idle session, also past the period, while a session that was forked or started from it is in use or hasn't been idle for the period itself
  * **Addresses visited in the built-in browser**: in Claude Desktop 20.3155.0 or later, the app also deletes the [visited addresses](/docs/third-party/claude-desktop/browser#site-approvals-and-protections-in-the-built-in-browser) that are older than the period
  * **A session started without choosing a folder**: the app also deletes the private folder that it made, with every file in it. In Claude Desktop 19.28495.1 or later, the app keeps such a session and its folder while any file in the folder has changed within the period. If another session still uses that folder, the folder stays.
  * **On an SSH host or in WSL**: sessions aren't affected, unless you set [`codeSessionRetentionIncludeSshAndWsl`](/docs/third-party/claude-desktop/configuration#codesessionretentionincludesshandwsl) to `true`. Even with that key, every file on the SSH host or inside the WSL distribution stays, including worktrees and Claude Code's own transcripts. See [Delete idle SSH and WSL sessions](#delete-idle-ssh-and-wsl-sessions).
* **Task folders with no session record**: if both `chatSessionRetentionDays` and `taskSessionRetentionDays` are set, the app also deletes the folder of a new task that stopped before the app saved it, once nothing in the folder has changed for the longer period.
* **Code sessions from the terminal**: a session that the user resumes in **Code** from Claude Code in the terminal, or imports with **Help > Troubleshooting > Import Claude Code CLI Sessions…**, uses the terminal's own transcript in `~/.claude/projects/`, not a copy. When the app deletes the session, it deletes that transcript too, except in some cases, such as when Claude Code is running the conversation or wrote to the transcript in the last `codeSessionRetentionDays` days.

The app keeps each project, with its files, instructions, and memory, and keeps the user's memory. Files that Claude made in a project's chats and tasks, and didn't save in the project's folders, are outputs of those chats and tasks, so the app deletes them too. A session that is running or open on screen is skipped until a later pass. On a device that gets its configuration from a server, the app stops deleting idle sessions shortly after it loses contact with that server.

### Delete idle SSH and WSL sessions

To have `codeSessionRetentionDays` also cover Code sessions on an SSH host or in WSL, set `codeSessionRetentionIncludeSshAndWsl` to `true` in the same source as `codeSessionRetentionDays`. Users get no warning and no notice, and the app can't restore a deleted session.

Requires Claude Desktop 18.19841.0 or later. Update each device before you add `codeSessionRetentionIncludeSshAndWsl`, because a version that doesn't recognize the key [can turn off other settings](/docs/third-party/claude-desktop/mdm#keys-that-an-earlier-version-does-not-recognize). On a Linux device, such a version can also leave automatic deletion of idle sessions off.

* **What the app deletes**: the session and the app's copy of its conversation on the user's device. The app also deletes pinned sessions.
* **When**: once the session has been idle for the period plus 7 days. The app deletes sessions that have already been idle that long at its first pass after `codeSessionRetentionIncludeSshAndWsl` reaches the device, which can be within minutes.
* **On the host**: on an SSH host that the app is connected to, the app first ends the session's Claude Code process if the app knows of no work in that process. Any work in that process that the app can't see ends with that process. The app can be connected to a host without a user opening a session, because the app reconnects, when it starts, to the hosts that the user used most recently, however long ago that was. In WSL, the app doesn't end the process.
* **What delays the deletion**: in a session on an SSH host, a background command or a scheduled task that the app knows of delays the deletion, and so does a message that is waiting to be sent. A Claude Code process also delays the deletion if the app can't end that process, because the host isn't connected or the session is in WSL. The delay usually lasts until the session has been idle for the period plus 37 days, and then the app deletes the session anyway. If the app is connected to the SSH host at that point, the app first ends the process, which also stops the process's background commands. Messages that are waiting to be sent and unsaved edits are lost, and a process that the app couldn't end can keep running on the host or in the WSL distribution.
* **What stays**: every file on the host or inside the WSL distribution, including project files, worktrees, and Claude Code's own transcripts. A WSL distribution is on the user's device, so a WSL session's conversation stays on that device. By default, Claude Code keeps these transcripts at any age, and you can [give them an age limit](#limit-the-age-of-ssh-and-wsl-transcripts).
* **What a user can resume**: where [resuming a saved session](/docs/third-party/claude-desktop/ssh-bedrock#where-resuming-a-saved-session-is-available) is available, a user can start a new session from a transcript that is still on the host. The app then copies the conversation back to the device. If the host or the WSL distribution no longer has the transcript, the conversation is gone.

To keep some users' sessions, see [Keep sessions for some users](#keep-sessions-for-some-users). To stop deleting SSH and WSL sessions, remove `codeSessionRetentionIncludeSshAndWsl` or set it to `false`.

### Limit the age of SSH and WSL transcripts

To [give Claude Code's own transcripts an age limit](https://code.claude.com/docs/en/claude-directory#cleaned-up-automatically), set `cleanupPeriodDays` in [Claude Code managed settings](https://code.claude.com/docs/en/managed-settings) or [`desktopSessionCleanupPeriodDays`](https://code.claude.com/docs/en/settings-reference#desktopsessioncleanupperioddays) in Claude Code's user or managed settings, on each SSH host and in each WSL distribution.

If you use managed settings, follow [Add a key to Claude Code managed settings](/docs/third-party/claude-desktop/code-managed-settings), because new managed settings can replace Claude Desktop's policy, including the sandbox.

### Keep sessions for some users

> [!WARNING]
>
> `sessionRetentionHold` is deprecated. Claude Desktop stopped reading it at 12:00 PM Pacific Time on December 17, 2026. The app deletes the idle sessions of the users that the key covered, under the periods that are set for them. Deleted sessions can't be recovered.
>
> If you use `sessionRetentionHold`, do the following. On a Claude apps gateway, and for devices before Claude Desktop 19.28495.0, use `coworkSessionRetentionDays`, the earlier name of `taskSessionRetentionDays`.
>
> 1. Change `chatSessionRetentionDays`, `taskSessionRetentionDays`, and `codeSessionRetentionDays` for the same users now, as described under [Keep sessions for some users](#keep-sessions-for-some-users).
> 2. If the hold is in the catch-all policy (`match: {}`) of a Claude apps gateway, it also covers the users of every other policy that leaves `sessionRetentionHold` out. If it is in the organization-wide settings of the Enterprise Admin Console, it also covers the users of every per-group permission policy that leaves it out. In either case, set all three keys to `3650` where the hold is and in every policy that sets any of the three keys. You don't need to add a policy or change the order of your policies.
> 3. Once the change has reached the devices of every user that the hold covers, remove `sessionRetentionHold`.

To keep some users' idle sessions from being deleted, for example under a legal hold, change `chatSessionRetentionDays`, `taskSessionRetentionDays`, and `codeSessionRetentionDays` for those users. If your configuration has `coworkSessionRetentionDays`, the earlier name of `taskSessionRetentionDays`, change the value under that name. If it has both names, change both values. Make the change in the source that their devices get their configuration from:

* **[Bootstrap server](/docs/third-party/claude-desktop/bootstrap) or [MDM profile](/docs/third-party/claude-desktop/mdm)**: if those users' devices use a bootstrap server, make the change in the server's response, because the app then ignores these keys in the MDM profile. Set the three keys to `3650`, the longest period, or leave them out, which keeps sessions until the user deletes them.
* **MDM profile on macOS**: if those users' Macs get these keys from an MDM profile and have a [machine profile](/docs/third-party/claude-desktop/mdm#4-deploy-the-configuration) for the app, make the change in the machine profile, then remove the three keys from any user profile.
* **[Enterprise Admin Console](/docs/third-party/claude-desktop/admin-console)**: set the three keys to `3650` in a [per-group permission policy](/docs/third-party/claude-desktop/admin-console#per-group-permission-policies) for those users' group. Rank that policy above their other policies. If the policy leaves a key out, those users keep the period that they had. To keep every user's sessions, set the three keys to `3650` in the organization-wide settings and in every per-group permission policy that sets any of them.
* **[Claude apps gateway](https://code.claude.com/docs/en/claude-apps-gateway)**: set all three keys to `3650` in the `desktop` block of a policy that matches only those users, and put that policy before every other policy that matches them. There, use `coworkSessionRetentionDays`, the earlier name of `taskSessionRetentionDays`.
  * If this policy leaves one of the keys out, those users can [get a shorter period for it from a policy listed after it](https://code.claude.com/docs/en/claude-apps-gateway-config#claude-desktop-overlay), such as the catch-all policy.
  * By default, the gateway applies only the [first policy that matches a user](https://code.claude.com/docs/en/claude-apps-gateway-config#managed), and takes any setting that policy leaves out from the catch-all policy. Copy into this policy any other settings that those users need.
  * To keep every user's sessions, set all three keys to `3650` in the catch-all policy, keep it last, and set them to `3650` in every other policy that sets any of the three keys.

A running app finds a change on a server at its next [configuration check](/docs/third-party/claude-desktop/configuration-format#when-a-configuration-change-on-a-device-takes-effect) (every 10 minutes by default), and a change to an MDM profile once the profile reaches the device. It then stops deleting under the old period, without a restart. Until then, it can still delete sessions under the old period.

Other deletions continue, such as these:

* **By users**: users can delete their own sessions, for example from the sidebar. In the [**Storage** window](#how-users-free-up-disk-space), they can delete inactive chats and tasks and remove the Git worktrees of Code sessions, including uncommitted changes and files that Git ignores.
* **By Claude Code**: [Claude Code's own cleanup](https://code.claude.com/docs/en/claude-directory#cleaned-up-automatically) deletes some of its older files, such as checkpoints and large tool outputs. If [Claude Code managed settings](https://code.claude.com/docs/en/managed-settings) set `cleanupPeriodDays`, it also deletes Code session conversations older than that number of days. Other Claude Code settings can also give those conversations an age limit, such as [`desktopSessionCleanupPeriodDays`](https://code.claude.com/docs/en/settings-reference#desktopsessioncleanupperioddays) in user or managed settings.

For users whose sessions you must keep, also make these changes to Claude Code's settings, and deploy them together:

* Set `cleanupPeriodDays` to `36500` in the Claude Code managed settings on their devices, in server-managed settings or a Claude apps gateway's `code` settings too if their Code sessions get them, and on each SSH host or WSL distribution where they run Code sessions.
* Where a device, host, or distribution has no Claude Code managed settings yet, also set `parentSettingsBehavior` to `"merge"` in the settings that you create, so that Claude Code still applies the [managed policy](/docs/third-party/claude-desktop/code-keys#applied-as-managed-policy) that Claude Desktop supplies. Follow [Add a key to Claude Code managed settings](/docs/third-party/claude-desktop/code-managed-settings).
* If developers on those devices sign in to the Enterprise Admin Console from Claude Code, also set `forceLoginOrgUUID` to your organization's ID in those settings, as described under [Keep managed settings beside the console](/docs/third-party/claude-desktop/admin-console-claude-code-reference#keep-managed-settings-beside-the-console), because otherwise Claude Code ignores your console settings on those devices.

Claude Code then keeps the conversations, checkpoints, and large tool outputs of those users' sessions.

## How users free up disk space

The **Storage** window shows how much disk space Claude uses on the device. To open it, users go to **Settings > Desktop app** and click **Manage** next to **Storage**. They can also enter `/storage` in the message box in the Claude or Code tab. The window requires Claude Desktop 3.6556.1 or later.

In the window, users can free up disk space that their own sessions use on the device, except for pinned sessions:

* **Chats and tasks**: the app deletes inactive ones, including runs of scheduled tasks, together with the files, live artifacts, designs, and slide decks that [automatic deletion](#what-automatic-deletion-removes) deletes with a chat or task. In Claude Desktop 20.3155.0 or later, an artifact that another chat, a task, or a Code session has also changed stays, as when the user deletes the chat. In Claude Desktop 20.10192.0 or later, the window deletes a chat's artifacts even if they're still in use, which automatic deletion doesn't do. The window also deletes inactive chats and tasks of a project that is in use. Where [project chats](#project-chats) are on, the window in Claude Desktop 20.10192.0 or later first copies the files that Claude made in a project's thread to the project's folder. If the window can't copy the files, it keeps the thread. Other files stay too, such as a task's live artifacts, designs, and slide decks, the rest of `~/Claude/`, and files in folders that the user connected.
* **Code sessions**: the user selects sessions in a list, and the app removes their [Git worktrees](https://code.claude.com/docs/en/worktrees), including files that Git ignores. The list leaves out worktrees that the app can't safely remove and those of sessions that are running or open. If a selected worktree has uncommitted changes, the app asks the user to confirm, and then those changes are lost. The sessions and their conversations stay. Before Claude Desktop 6.28899.2, the user could also use the window to delete inactive Code sessions and their conversations.

Users can't undo these deletions.

When the disk that holds the application-data directory has less than 10 GB free, the app shows a **Low disk space** notice. Users can click **Manage storage** in the notice to open the **Storage** window.

You can't hide the **Storage** window or the **Low disk space** notice with a configuration key.

## Move a user to a new device

You can [move a user's Claude Desktop data to a new device](/docs/third-party/claude-desktop/move-to-new-device) with an export or a copy:

* **Export**: review [what can leave and enter a device](#what-can-leave-and-enter-a-device), [turn on export and import](/docs/third-party/claude-desktop/move-to-new-device#turn-on-export-and-import), or [fix the `UNPACK_FOLDER_BLOCKED` error](/docs/third-party/claude-desktop/move-to-new-device#fix-the-unpack_folder_blocked-error)
* **Copy**: check [what a copy moves and requires](/docs/third-party/claude-desktop/move-to-new-device#move-data-with-a-copy), then [copy the data to the new device](/docs/third-party/claude-desktop/move-to-new-device#copy-the-data-to-the-new-device)

## What can leave and enter a device

You [turn on export and import](/docs/third-party/claude-desktop/move-to-new-device#turn-on-export-and-import) with `exportEnabled` and `enabled` under [`claudeAiImport`](/docs/third-party/claude-desktop/configuration#claudeaiimport). `exportEnabled` works only when `enabled` is on.

> [!WARNING]
>
> The zip file isn't encrypted. Sessions, project files, designs, slide decks, memory, scheduled tasks, skills, plugins, and the arguments of local MCP servers are copied as they are, with any passwords or API keys written in them. Sign-ins, connector tokens, saved provider API keys, and the values of environment variables for the local MCP servers that users added stay on the old device. Tell users to import only their own exports, to keep the file private, and to delete every copy when they no longer need it.

### What an export file contains

With `exportEnabled`, users can export their data to a zip file anywhere they can save files. The file contains:

* Sessions with attached and output files
* Projects, and the files of each project's folder directly inside the **Projects** folder of the user's Claude files folder (`~/Claude/Projects` by default). If the user chose several folders there for a project, the export includes only the first. The export also includes the files that the user added under **Files**, and the folders there that [**Merge into existing**](/docs/third-party/claude-desktop/import#if-a-project-already-exists) added. In Claude Desktop 20.24353.0 or later, the export also covers project folders in a `Claude/Projects` folder that the app [created inside an allowed folder](/docs/third-party/claude-desktop/local-access#workspace-folder-allowlist).
* Memory, scheduled tasks, saved skills, uploaded plugins, and some app preferences
* The commands, arguments, and environment variable names of local MCP servers
* The paths of the other folders that projects use, and of the folders and files that scheduled tasks use
* [Designs and slide decks](/docs/third-party/claude-desktop/design-and-slides), without the comments on them, even while `artifactsEnabled`, `artifactsDesignEnabled`, or `artifactsSlidesEnabled` is off. For each design or deck, the file holds the files of up to five saves and the design's or deck's uploads, which can include content that the user has since removed. The file also holds the contents of the design's or deck's own database, where a script in the design or deck can store data.

If you set `allowedOrganizationUuids`, the file contains only sessions, their files, and project names and instructions.

Versions before Claude Desktop 4.23118.0 export only sessions, their output files, and project names. If `enabled` or `exportEnabled` is already on, that setting applies to the other data in this list as soon as a user's app [updates](/docs/third-party/claude-desktop/updates) to 4.23118.0 or later. The setting applies to designs and slide decks as soon as the app updates to 18.19841.0 or later. With `enabled`, users can import that data. With `exportEnabled` too, users can export it. To stop either one, turn off that setting.

### What an import adds to a device

With `enabled`, users can import an export file from another device, a claude.ai data export, and earlier sessions on the device. Claude Desktop can't verify who made an export file, so it asks the user to confirm that the file is their own. If the user doesn't confirm, only the sessions are imported, with the projects and attached files that they use.

In Claude Desktop 20.10192.0 or later, a claude.ai data export can also bring the memory that Claude has of the user on claude.ai. The import wizard has a checkbox for that memory, which starts out selected if the user signed in to claude.ai to get the export. Claude uses the imported memory right away, including when scheduled tasks run. To keep that memory out, [turn off memory for everyone](#turn-off-memory-for-everyone).

For an export file from another device, after the user confirms:

* **Memory**: Claude uses it right away, including when scheduled tasks run. Paused memory is in the file but isn't imported.
* **App preferences**: those that the user hasn't set on the new device apply right away
* **Project instructions**: Claude uses them after the user accepts them
* **Project files**: the import copies them into a new folder for each project
* **Designs and slide decks**: they're imported only if [`artifactsEnabled`](/docs/third-party/claude-desktop/design-and-slides#turn-on-design-and-slides) is `true`, and users find them under **Artifacts**. To keep designs out of an import, set `artifactsDesignEnabled` to `false`, and to keep decks out, set `artifactsSlidesEnabled` to `false`. Leaving out either key doesn't keep designs or decks out. While tasks are turned off, designs and decks are imported only if Chat is on or users can run Code sessions on the device.
* **The Design and Slides switches in the [Enterprise Admin Console](/docs/third-party/claude-desktop/design-and-slides#in-the-enterprise-admin-console)**: a **Design** or **Slides** switch whose row shows **Default** sets no key, so that switch doesn't keep designs or decks out of an import. To set that switch's key to `false`, turn the switch on, turn the switch off, and click **Save changes**.
* **Folders**: the import doesn't connect any to a project or a task. It imports a Code session or a Code scheduled task only if the new device trusts its folder. The new device normally doesn't trust the private folder of a Code session that the user started without choosing a folder, so the import leaves that session out.
* **Uploaded plugins, saved skills, and scheduled tasks**: they stay off until the user turns them on. Setting [`userPluginUploadsEnabled`](/docs/third-party/claude-desktop/configuration#userpluginuploadsenabled), [`skillCreationEnabled`](/docs/third-party/claude-desktop/configuration#skillcreationenabled), or [`scheduledTasksEnabled`](/docs/third-party/claude-desktop/configuration#scheduledtasksenabled) to `false` keeps that kind of data out of the import.
* **Local MCP servers**: for each import, a second dialog lists up to five servers with their full commands and environment variables. Claude Desktop tries right away to start the servers that the user adds.
  * Blocks that the user set on tools on the old device don't apply, because tool permissions aren't imported.
  * The app writes no values of these servers' environment variables into an export. Until the user enters the values, a server might not work, or might run without a limit that the user set in a variable.
  * Setting [`isLocalDevMcpEnabled`](/docs/third-party/claude-desktop/configuration#islocaldevmcpenabled) to `false` keeps local MCP servers out of the export and the import.

## Removing data

> [!WARNING]
>
> Except for SSH remote sessions and any export or copy that was made, conversation history exists only on this device, so deleting it is unrecoverable.
>
> On a device that also runs standard Claude Desktop, `~/Claude/` and `~/.claude/` hold that mode's files too, so deleting them deletes those as well. See [Data shared with standard Claude Desktop](#data-shared-with-standard-claude-desktop).

To fully reset a device's Claude Desktop on 3P state:

1. On macOS, the user's sign-ins to plugin servers, made outside **Code**, stay in the login keychain after you delete the application-data directory. To end them, have the user [disconnect each server](/docs/third-party/claude-desktop/plugin-mcp-servers#sign-in-to-a-plugin-server) first, or revoke them at the server's authorization server.
2. Set `disableDeepLinkRegistration` to `true` and have each user quit and reopen Claude Desktop. Otherwise, Claude Desktop's [entries in the operating system](#entries-in-the-operating-system) can stay on the device after you delete its folders or uninstall the app.
3. Delete the [application-data directory](#where-data-lives) and the `~/Claude/` user-files folder. On Windows, also delete these folders if they exist: `%APPDATA%\Claude-3p\`, and any folder in `%LOCALAPPDATA%` named `Claude-3p.` followed by a date, in which Claude Setup kept the user's earlier data.
4. On macOS, also delete `~/Library/Caches/claude-hostloop-plugins/`, which holds copies of plugins, and the logs in `~/Library/Logs/Claude-3p/`.

Other data stays unless you remove it separately, including:

* **Code session transcripts**: in `~/.claude/projects/`, which Claude Code in the terminal and standard Claude Desktop also use, so deleting the folder deletes their transcripts too.
* **Feedback reports from Code sessions**: in Claude Desktop 20.3155.0 or later, a user can save a report on a Code session with **Send feedback** or `/feedback`. Claude Code writes the user's words and the session's transcript, with known API keys and tokens removed, to a zip file in `~/.claude/feedback-bundles/`, and doesn't send the report to Anthropic. For a session over SSH, the file is on the remote host. [Claude Code's own cleanup](https://code.claude.com/docs/en/claude-directory#cleaned-up-automatically) can delete older reports. To turn off these reports, set [`disableNonessentialTelemetry`](/docs/third-party/claude-desktop/configuration#disablenonessentialtelemetry) to `true`.
* **[SSH remote sessions](/docs/third-party/claude-desktop/ssh-hosts#files-on-the-host)**: transcripts are in `~/.claude/projects/` and attached files in `~/.claude/uploads/` in the SSH user's home directory on the remote host. Claude Desktop also copies those transcripts to the device, into folders in `~/.claude/projects/` whose names start with `ssh-`, so delete them in both places. Deleting an SSH remote session in the app doesn't delete its transcript on the remote host.
* **Sign-ins to plugin servers made in Code, and [secret plugin settings](#credentials) entered there**: in [Claude Code's own credential store](https://code.claude.com/docs/en/authentication#credential-management), which Claude Code in the terminal also uses.
* **Project files inside an allowed folder**: in Claude Desktop 20.24353.0 or later, the files that users add to a project can be in a `Claude/Projects` folder that the app [created inside an allowed folder](/docs/third-party/claude-desktop/local-access#workspace-folder-allowlist).
* **Memory dumps that Windows made**: see [Windows Error Reporting](#windows-error-reporting).

To return to standard Claude Desktop without removing data, click **Or sign in with Claude.ai** on the sign-in screen. If your organization uses the Enterprise Admin Console, click **Return to Claude.ai sign-in** instead. To also remove the locally authored 3P configuration, delete the `configLibrary/` directory.