# Design and Slides in Claude Desktop on 3P
Source: https://claude.com/docs/third-party/claude-desktop/design-and-slides

Turn on Design and Slides in Claude Desktop on 3P so that users can make designs and slide decks with Claude, and give Claude your brand with a design system

Design and Slides let users of [Claude Desktop on third-party (3P)](/docs/third-party/claude-desktop/overview) ask Claude for a slide deck or a design, such as a wireframe, and directly edit the result in the artifact. With design systems, you can provide brand and style templates that Claude follows when it creates designs and slides. Design and Slides require Claude Desktop 4.16336.0 or later, and they're off by default.

## Turn on Design and Slides

### In the Enterprise Admin Console

In the [Enterprise Admin Console](/docs/third-party/claude-desktop/admin-console):

1. Go to **Organization settings > Desktop 3P > Capabilities**.
2. Turn on the **Artifacts** switch. The **Design** and **Slides** switches appear under it.
3. Turn on the **Design** switch, the **Slides** switch, or both.
4. Click **Save changes**.

A [group's permission policy](/docs/third-party/claude-desktop/admin-console#per-group-permission-policies) has the same switches, and its settings override the organization's settings for that group.

### In MDM or a bootstrap server

Set these keys in your [MDM configuration](/docs/third-party/claude-desktop/configuration-format) or [bootstrap response](/docs/third-party/claude-desktop/bootstrap#response-schema). To turn on only one of Design and Slides, leave out the other's key.

```json theme={null}
{
  "artifactsEnabled": true,
  "artifactsDesignEnabled": true,
  "artifactsSlidesEnabled": true
}
```

The other two keys work only while `artifactsEnabled` is `true`. `artifactsEnabled` controls only Design and Slides artifacts. In Claude Desktop 20.3155.0 or later, the three keys also decide whether users have Design and Slides in [Code](/docs/third-party/claude-desktop/code) sessions.

### Settings for live artifacts

Live artifacts are interactive pages that Claude saves on the device. In Claude Desktop 20.10192.0 or later, Claude can also make and change live artifacts in [Code](/docs/third-party/claude-desktop/code) sessions that run on the user's computer, including live artifacts that a chat or task made. In **Manual** mode, Claude asks before it makes a live artifact in a Code session, and before it first changes one that it hasn't saved in that session.

These keys control live artifacts, in Code sessions too, whatever the value of `artifactsEnabled`:

* **Turn off live artifacts**: set [`liveArtifactsEnabled`](/docs/third-party/claude-desktop/configuration#liveartifactsenabled) to `false`.
* **Stop live artifacts from asking Claude**: set [`artifactsClaudeEnabled`](/docs/third-party/claude-desktop/configuration#artifactsclaudeenabled) to `false`. Requires Claude Desktop 19.9903.0 or later.
* **Stop live artifacts from calling users' connectors**: set [`artifactsConnectorsEnabled`](/docs/third-party/claude-desktop/configuration#artifactsconnectorsenabled) to `false`. Requires Claude Desktop 19.9903.0 or later. In Claude Desktop 20.10192.0 or later, this setting also stops users from [sending designs to other apps](#send-a-design-to-another-app).
* **Let live artifacts use the camera and the microphone**: set [`artifactsDeviceAccessEnabled`](/docs/third-party/claude-desktop/configuration#artifactsdeviceaccessenabled) to `true`. The key is off until you set it, and requires Claude Desktop 20.3155.0 or later, so [update your devices first](/docs/third-party/claude-desktop/mdm#keys-that-an-earlier-version-does-not-recognize). Claude Desktop asks the user before a live artifact first uses the camera or the microphone, and the user can change the answer under **Permissions** in the live artifact's **⋯** menu. On Windows, the camera works from the next start of Claude Desktop after the app has received the key. It doesn't work there if **Keep only your organization ID and restrictions on disk** is on in the [Enterprise Admin Console](/docs/third-party/claude-desktop/admin-console-data#configuration-kept-on-devices). Because the key is on, Windows can then also ask the user to let Claude use the camera when the user only chooses a microphone in Claude Desktop, for example to dictate a message. A live artifact can save what it captures or send it to Claude.

In Claude Desktop 20.3155.0 or later, users can click **Comment** on a live artifact that is open beside its chat or task, and the comment goes into the message box for Claude. In Claude Desktop 20.10192.0 or later, users can also comment on the live artifact's own page. Claude Desktop then opens the chat or task that the comment goes to. If that task is archived or deleted, the comment starts a new task.

In Claude Desktop 20.3155.0 or later, users can also export a live artifact from **Export** in its **⋯** menu, as PDF, HTML, or Markdown.

## Use Design and Slides

Design and Slides work in [Unified Claude](/docs/third-party/claude-desktop/unified-claude), which is on by default. In Claude Desktop 20.3155.0 or later, they also work in [Code](/docs/third-party/claude-desktop/code) sessions that run on the user's computer. All of a user's designs and decks are listed under **Artifacts** in the sidebar. To export one, users open it and click **Export**. To copy one, users open it, click its name, and click **Duplicate**. To delete one, they right-click it in the list and click **Delete**. You don't need to allow any hosts for Design and Slides, with two exceptions: your plugin marketplace, if you provide design systems, and the video sites, if users play [videos on slides](#videos-on-slides). Design and Slides work with [`disableNonessentialServices`](/docs/third-party/claude-desktop/configuration#disablenonessentialservices) on, without videos.

On the home screen, users can start a design or a deck by typing `/design` or `/slides` in the message box, followed by what they want to make. In Claude Desktop 20.3155.0 or later, the same commands work in a Code session that runs on the user's computer, and the design or deck opens beside the session. Claude's design and deck tools aren't available in Code sessions that run over [SSH](/docs/third-party/claude-desktop/ssh-remote-sessions) or in WSL, or that start through a [launcher](/docs/third-party/claude-desktop/code-launcher). Before Claude Desktop 20.3155.0, the tools aren't available in any Code session.

In Claude Desktop 19.56994.0 or later, Claude can also create and change designs and decks in runs of [scheduled tasks](/docs/third-party/claude-desktop/scheduled-tasks). In those versions, **Manual** mode has these approvals:

* **In a task**: Claude asks before it creates a design or a deck, and before the task first saves each one. In Claude Desktop 20.24353.0 or later, Claude also asks each later time that it saves files to one, until the user chooses **Allow for this task**. After the first save, Claude can make small changes without asking.
* **In a chat, or in a scheduled run in the Claude tab**: Claude can create and save designs and decks without asking.
* **In a Code session**: in Claude Desktop 20.3155.0 or later, Claude asks before it creates a design or a deck and before it saves files to one. After Claude has saved a design or a deck in the session, Claude can make small changes to it without asking. The user can choose **Always allow** on these approvals, and **Always allow** for saves then also covers files from the session's folders. Scheduled runs in Code have the same approvals.
* **In all of these sessions**: Claude still asks before some changes, such as uploading an image or a font. Outside Code, Claude also asks before it adds a file directly from one of the user's folders, unless the user's **Allow for this task** choice covers that file.

In Claude Desktop 20.3155.0 or later, when Claude asks to create a design or a deck, save one, or upload a file to one in a task, the user can choose **Allow for this task**. Claude then doesn't ask again in that task for the same kind of change to any of the user's designs and decks, within these limits:

* **Files from the user's folders**: in Claude Desktop 20.10192.0 or later, the choice for saves also covers files in folders that the user connected to the task, if Claude can read the file in that task without asking. In Claude Desktop 20.12914.0 or later, the choice for uploads also covers files in these folders, and both choices cover files that the user attached to the task. Earlier versions ask before each upload of a file from outside the task's outputs folder. With either choice, Claude still asks about a file in a connected folder that is named like a file of passwords or keys, about attached files with some such names, such as `.env`, and while a [hook](/docs/third-party/claude-desktop/hooks) could run when Claude reads a file. Before Claude Desktop 20.10192.0, Claude asks about every change that uses a file from outside the task's outputs folder.
* **How long the choice lasts**: in Claude Desktop 20.10192.0 or later, the choice for creating and saving stays with the task after the app restarts, and after the same user signs out and signs in again. The choice ends when the task is deleted or when another person writes in the task. Where the sign-in doesn't name the user, as with an API key, the choice also ends when the user signs out. The choice for uploads ends at the latest when the app quits. Before Claude Desktop 20.10192.0, that is true of every choice.
* **How you remove the choice**: set [`mcpPersistentAlwaysAllowEnabled`](/docs/third-party/claude-desktop/configuration#mcppersistentalwaysallowenabled) to `false`. Claude Desktop then also offers **Allow for this session** instead of **Always allow** in Code.

These restrictions apply to Design and Slides in Claude Desktop on 3P:

* **Sharing with other users**: not available.
* **Comments**: users can comment on designs and decks. They can also send a comment to Claude, with **Send to Claude** or `@claude`. The comment goes to the chat or task that the design or deck was last open beside, or else to the one that made it. If neither is available, a comment sent from the design's or deck's own page starts a new task, unless the Claude tab is off. In Claude Desktop 20.3155.0 or later, a comment sent while the design or deck is open beside a Code session goes to that Code session.
* **Comments that Claude sees**: in Claude Desktop 19.56994.0 or later, when Claude reads the comments on a design or a deck, Claude also sees the comments that the user didn't send to Claude. Before that release, Claude sees only the comment threads sent to Claude. Claude can mark the threads that it sees as resolved without asking the user. Claude can also reply to them without asking in a chat, a task, or a scheduled run in the Claude tab, but asks before it replies in a Code session.
* **Export**: designs export to HTML, PDF, and PNG, and **Entire project (.zip)** exports a design's pages, files, and uploads. Decks export to PowerPoint, PDF, and HTML. In Claude Desktop 6.28899.2 or later, users can also export a slide as PNG. Users can't export a design to PowerPoint, or send designs and decks to Google Slides. In Claude Desktop 20.10192.0 or later, users can [send a design to some other apps](#send-a-design-to-another-app). Where users have Code sessions on the computer, they can also open a design's menu and click **Hand off to Claude Code** to open the **Code** tab with a prompt that asks Claude to build the design. Neither option is available for decks.
* **Connectors**: designs and decks can't use connectors.
* **Web content**: designs and decks don't load images, fonts, or scripts from the web in Claude Desktop. Their exported HTML files can, when someone opens them in a browser. In Claude Desktop 20.3155.0 or later, decks can play [videos](#videos-on-slides) from some sites. In Claude Desktop 18.57950.0 or later, links in designs and decks open in the user's web browser. In Claude Desktop 20.10192.0 or later, a link to another of the user's designs or decks opens in Claude Desktop instead.
* **Migration**: the [migration to Claude Enterprise](/docs/third-party/claude-desktop/move-to-claude-enterprise) leaves out designs, decks, and the design systems that users added on the computer. Before you move to Claude Enterprise, have users export to files the designs and decks that they need. The originals stay on the computer. In Claude Desktop 7.37095.0 or later, the [automatic import of earlier third-party sessions](/docs/third-party/claude-desktop/import#automatic-import-of-earlier-third-party-sessions) includes designs and decks. In Claude Desktop 18.19841.0 or later, a [Claude Desktop export](/docs/third-party/claude-desktop/move-to-new-device#what-a-claude-desktop-export-moves) also includes designs and decks. The automatic import and the export leave out the design systems that users added on the computer. To use those design systems on a new device, users [add the design systems again](#add-a-design-system-on-one-computer) on the new device.

### Videos on slides

In Claude Desktop 20.3155.0 or later, decks can play videos from YouTube, Vimeo, Loom, and Google Drive. Users paste the video's link onto a slide. The video's player loads directly from the video's site, so the device must be able to reach the [hosts of that site](/docs/third-party/claude-desktop/firewall#hosts-for-optional-features).

Videos are on by default. In these cases, a slide links to the video instead of playing it:

* **You turn videos off**: set [`artifactsEmbeddedVideosEnabled`](/docs/third-party/claude-desktop/configuration#artifactsembeddedvideosenabled) to `false`. Update your devices to Claude Desktop 20.3155.0 or later first, because an [earlier version doesn't recognize the key](/docs/third-party/claude-desktop/mdm#keys-that-an-earlier-version-does-not-recognize).
* **You turn off non-essential services**: [`disableNonessentialServices`](/docs/third-party/claude-desktop/configuration#disablenonessentialservices) is `true`.
* **Your organization is [HIPAA-ready](https://support.claude.com/en/articles/13296973-hipaa-ready-enterprise-plans)**: this applies to organizations on the [Enterprise Admin Console](/docs/third-party/claude-desktop/admin-console).
* **You use [Claude for Government](/docs/government/deploy-desktop/configure)**: videos are off by default.

### Send a design to another app

In Claude Desktop 20.10192.0 or later, users can send a design to an app such as Canva, Gamma, or Miro. When a user opens a design and clicks **Export**, **Send to** lists the supported apps whose [connector](/docs/third-party/claude-desktop/extensions#provide-connectors-and-plugins) is set up for the user and that the user hasn't turned off.

After the user selects an app and confirms, Claude Desktop gives Claude the design as a file, in the chat or task beside the design or in a new task. Claude reads the file and makes a copy in the other app with the connector's tools. The content of the design therefore goes to your inference provider and, through the connector, to the other app. Your [tool permissions](/docs/third-party/claude-desktop/configuration#tool-permissions-for-managed-mcp-servers) for the connector apply to each call.

In these cases, users can't send a design to another app:

* **You turn off connectors for artifacts**: set [`artifactsConnectorsEnabled`](/docs/third-party/claude-desktop/configuration#artifactsconnectorsenabled) to `false`
* **Your organization is [HIPAA-ready](https://support.claude.com/en/articles/13296973-hipaa-ready-enterprise-plans)**: this applies to organizations on the [Enterprise Admin Console](/docs/third-party/claude-desktop/admin-console)
* **The design is open beside a chat without [advanced file analysis](/docs/third-party/claude-desktop/chat#advanced-file-analysis)**: users can open the design from **Artifacts** in the sidebar and send it from there

## Design systems

A design system gives Claude your brand: your colors, type, logos, and rules, in a folder of plain files. Claude uses it when it creates designs and slide decks. Design systems require Claude Desktop 5.11492.0 or later. **Artifacts** must be on, and so must **Design**, **Slides**, or both. In versions before 6.6395.0, **Design** must be on.

| | On one computer | For your organization |
| - | - | - |
| **Who sets it up** | Any user, in Settings | An admin, as a plugin |
| **Who can use it** | The user who added it | All users your settings reach |
| **How you update it** | Choose the folder again, or [ask Claude](#ask-claude-to-change-a-design-system) | Publish a new version and change the commit in your settings |

Users can have both kinds and choose which one Claude uses.

### Create a design system

Write the files yourself, or have Claude draft them with a skill:

1. Put your brand's logos, fonts, guidelines, and any decks or code that show the brand well in one folder.
2. Start a conversation from the home screen, add that folder with **Project or folder**, type `/`, choose **draft-design-system**, and describe what you want. For example: "Draft a design system for Acme from the files in this folder."
3. Claude writes the design system as a new folder, and tells you what it assumed and what's missing.
4. In Claude Desktop 20.10192.0 or later, Claude can also give you the design system as one file. Click **Save plugin** on the file's card to add the design system under **Settings > Design systems** on your computer. If the card has no **Save plugin** button, [add the folder](#add-a-design-system-on-one-computer) instead.

In Claude Desktop 20.10192.0 or later, you can also start in **Settings > Design systems**: click **New design system** and select **Using Claude**. This option and **Save plugin** aren't available where an administrator sets [`userPluginUploadsEnabled`](/docs/third-party/claude-desktop/configuration#userpluginuploadsenabled) to `false`.

A design system has these files. To change them later, edit them yourself or ask Claude.

| File or folder | What it holds |
| - | - |
| `README.md` | Your brand in words: voice, look, and the rules that always apply. Claude reads all of it every time, so keep it short. Claude finds your other files through it, so name each one by its path. You can also use this file to list skills that you want Claude to follow, but Claude may not always use them, so write the rules that matter most here. |
| `tokens.json` | Your exact colors, text styles, spacing, and corner radius. Give each a name and a note on when to use it. |
| `tokens.css` | The same values as a stylesheet, which also loads your fonts in designs. If you edit `tokens.json`, make the same change here. |
| `fonts/` | Font files: `.woff2`, `.woff`, `.ttf`, or `.otf`. Include only fonts whose license lets you share them. |
| `assets/` | Logos, icons, and pictures, with one folder for each group. Leave out design source files such as `.ai`, `.psd`, and `.tiff`. |
| `components/` | Optional: interface parts, such as buttons, as code. |

To create a design system yourself instead of with the skill, write a `README.md`, a `tokens.json`, and a `tokens.css`. Below is an example `tokens.json`. Keep its structure, use each name only once, and write colors as hex, `rgb()`, `hsl()`, or `oklch()`.

> [accordion] Example tokens.json
>
> ```json tokens.json theme={null}
> {
>   "version": 1,
>   "color": {
>     "themes": [{ "id": "light", "name": "Light" }],
>     "tokens": [
>       { "name": "surface", "value": "#ffffff", "usage": "Page background." },
>       { "name": "ink", "value": "#1f2933", "usage": "Text on surface." },
>       { "name": "brand", "value": "#0b5fff", "usage": "Main buttons." },
>       { "name": "on-brand", "value": "#ffffff", "usage": "Text on brand." }
>     ]
>   },
>   "type": {
>     "fonts": [
>       { "family": "Acme Sans", "file": "fonts/AcmeSans-Regular.woff2", "weight": "400" },
>       { "family": "Acme Sans", "file": "fonts/AcmeSans-Bold.woff2", "weight": "700" }
>     ],
>     "families": { "sans": "\"Acme Sans\", Arial, sans-serif" },
>     "groups": [
>       {
>         "name": "Text",
>         "family": "sans",
>         "styles": [
>           { "name": "heading", "fontSize": "32px", "lineHeight": "40px", "fontWeight": 700, "usage": "Page and slide titles." },
>           { "name": "body", "fontSize": "16px", "lineHeight": "24px", "fontWeight": 400, "usage": "All other text." }
>         ]
>       }
>     ]
>   },
>   "spacing": {
>     "tokens": [
>       { "name": "space-1", "value": "8px", "usage": "Small gaps." },
>       { "name": "space-2", "value": "24px", "usage": "Large gaps." }
>     ]
>   },
>   "radius": {
>     "tokens": [{ "name": "radius-md", "value": "8px", "usage": "Cards." }]
>   }
> }
> ```

Below is an example `tokens.css` with the same values.

> [accordion] Example tokens.css
>
> ```css tokens.css theme={null}
> /* Acme Design System */
> :root {
>   --surface: #ffffff;
>   --ink: #1f2933;
>   --brand: #0b5fff;
>   --on-brand: #ffffff;
>   --space-1: 8px;
>   --space-2: 24px;
>   --radius-md: 8px;
>   --font-sans: "Acme Sans", Arial, sans-serif;
> }
>
> .heading {
>   font-family: var(--font-sans);
>   font-size: 32px;
>   line-height: 40px;
>   font-weight: 700;
> }
> .body {
>   font-family: var(--font-sans);
>   font-size: 16px;
>   line-height: 24px;
>   font-weight: 400;
> }
>
> @font-face {
>   font-family: "Acme Sans";
>   src: url("fonts/AcmeSans-Regular.woff2") format("woff2");
>   font-weight: 400;
> }
> @font-face {
>   font-family: "Acme Sans";
>   src: url("fonts/AcmeSans-Bold.woff2") format("woff2");
>   font-weight: 700;
> }
> ```

In Claude Desktop 6.6395.0 or later, you can leave out `tokens.css` when you add a folder in Settings. Claude Desktop generates it from `tokens.json`. It also replaces any `tokens.css` whose first comment says it was generated from `tokens.json`. Plugins must always include `tokens.css`.

### Add a design system on one computer

1. Go to **Settings > Design systems**, click **New design system**, and select **From a folder**. Before Claude Desktop 20.10192.0, **New design system** opens the folder picker directly.
2. Choose the folder, with `README.md` at its top level, and confirm. The folder's name becomes the design system's title.
3. Open the **⋯** menu on its row to make it the default, update it, or remove it.

![The Design systems page in Settings, with one design system named Acme Design System. Its menu offers Update, Set as your default, and Remove.](https://mintcdn.com/claude-ai/xEU5aUrWogVFdhjp/images/third-party/design-systems-settings.png?fit=max\&auto=format\&n=xEU5aUrWogVFdhjp\&q=85\&s=9e1936ba20dc3a271c2c5e7e419917b6)

A design system added from a folder, with its menu open.

You can add up to 4,080 files and 256 MB. Files larger than 20 MB are skipped. Before Claude Desktop 20.10192.0, the limit is 1,024 files. If you set [`allowedWorkspaceFolders`](/docs/third-party/claude-desktop/configuration#allowedworkspacefolders), the design system folder must be inside one of the folders you allow.

### Ask Claude to change a design system

In Claude Desktop 20.10192.0 or later, you can ask Claude, in a chat, a task, or a Code session that runs on the computer, to change a design system that you added on the computer. In **Manual** mode, Claude asks before the task first saves to the design system. In Claude Desktop 20.24353.0 or later, Claude also asks each later time that it saves files to the design system, until you choose **Allow for this task**. In a chat, Claude saves without asking. If you added the design system before Claude Desktop 20.10192.0, Claude asks before every save, in a chat too.

Claude changes the copy that Claude Desktop keeps, and not the folder that you added. If you later click **Update** and choose that folder again, the folder's files replace Claude's changes.

### Package a design system as a plugin

To share a design system with your organization, put it in a [plugin marketplace](/docs/third-party/claude-desktop/plugin-marketplaces), such as a Git repository. Make one plugin for each design system. Inside the plugin, name the folder exactly `design-system`:

> [accordion] Example repository
>
> ```text theme={null}
> acme/brands                      your repository
>   .claude-plugin/
>     marketplace.json
>   acme-design-system/            one plugin
>     .claude-plugin/
>       plugin.json
>     design-system/               the design system folder
>       README.md
>       tokens.json
>       tokens.css
>       fonts/  assets/
> ```

Add the following to `.claude-plugin/marketplace.json`:

> [accordion] Example marketplace.json
>
> ```json .claude-plugin/marketplace.json theme={null}
> {
>   "name": "acme-brands",
>   "owner": { "name": "Acme" },
>   "plugins": [
>     {
>       "name": "acme-design-system",
>       "source": "./acme-design-system"
>     }
>   ]
> }
> ```

Add the following to `acme-design-system/.claude-plugin/plugin.json`:

> [accordion] Example plugin.json
>
> ```json acme-design-system/.claude-plugin/plugin.json theme={null}
> {
>   "name": "acme-design-system",
>   "displayName": "Acme Design System",
>   "version": "1.0.0",
>   "description": "The Acme brand."
> }
> ```

| Field | Value |
| - | - |
| `name` in marketplace.json | The marketplace's name, without spaces. |
| `owner.name` | Your company or team. |
| `plugins[].name` | The plugin's name, without spaces. Put the same name in plugin.json. |
| `plugins[].source` | The plugin's folder. It must be in the same repository, not a Git submodule. |
| `displayName` | The title users see. If you leave it out, users see the plugin's name. |
| `version` | Raise it whenever you change the files. |

If you don't use Git, a marketplace can also be a [file on a web server](/docs/third-party/claude-desktop/plugin-marketplaces#host-the-marketplace-over-https-instead-of-git). For design systems, serve it from your inference gateway or bootstrap server. In Claude Desktop 6.6395.0 or later, you can use another web server if you set `manifestSha256` in the marketplace's entry and `sha256` for the plugin's archive in marketplace.json.

### Choose which plugins are design systems

Write each design system as `plugin@marketplace`, using both names from marketplace.json. The first design system that you list is your organization's default. In the marketplace entry, set `ref` to a full 40-character commit, not a branch or tag. For the other fields, see [Plugin marketplaces](/docs/third-party/claude-desktop/plugin-marketplaces).

In the [Enterprise Admin Console](/docs/third-party/claude-desktop/admin-console):

1. Go to **Organization settings > Desktop 3P > Plugins** and add the marketplace. Enter the commit in **Ref**.
2. Go to **Organization settings > Desktop 3P > Capabilities** and list the plugins in the **Design systems** row.
3. Click **Save changes**.

![The Design systems row in the Enterprise Admin Console, listing acme-design-system@acme-brands and acme-events@acme-brands.](https://mintcdn.com/claude-ai/msdr55ad2blOjJDO/images/third-party/design-systems-console.png?fit=max\&auto=format\&n=msdr55ad2blOjJDO\&q=85\&s=8f02c0a866cc775591417eb7de33e560)

The Design systems row on the console's Capabilities page.

In MDM or on a bootstrap server, set `allowedPluginMarketplaces` and `artifactsDesignSystemPlugins`. In an MDM profile, write each list as a string, as shown in [Configuration format](/docs/third-party/claude-desktop/configuration-format#value-types-in-a-profile-or-registry-policy).

> [accordion] Example configuration
>
> ```json theme={null}
> {
>   "allowedPluginMarketplaces": [
>     {
>       "source": "github",
>       "repo": "acme/brands",
>       "ref": "3f9c1a7be04d52816f0c9d3e8a7b64125de0f983",
>       "credentialKind": "userGit"
>     }
>   ],
>   "artifactsDesignSystemPlugins": [
>     "acme-design-system@acme-brands"
>   ]
> }
> ```

After you change the list of design systems, users see the new list once they restart Claude Desktop.

![The Design systems page in Settings, with Acme Design System marked Org default and Acme Events marked Organization.](https://mintcdn.com/claude-ai/xEU5aUrWogVFdhjp/images/third-party/design-systems-organization.png?fit=max\&auto=format\&n=xEU5aUrWogVFdhjp\&q=85\&s=de8332f7979e60fa646e9948debde343)

What users see in Settings.

Users can choose their own default, but they can't update or remove your organization's design systems. When a user asks for a design or a deck, Claude uses the default or the one the user requests.

### Turn off design systems

To keep Design and Slides on without design systems, set [`artifactsDesignSystemsEnabled`](/docs/third-party/claude-desktop/configuration#artifactsdesignsystemsenabled) to `false`. Design systems are on while the key is unset. The key requires Claude Desktop 19.9903.0 or later.

While design systems are off:

* **Settings**: Claude Desktop hides **Settings > Design systems**, so users can't add, update, or remove a design system, or change their default. Claude can't change a design system either.
* **Conversations**: users can't pick a design system for a conversation, and Claude applies neither your organization's default nor the user's own.
* **Earlier work**: Claude Desktop deletes nothing, and a conversation keeps the design system that it already uses.

### If a design system doesn't appear

Open `main.log` in the app's [logs folder](/docs/third-party/claude-desktop/data-storage#where-data-lives) and look for the plugin's name and one of these words:

| Word in the log | What to fix |
| - | - |
| `unpinned` | For a Git marketplace, set `ref` to the full commit. For a web server, set `manifestSha256`. |
| `external` | Move the plugin into the marketplace's own repository. |
| `unverified` | In marketplace.json, add the `sha256` of the plugin's archive. |
| No line for the plugin | Check that `plugin@marketplace` is spelled correctly, that the computer can fetch the repository, and that Artifacts and Design, Slides, or both are on. |

If the design system appears but Claude can't read it, check that its folder is named `design-system`.