# Sign in through the OS identity broker
Source: https://claude.com/docs/third-party/claude-desktop/entra-broker

Use the operating system's native Microsoft Entra sign-in broker so Claude Desktop on 3P satisfies device-based Conditional Access policies

Claude Desktop on 3P can run a Microsoft Entra ID sign-in through the operating system's native identity broker instead of a browser or device code. For the features that can use the broker and how to turn it on for each, see [Where the broker is used](#where-the-broker-is-used).

## What the broker is

The OS identity broker is the operating system's built-in Microsoft sign-in component. On Windows it is Web Account Manager (WAM), which ships with Windows 10 and later. On macOS it is provided by the Intune Company Portal app together with the Microsoft Enterprise SSO plug-in. When Claude Desktop signs in through the broker, the operating system shows its own account picker, the user selects or signs in to a work account, and the broker issues the token. Nothing opens in a web browser, and the app never handles the user's password.

## Where the broker is used

| Feature | How to enable it | Page |
| - | - | - |
| Microsoft Foundry inference provider | Set `inferenceFoundryAuthFlow` to `broker` | [Microsoft Foundry](/docs/third-party/claude-desktop/foundry#in-app-entra-id-sign-in) |
| LLM gateway single sign-on | Set `inferenceGatewayOidcAuthFlow` to `broker` | [LLM gateway single sign-on](/docs/third-party/claude-desktop/gateway-sso#single-sign-on-configuration-keys) |
| Workforce Identity sign-in for Google Cloud's Agent Platform | Set `inferenceVertexWorkforceAuthFlow` to `broker` | [Google Cloud's Agent Platform](/docs/third-party/claude-desktop/vertex#in-app-workforce-identity-sign-in) |
| Amazon Bedrock identity provider sign-in (through a proxy) | Set `inferenceIdpAuthFlow` to `broker` | [Amazon Bedrock](/docs/third-party/claude-desktop/bedrock#sign-in-with-your-identity-provider) |
| Managed MCP server | Set `authFlow` to `broker` in the entry's `oauth` object | [OAuth sign-in](/docs/third-party/claude-desktop/mcp-sign-in#oauth-sign-in) |

For the gateway, Amazon Bedrock, and Workforce Identity flows, the broker is available only when your identity provider is Microsoft Entra ID: the `issuer` in `inferenceGatewayOidc`, `inferenceIdpOidc`, or `inferenceVertexWorkforceOidc` must have the form `https://login.microsoftonline.com/TENANT_ID/v2.0`. For a managed MCP server, the `oauth` object must also set `tenantId`, `clientId`, and `scope`. For a GCC High or DoD tenant, see [GCC High and DoD tenants](#gcc-high-and-dod-tenants).

The local [Microsoft 365 connector](/docs/third-party/claude-desktop/connectors-m365-local#how-users-sign-in) also uses the OS broker for its own Entra sign-in.

## Register the Entra ID application

Make these changes in the Entra ID app registration that the feature signs in against, in addition to any API permissions that the feature needs.

**1. Allow public client flows**

Under **Authentication**, set **Allow public client flows** to **Yes**. The control is on the **Settings** tab under **Web and SPA settings** (on older versions of the portal, under **Advanced settings**). Brokered token requests carry no client secret, so Entra ID needs this setting.

**2. Add the redirect URIs**

Under **Authentication**, add the broker redirect URI for each platform you deploy to under the **Mobile and desktop applications** platform:

* **Windows**: `ms-appx-web://Microsoft.AAD.BrokerPlugin/APPLICATION_CLIENT_ID`. Replace `APPLICATION_CLIENT_ID` with the registration's own Application (client) ID.
* **macOS**: the fixed string `msauth.com.anthropic.claudefordesktop://auth`

## Prepare devices

On Windows, WAM is built into the operating system. The device must be Entra joined, Entra hybrid joined, or Entra registered so the broker has a work account to present. For Conditional Access policies that require a compliant device, the device must also be marked compliant in Intune (or hybrid joined) as your policy requires.

On macOS, the broker is provided by Intune Company Portal. Each device needs:

* Intune Company Portal installed.
* An Extensible SSO configuration profile of type Redirect, pointed at the Microsoft Enterprise SSO plug-in, deployed through your MDM. The broker is unavailable without it.
* Enrollment in an MDM and registration in Entra ID. For Conditional Access policies that require a compliant device, the device must also be marked compliant in Intune as your policy requires. For MDMs other than Intune, use the partner device-compliance integration that reports compliance to Intune and Entra.

## Platform support

Brokered sign-in is available on Windows and macOS. Linux has no OS identity broker.

What happens on Linux, or on a Windows or macOS device where the broker is unavailable, depends on the feature. For the inference sign-in flows (Foundry, gateway, Amazon Bedrock, and Workforce Identity), the app by default shows an error that names the browser flow as the alternative rather than falling back to a browser or device-code flow. Managed MCP servers and the local [Microsoft 365 connector](/docs/third-party/claude-desktop/connectors-m365-local#how-users-sign-in) fall back to the system browser instead. To make the local Microsoft 365 connector's sign-in fail rather than fall back, set [`microsoftAuthBroker`](/docs/third-party/claude-desktop/configuration#microsoftauthbroker) to `required` (Claude Desktop 1.49585.0 or later).

### Turn on the browser fallback

If your sign-in uses `inferenceGatewayOidc` or `inferenceIdpOidc`, you can let the app fall back to the browser when the broker is missing, reports a fault, or can't use your `issuer`. Add `"browserFallback": true`, unquoted, to that key's JSON object, and keep the sign-in flow set to `broker`.

The browser doesn't open if the user cancels the brokered sign-in, lets it time out, or is offline. Foundry and Workforce Identity sign-in have no fallback.

Check the following before you turn on the fallback:

* **Broker test**: test brokered sign-in with the fallback off first, because a sign-in that falls back hides a broker fault.
* **App version**: the fallback requires Claude Desktop 19.28495.1 or later. An earlier version ignores `browserFallback` and uses only the broker.
* **Redirect URIs**: under **Mobile and desktop applications**, register the [broker's redirect URIs](#register-the-entra-id-application) and `http://127.0.0.1/callback`. With `http://127.0.0.1/callback` registered, Entra ID accepts a browser sign-in for that registration on any device, so leave the fallback off if you rely on brokered sign-in alone.
* **Conditional Access**: your policies also apply in the browser. If a policy requires a compliant or managed device, the default browser must be [integrated with device identity](#why-use-the-broker). If a policy requires token protection, leave the fallback off.
* **Refresh token**: the browser sign-in can ask for `offline_access`, which the broker never does, so grant consent for that scope if your tenant requires it. After a fallback, the app stores any refresh token that Entra ID returns. If your organization allows only the broker to hold refresh tokens, leave the fallback off.

## GCC High and DoD tenants

Brokered sign-in for Microsoft Foundry, gateway, Amazon Bedrock, Workforce Identity, and managed MCP servers works with commercial and Microsoft 365 GCC tenants only. For these features, Claude Desktop asks the broker to sign in at `login.microsoftonline.com`. GCC High and DoD tenants sign in at `login.microsoftonline.us`. This limit doesn't apply to the local [Microsoft 365 connector](/docs/third-party/claude-desktop/connectors-m365-local#set-up-the-local-connector), which signs in at the host that its `azureCloud` setting selects.

For a GCC High or DoD tenant, set up the following features to sign in through the system browser:

* **Managed MCP server**: in the entry's [`oauth` object](/docs/third-party/claude-desktop/mcp-sign-in#oauth-fields), set `authorizationServer` to `["https://login.microsoftonline.us/TENANT_ID/v2.0"]` alongside `clientId` and `scope`. Leave `tenantId` and `authFlow` unset. Register the [loopback redirect URI](/docs/third-party/claude-desktop/mcp-sign-in#oauth-sign-in). If sign-in fails with Microsoft Entra error `AADSTS9010010`, see [Omit the resource parameter](/docs/third-party/claude-desktop/mcp-sign-in#omit-the-resource-parameter).
* **Gateway, Amazon Bedrock, and Workforce Identity**: set the `issuer` in `inferenceGatewayOidc`, `inferenceIdpOidc`, or `inferenceVertexWorkforceOidc` to `https://login.microsoftonline.us/TENANT_ID/v2.0`. Set `inferenceGatewayOidcAuthFlow`, `inferenceIdpAuthFlow`, or `inferenceVertexWorkforceAuthFlow` to `browser`, or leave the key unset. Register the redirect URI `http://127.0.0.1/callback`.

If your Conditional Access policy requires a compliant or managed device, browser sign-in satisfies it only when the browser is [integrated with device identity](#why-use-the-broker).

For Microsoft Foundry, the device-code and browser flows also sign in at `login.microsoftonline.com`, so a different sign-in flow doesn't change the host.

## Why use the broker

The broker is the most reliable sign-in flow for Microsoft Entra Conditional Access policies that require a compliant or managed device, or that require token protection, because it always carries the device identity claim those policies evaluate.

* **Device-code sign-in**: never carries that claim
* **Browser sign-in**: carries it only when the browser itself is integrated with device identity (for example, Microsoft Edge signed in with the work account on an Entra-joined Windows device, or a macOS browser with Microsoft's Enterprise SSO integration deployed)
* **The broker**: satisfies these policies on any supported device without relying on browser configuration

The broker also removes the need for a `localhost` or `127.0.0.1` loopback redirect on the device, which some network policies block, and it is not affected by Conditional Access policies that block the device-code authentication flow.

## Token storage

The operating system's broker holds the credential and renews it silently from the device's primary refresh token. The app stores only a reference to the signed-in account, not a refresh token, unless the sign-in [falls back to the browser](#turn-on-the-browser-fallback). When the broker can no longer renew silently (for example, the device falls out of compliance or the user's sessions are revoked in Entra), the app prompts the user to sign in again.

Claude Code in the terminal doesn't use the broker. If you [allow it to sign in with the browser instead](#allow-browser-sign-in-where-your-gateway-uses-the-entra-broker), Claude Code can store a refresh token on the computer.

## Allow browser sign-in where your gateway uses the Entra broker

Claude Code in the terminal can't use the OS identity broker. If you [manage Claude Code in the terminal from the Enterprise Admin Console](/docs/third-party/claude-desktop/admin-console-claude-code) and your connection's sign-in flow is `broker`, you can turn on a switch so that Claude Code signs in with the browser instead, while Claude Desktop still uses the broker. What the switch changes depends on the sign-in:

| Sign-in | While the switch is off | After you turn on the switch |
| :- | :- | :- |
| A gateway or an [Amazon Bedrock proxy](/docs/third-party/claude-desktop/admin-console-claude-code#prepare-your-gateway) | Claude Code can't use the gateway or proxy. After a developer signs in to your organization, Claude Code doesn't start unless the developer's computer sets a provider itself | The next time a signed-in developer starts Claude Code, your gateway or proxy replaces their own provider settings and `apiKeyHelper`. Claude Code refuses each prompt until the developer approves the gateway's address and signs in with `/login` |
| [In-app Workforce Identity](/docs/third-party/claude-desktop/vertex#in-app-workforce-identity-sign-in) or [in-app Entra ID](/docs/third-party/claude-desktop/foundry#in-app-entra-id-sign-in) sign-in | Claude Code uses your connection, and the developer's own Google Cloud or Azure credentials sign model requests | In Claude Code 2.1.345 or later, Claude Code refuses each prompt until the developer signs in with `/login`, and the developer's own credentials don't sign model requests. A computer whose managed settings set a cloud credential [keeps that credential](/docs/third-party/claude-desktop/admin-console-claude-code-reference#managed-settings-that-conflict-with-the-console). See [Prepare in-app sign-in to your cloud provider](/docs/third-party/claude-desktop/admin-console-claude-code#prepare-in-app-sign-in-to-your-cloud-provider) for what else changes |

With a gateway or an Amazon Bedrock proxy, the browser sign-in stays on the developer's computer, with a refresh token if Entra returns one. On Linux and Windows, the sign-in is in the unencrypted file `.credentials.json`. Some Windows computers use Windows Credential Manager instead. For how Claude Code stores an in-app sign-in, see [Where data goes](/docs/third-party/claude-desktop/admin-console-claude-code-reference#where-data-goes).

**1. Add the redirect URI**

In the Entra app registration whose client ID is on your **Connection** page, add `http://127.0.0.1/gateway-sign-in/callback` under **Mobile and desktop applications**. If your **Redirect host** is `localhost`, add the `localhost` form. If the portal refuses the address, add it in the app manifest as a redirect URI for a public client (mobile and desktop).

**2. Check consent and Conditional Access**

If your tenant requires it, grant consent for `offline_access`. If your Conditional Access policies check the device, set up developers' browsers to identify the device, as described in [Why use the broker](#why-use-the-broker). A browser can't meet a policy that requires token protection.

**3. Turn on both switches**

Go to **Organization settings > Products > Claude Code**, and turn on the **Allow sign-in from Claude Code in terminals and IDEs** switch. Then turn on the **Allow Claude Code to sign in with the browser instead of the Entra broker** switch, which appears when the first switch is on, and click **Save changes**. To test with one group first, if your organization has a parent organization, turn on both switches in the **Claude Code** section of that group's policy instead.

To store no refresh token, change these fields on the **Connection** page. Developers then sign in again each time the token expires.

* **A gateway or an Amazon Bedrock proxy**: fill in **Scopes** without `offline_access`. If **Bearer token** is **Access token**, also turn off **Append offline_access**. **Scopes** also applies to Claude Desktop.
* **In-app Workforce Identity sign-in**: turn on **Omit offline_access**. If you filled in **Scopes**, leave out `offline_access`. **Scopes** also applies to Claude Desktop. While the sign-in flow is `broker`, **Omit offline_access** doesn't change Claude Desktop's sign-in.
* **In-app Entra ID sign-in**: no field changes this. The scopes are fixed and include `offline_access`, so Claude Code stores the refresh token that Entra returns.

If you turn the browser sign-in switch off, the table's **While the switch is off** column applies again the next time each developer starts Claude Code. Turning the switch off revokes nothing, and the stored sign-in stays on the computer. To delete the stored sign-in, the developer runs `claude auth logout` in their terminal. To stop the stored refresh tokens from working, revoke the developers' sessions in Entra. Revoking the sessions also ends the developers' other Microsoft sign-ins, and Claude Desktop asks the developers to sign in again.

## Troubleshoot

Find the error that the sign-in shows.

### `AADSTS7000218`

**Allow public client flows** is set to No on the app registration. Set it to **Yes** under **Authentication**.

### `AADSTS50011` or `AADSTS900971`

The platform's broker redirect URI is missing from the app registration or does not exactly match the value under [Register the Entra ID application](#register-the-entra-id-application). Add or correct it under **Authentication → Mobile and desktop applications**.

### The OS identity broker is unavailable

The device does not meet the requirements under [Prepare devices](#prepare-devices). On macOS, confirm Company Portal is installed and the Enterprise SSO configuration profile is deployed. On Windows, confirm the device is Entra joined or registered.

### Find the broker logs

The broker writes its own diagnostic log outside the app:

* **Windows**: WAM events appear in Event Viewer under **Applications and Services Logs → Microsoft → Windows → AAD → Operational**
* **macOS**: Company Portal writes to the unified log. View it with `log show --predicate 'subsystem == "com.microsoft.CompanyPortalMac"' --last 1h` in Terminal.

The app's own log records when a brokered sign-in was attempted and the error it returned; see [User identity and local data](/docs/third-party/claude-desktop/data-storage#where-data-lives) for the log location.