# MCP, plugins, skills, and hooks
Source: https://claude.com/docs/third-party/claude-desktop/extensions

Choose how to provide connectors, plugins, skills, and hooks in Claude Desktop on 3P, control what users can add, and scan the skills and plugins that they add.

Claude Desktop on third-party (3P) supports [MCP connectors](/docs/connectors/getting-started), [skills](/docs/skills/overview), and [plugins](/docs/plugins/overview). As an administrator, you choose what your organization provides and [what users can add themselves](#controlling-user-extensions).

## Provide connectors and plugins

Find your goal in the first column:

| Your goal | Guide |
| - | - |
| Give users a connector | [Add a managed MCP server](/docs/third-party/claude-desktop/managed-mcp-servers), [set up its sign-in](/docs/third-party/claude-desktop/mcp-sign-in), and [allow MCP Apps](/docs/third-party/claude-desktop/managed-mcp-servers#mcp-apps) |
| Distribute plugins and skills | [Set up a plugin marketplace](/docs/third-party/claude-desktop/plugin-marketplaces) in git or [over HTTPS](/docs/third-party/claude-desktop/plugin-marketplaces#host-the-marketplace-over-https-instead-of-git) |
| Maintain a marketplace | [Set credentials](/docs/third-party/claude-desktop/plugin-marketplaces#marketplace-credentials), [roll out updates](/docs/third-party/claude-desktop/plugin-marketplaces#roll-out-marketplace-updates), [move to a new source](/docs/third-party/claude-desktop/plugin-marketplaces#move-a-marketplace-to-a-new-source), or [troubleshoot](/docs/third-party/claude-desktop/plugin-marketplaces#troubleshoot-a-git-marketplace-that-fails-to-load) |
| Distribute plugins without a git server or file host | [Deploy plugins from a directory](/docs/third-party/claude-desktop/organization-plugins) on each device |
| Control the connectors inside plugins | [Manage remote MCP servers in plugins](/docs/third-party/claude-desktop/plugin-mcp-servers) |
| Run your own hooks, or stop users' hooks | [Deploy and restrict hooks](/docs/third-party/claude-desktop/hooks) |

Managed MCP servers take precedence over your organization's plugins, and both take precedence over what users add.

In Claude Desktop 20.24353.0 or later, Claude Code 2.1.359 or later in a terminal also loads the user's skills and plugins from Claude Desktop, if Claude Code uses the same model provider and account. Unless you use the Enterprise Admin Console, Claude Code can also load your remote managed MCP servers. To keep all of these out of the terminal, [add these keys to Claude Code managed settings](/docs/third-party/claude-desktop/code-managed-settings): `syncClaudeAiSkills` and `syncClaudeAiPlugins` set to `false`, and `disableClaudeAiConnectors` set to `true`.

## User extensions

Unless you [restrict them](#controlling-user-extensions), users can add these extensions in the app:

* **Plugins**: users install or upload plugins on the **Plugins** page. A plugin can bundle skills, hooks, slash commands, sub-agents, and [MCP servers](/docs/third-party/claude-desktop/plugin-mcp-servers).
* **Skills**: users create or upload skills, or ask Claude to save one. In Claude Desktop 19.39161.1 or later, they do so with **Create a plugin** and **Upload plugin** in the **Plugins** page's **Add** menu, which has no separate items for skills.
* **Local MCP servers**: users go to **Settings > Developer**. If that page is missing, they go to **Settings > Desktop app**, click **Manage** next to **Extensions**, and scroll to **Local MCP servers**.

Users can't add remote MCP servers from the app's settings or install desktop extension files (`.mcpb`). A plugin that a user installs [can still include remote servers](#restrict-mcp-servers). A Code session can also load the servers that a user defines in Claude Code's own configuration (`~/.claude.json`, a project's `.mcp.json`, or `claude mcp add`).

User-added extensions are stored in the user's [local data directory](/docs/third-party/claude-desktop/data-storage) and apply only to that device.

> [accordion] How user-added plugins and skills load
>
> * **Confirmation**: in the app, each time a user installs, uploads, or turns on a plugin that your organization didn't provide, Claude Desktop asks whether to continue, because the plugin may run code on the device. It doesn't ask when a session starts, when a plugin updates, or about a plugin that is already on. In Claude Desktop 20.10192.0 or later, it also doesn't ask about a plugin that starts nothing on the device by itself, such as a plugin that holds only remote MCP servers and skills that don't pre-approve tools with `allowed-tools`. If Claude Desktop can't tell what a plugin starts, for example because it can't read the plugin's files first, Claude Desktop asks. In Claude Desktop 20.3155, it doesn't ask about an uploaded plugin that holds only text and nothing that can run code or give Claude a tool. Your organization's plugins install and turn on without the question. In Claude Desktop 20.10192.0 or later, there is one exception. If the page of a plugin from your marketplace says **Only adds instructions for Claude**, but the files that Claude Desktop then downloads can do more, such as run code, Claude Desktop asks before it installs the plugin.
> * **Uploaded plugins**: an uploaded plugin loads in tasks, chats, scheduled tasks, and Code sessions, except where your organization's plugin of the same name loads. If a plugin uploaded with an earlier version of Claude Desktop loads in only one tab, have the user upload it again. Claude Desktop 20.10192.0 or later leaves symbolic links out of the plugins and skills that users upload, so an upload has to contain the files themselves.
> * **Earlier versions**: in Claude Desktop 20.10192.0 or later, each save of a skill or an uploaded plugin keeps the version that it replaces on the device, so that the user can go back to it with **Roll back** on the **Files** tab of the skill or plugin. Claude Desktop keeps up to 20 earlier versions of each skill or plugin, and fewer if they take up more than 1 GB (200 MB before Claude Desktop 20.24353.0). When the user deletes the skill or plugin, Claude Desktop deletes its earlier versions too.
> * **Marketplaces**: a marketplace that a user adds stays in the part of the app where they added it: **Code** or the rest of Claude Desktop. Plugins that the user installs from it in **Code** load only in Code sessions. In Claude Desktop 20.12914.0 or later, most plugins that the user installs from it outside **Code** also load in local Code sessions, including plugins that the user installed before the update. Claude Desktop keeps all of these plugins out of Code sessions if Claude Code's managed settings on the device or from the Enterprise Admin Console set `strictKnownMarketplaces` or `blockedMarketplaces`.
> * **Skills**: Claude Desktop keeps its own record of the skills each user creates or uploads, and it removes a skill folder that the record doesn't list. To deliver skills to users, [put them in a plugin](#provide-connectors-and-plugins).

## Controlling user extensions

To restrict what users add, set any of these keys to `false` in your managed configuration. Each defaults to `true`.

* **[`isLocalDevMcpEnabled`](/docs/third-party/claude-desktop/configuration#islocaldevmcpenabled)**: users can't add [local MCP servers](#restrict-mcp-servers) in Settings
* **[`skillCreationEnabled`](/docs/third-party/claude-desktop/configuration#skillcreationenabled)**: users can't create or upload skills in the app, and Claude doesn't offer to create or update them. Existing skills keep working.
* **[`userPluginUploadsEnabled`](/docs/third-party/claude-desktop/configuration#userpluginuploadsenabled)**: users can't upload plugins or create them with Claude. Your organization's plugins and earlier uploads stay in place. In Claude Desktop 19.39161.0 or later, users still see **Upload plugin** and **Create a plugin**, because they add skills with these menu items. To hide both items, also set `skillCreationEnabled` to `false`.
* **[`userPluginMarketplacesEnabled`](/docs/third-party/claude-desktop/configuration#userpluginmarketplacesenabled)**: users can't add or use [their own marketplaces](#restrict-plugin-marketplaces) in the app

Installed desktop extensions (`.mcpb`) don't load while [`isDesktopExtensionEnabled`](/docs/third-party/claude-desktop/configuration#isdesktopextensionenabled) is `false`, its default. For a complete example, see the [Locked down profile](/docs/third-party/claude-desktop/security-profiles#locked-down-profile).

### Restrict MCP servers

Setting `isLocalDevMcpEnabled` to `false` and leaving `isDesktopExtensionEnabled` unset restricts MCP servers to these:

* **Your servers**: the servers in `managedMcpServers`, and the servers of plugins in the [organization plugins directory](/docs/third-party/claude-desktop/organization-plugins), including local servers but not `.mcpb` or `.dxt` files
* **In Code sessions, local servers of plugins that you require or install automatically** from `allowedPluginMarketplaces`, in Claude Desktop 20.24353.0 or later. To stop these servers, also set `isDesktopExtensionEnabled` to `false`. The **Allow desktop extensions** switch looks off while the key is unset, so turn the switch on and off again, and save your changes
* **Remote servers that other installed plugins bundle**, whether the plugins come from your marketplaces or from users. To limit plugin-bundled servers to ones you name, set [`allowedPluginMcpServers`](/docs/third-party/claude-desktop/configuration#allowedpluginmcpservers) to a list of URL patterns. An empty list admits no plugin-bundled server
* **In Code sessions, remote servers that users define in Claude Code's own configuration**. For the keys that stop them, see [Applied as managed policy](/docs/third-party/claude-desktop/code-keys#applied-as-managed-policy)

Unless [Claude Code's own managed settings](/docs/third-party/claude-desktop/code#interaction-with-claude-code%E2%80%99s-own-managed-settings) take precedence over the app's restrictions, `isLocalDevMcpEnabled` set to `false` also stops the local MCP servers in user-added plugins and in marketplace plugins, except that Code sessions can still start the servers of plugins that you require or install automatically. The setting doesn't stop the [hooks](/docs/third-party/claude-desktop/hooks) of these plugins or, in Code sessions, their language servers, which also run programs on the device.

In Claude Desktop 20.10192.0 or later, either of these settings keeps Claude Desktop from starting the servers that plugins bundle as `.mcpb` or `.dxt` files, in your organization's plugins too:

* **`isDesktopExtensionEnabled` set to `false`**: leaving the key unset doesn't stop plugins' files. In the [Enterprise Admin Console](/docs/third-party/claude-desktop/admin-console) and the [in-app configuration window](/docs/third-party/claude-desktop/in-app-configuration), the **Allow desktop extensions** switch looks off while the key is unset. To set the key to `false`, turn the switch on and off again, and save your changes.
* **[`isDesktopExtensionSignatureRequired`](/docs/third-party/claude-desktop/configuration#isdesktopextensionsignaturerequired) set to `true`**: this setting stops signed files in plugins too

Before Claude Desktop 20.10192.0, the two desktop extension keys don't stop a plugin's `.mcpb` or `.dxt` files. For devices on those versions, use [`isLocalDevMcpEnabled`](/docs/third-party/claude-desktop/configuration#islocaldevmcpenabled) or [`allowedPluginMcpServers`](/docs/third-party/claude-desktop/configuration#allowedpluginmcpservers).

### Restrict plugin marketplaces

With `userPluginMarketplacesEnabled` set to `false`, Claude Desktop hides the marketplaces that your organization didn't [provision](/docs/third-party/claude-desktop/plugin-marketplaces), and neither installs nor loads their plugins. Installed plugins stay on the device and load again when you lift the setting. The organization plugins directory and uploaded plugins are unaffected.

* **Marketplaces registered from a terminal**: the app hides these too, including [Anthropic's official marketplace](https://code.claude.com/docs/en/plugins/anthropic-marketplaces). Provision that marketplace if users need it.
* **Code sessions**: in Claude Desktop 6.28899.2 or later, plugins in `.claude/skills` folders don't load, so their hooks and MCP servers don't run. Plain skills in those folders still load. The `/plugin-authoring` command is off.
* **Claude Code in a terminal**: the key doesn't apply, so set [marketplace restrictions in its managed settings](https://code.claude.com/docs/en/plugins/org#restrict-what-users-can-install). If you deploy Claude Code managed settings to the device, restrict marketplaces there too, because in Code sessions those settings can take precedence over the app's restrictions.

In Claude Desktop 20.24353.0 or later, you can also choose which marketplaces users can add. To do so, set `strictKnownMarketplaces` or `blockedMarketplaces` in the [Enterprise Admin Console's JSON](/docs/third-party/claude-desktop/admin-console-claude-code#add-claude-code-settings-as-json). Lists that you saved earlier apply too, so review them before your devices update.

### Allow hosts for user-added marketplaces

To let users add a marketplace outside **Code**, on a device that runs Claude's virtual machine for tasks or for Chat's [advanced file analysis](/docs/third-party/claude-desktop/chat#advanced-file-analysis), add the marketplace's host, such as `github.com`, to [`allowedEgressHosts`](/docs/third-party/claude-desktop/configuration#allowedegresshosts). Claude Desktop fetches that marketplace, and each plugin that the user installs or updates from it, inside the sandbox of Claude's virtual machine, where `allowedEgressHosts` applies. In Claude Desktop 20.12914.0 or later, it can also fetch a plugin when the user opens the plugin's page or checks for updates. On a device that can't run the virtual machine, users can add a marketplace only in **Code**.

Also add any other host that serves a plugin's files or npm packages, such as `registry.npmjs.org`. Before Claude Desktop 19.28495.1, users can add a marketplace outside **Code** only on a device that runs tasks in the virtual machine.

In Claude Desktop 20.24353.0 or later, users don't need these entries in the two cases below. To keep users from adding marketplaces in these cases, set [`userPluginMarketplacesEnabled`](#restrict-plugin-marketplaces) to `false`.

* **A private GitHub repository**: if you set up the [local GitHub connector](/docs/third-party/claude-desktop/connectors-github#local-connector) for github.com or for your GitHub Enterprise server, a user can add a marketplace from a private repository on that server with **Connect GitHub**, even if `allowedEgressHosts` leaves the server out. A public repository on github.com still needs the entry, and so does a repository that the user opens with an access token.
* **A device whose only configuration is the local configuration file**, including a file that you copy to the device with a script: while `allowedEgressHosts` is unset, or holds only [entries for Web Fetch alone or for Code sessions alone](/docs/third-party/claude-desktop/web-tools#open-public-pages-or-package-sites), a user can add a marketplace from any public HTTPS address. Claude Desktop then allows the marketplace's host, the public hosts that the marketplace names for its plugins, and `registry.npmjs.org`, only for the commands that fetch the marketplace and its plugins. To keep these hosts closed, set `allowedEgressHosts` to an empty list (`[]`), which also [limits Code sessions](/docs/third-party/claude-desktop/web-tools#unset-allowlist-in-code-sessions).

> [!WARNING]
>
> Claude's [web fetch and shell commands](/docs/third-party/claude-desktop/web-tools#web-fetch) can also reach a host that you add for a marketplace or for a plugin's packages. When many organizations share that host, such as `registry.npmjs.org`, a command can send data to an account outside your organization.

> [accordion] Errors when a user adds a marketplace or plugin
>
> * **"Network access to “`<host>`” is blocked by egress settings."**: add the host that the message names to `allowedEgressHosts`
> * **"`<plugin-name>` is installed, but some packages that come with it couldn’t be installed."**: check that `allowedEgressHosts` allows the download hosts in the plugin's lockfile
> * **"Repository not found or not accessible."** or, before Claude Desktop 20.24353.0, **"This marketplace could not be accessed. Private repositories are only supported using the GitHub owner/repo format."**: the marketplace's host refused access, or the address is wrong. To give users the plugins of a private marketplace, add it to [`allowedPluginMarketplaces`](/docs/third-party/claude-desktop/plugin-marketplaces#configure-the-marketplace) with a [marketplace credential](/docs/third-party/claude-desktop/plugin-marketplaces#marketplace-credentials).

### Automatic plugin updates in local Code sessions

In Claude Desktop 7.37095.0 or later, Claude Code updates plugins in local Code sessions without asking or telling the user, if the plugin's marketplace has auto-update on. Claude Code doesn't update the marketplaces in `allowedPluginMarketplaces`, so a marketplace that you pinned stays at your pin. In Claude Desktop 20.24353.0 or later, auto-update is on by default for a marketplace in Claude Code's managed settings, unless you pin it to a commit. To turn it off for one marketplace, set `"autoUpdate": false` in that marketplace's entry.

To stop these updates, set one of the following keys. Each key also has another effect:

* **[`disableAutoUpdates`](/docs/third-party/claude-desktop/configuration#disableautoupdates) set to `true`** also stops Claude Desktop's own updates.
* **[`disableNonessentialTelemetry`](/docs/third-party/claude-desktop/configuration#disablenonessentialtelemetry) set to `true`** also stops product analytics and Claude Code's other nonessential requests to Anthropic. With a bootstrap server, this key is `true` by default. With the Enterprise Admin Console, turn on the **Block nonessential telemetry** switch on the **Telemetry & updates** page.
* **[`userPluginMarketplacesEnabled`](#controlling-user-extensions) set to `false`** also hides every marketplace that your organization didn't provision, and the app stops loading plugins from those marketplaces.

The [Restricted and Locked down profiles](/docs/third-party/claude-desktop/security-profiles) each set at least one of these keys. A key applies to Code sessions that start after it reaches the device, and a Code session that started earlier can still update plugins. A user can turn the updates back on by setting [`FORCE_AUTOUPDATE_PLUGINS`](https://code.claude.com/docs/en/env-vars) in their own Claude Code settings.

In Claude Desktop 20.12914.0 or later, a marketplace that a user adds outside **Code** has a **Sync automatically** switch. The switch is on by default in the window that adds a marketplace, and off for marketplaces that the user added before the update. While the switch is on, Claude Desktop updates the marketplace's plugins after each launch and then about once a day, without asking, and an update can bring new hooks and programs. Each of the three keys above also stops these updates. `DISABLE_AUTOUPDATER` doesn't stop them, and `FORCE_AUTOUPDATE_PLUGINS` doesn't turn them back on.

> [accordion] Stop plugin updates without the other effects
>
> Set `DISABLE_AUTOUPDATER` to `1` in the `env` block of [Claude Code's managed settings](https://code.claude.com/docs/en/settings#settings-files). Where a user also runs Claude Code in a terminal on the device, this setting stops Claude Code's own updates and plugin updates in the terminal too. A user's `FORCE_AUTOUPDATE_PLUGINS` also overrides `DISABLE_AUTOUPDATER`.
>
> New managed settings can replace Claude Desktop's policy, including the sandbox, so follow [Add a key to Claude Code managed settings](/docs/third-party/claude-desktop/code-managed-settings).
>
> If your organization uses the Enterprise Admin Console and lets developers sign in from Claude Code, these managed settings make Claude Code in the terminal and in VS Code ignore your console settings on the device. In that case, use one of the Claude Desktop keys instead, or follow [Keep managed settings beside the console](/docs/third-party/claude-desktop/admin-console-claude-code-reference#keep-managed-settings-beside-the-console).

> [accordion] What updates, and which hosts Claude Code contacts
>
> * **Marketplaces**: [auto-update is on by default](https://code.claude.com/docs/en/plugins/loading#which-marketplaces-and-plugins-auto-update) for most of Anthropic's marketplaces and for Anthropic's list of plugins. In Claude Desktop 20.24353.0 or later, auto-update is also on by default for marketplaces that you add in Claude Code's managed settings, unless their `ref` is a full commit SHA. Auto-update is off by default for other marketplaces. Claude Desktop doesn't add Anthropic's marketplaces on a third-party install, but Claude Code adds the official marketplace when a user first starts Claude Code in a terminal on the device. A user can turn on auto-update for a marketplace, and so can Claude Code's managed settings or the settings of a repository that the user trusts.
> * **What an update brings**: the new version's hooks and MCP servers run, at the latest, when the user's next Code session starts. Claude Code also installs missing plugins that the new version depends on. A marketplace can also have Claude Code uninstall a plugin that it stops listing, which deletes the plugin's saved options and data folder.
> * **Network**: Claude Code fetches each marketplace from the marketplace's own host, with the user's Git credentials. A marketplace can name another host for a plugin's files, and Claude Code then fetches the files from that host. Claude Code fetches Anthropic's official marketplace from `downloads.claude.ai`, or from GitHub if that request fails, and reads Anthropic's list of plugins from `api.anthropic.com`. Claude Code makes these requests outside the sandbox, so [`allowedEgressHosts`](/docs/third-party/claude-desktop/configuration#allowedegresshosts) doesn't limit them.
> * **Sessions in which Claude Code makes no updates**: tasks, Chat conversations, all Code sessions when `inferenceGatewayAuthScheme` is `x-api-key`, Code sessions on an SSH host or in WSL before Claude Desktop 20.3155.0 (before 19.39161.0 with the [Enterprise Admin Console](/docs/third-party/claude-desktop/admin-console)), and Code sessions that [your organization's launcher](/docs/third-party/claude-desktop/code-launcher) starts, when the launcher passes on the environment variables that it receives. `FORCE_AUTOUPDATE_PLUGINS` turns the updates on in these Code sessions too. A plugin that a local Code session updated can still reach an SSH host, because Claude Desktop copies the device's enabled plugins to the host when an SSH session starts.
> * **SSH hosts and WSL**: in Claude Desktop 20.3155.0 or later, or 19.39161.0 or later with the Enterprise Admin Console, Claude Code also updates the plugins that are installed on a Linux or macOS SSH host, or in WSL, with their hooks, without asking the user. The three Claude Desktop keys that stop these updates in local Code sessions stop them there too, but `DISABLE_AUTOUPDATER` in a device's managed settings doesn't. To stop them on one host, set `DISABLE_AUTOUPDATER` to `1` in the `env` block of Claude Code's managed settings on the host. If these are the host's first managed settings, also set `parentSettingsBehavior` to `"merge"` in them, or they replace the [policy that Claude Desktop supplies](/docs/third-party/claude-desktop/ssh-policy#managed-configuration-on-the-remote-host).
> * **Restrictions that stop updates on SSH hosts and in WSL**: Claude Desktop doesn't turn on these updates under restrictions such as `allowedWorkspaceFolders`, `blockReadsOutsideWorkingDirectories`, `allowedPluginMcpServers`, or `isLocalDevMcpEnabled` set to `false`

## Skill scanning

Skill scanning checks the [skills](/docs/skills/overview) that users create or upload in the app. In Claude Desktop 20.10192.0 or later, it also checks the plugins that users upload. A scan looks for signs that a skill or plugin is malicious, such as hidden code execution, credential exposure, or data exfiltration. Scanning is off until you turn it on.

With scanning on, a scan starts each time a user creates, uploads, or edits a skill or a plugin in the app, or has Claude save one. The user can't use the new version until the scan finishes, and the app blocks a version that fails the scan. Until the new version passes the scan, the version that the user had before stays in use. Before Claude Desktop 20.12914.0, this applies only to plugins, and the earlier version of a skill goes out of use as soon as the user saves the new one.

### Turn on skill scanning

With scanning on, Claude Desktop refuses skills and uploaded plugins that are outside the [size and file type limits](#size-and-file-type-limits-for-skills). It also [changes some characters](#changes-to-skill-files-after-a-scan) in the skills and plugins that it accepts, which can break them.

> [tab] Enterprise Admin Console
>
> 1. In **Organization settings**, go to the **Capabilities** page under **Desktop 3P**.
> 2. Under **General restrictions**, turn on the **Skill and plugin security scanning** switch.
> 3. Click **Save changes**.
>
> A [group's permission policy](/docs/third-party/claude-desktop/admin-console#per-group-permission-policies) has the same switch, and its setting overrides the organization's setting for that group. Changes take effect at the app's next [configuration check](/docs/third-party/claude-desktop/admin-console#configuration-updates), without a relaunch.

> [tab] MDM or bootstrap server
>
> Set [`skillScanningEnabled`](/docs/third-party/claude-desktop/configuration#skillscanningenabled) to `true` in the [MDM profile](/docs/third-party/claude-desktop/mdm) or the [bootstrap response](/docs/third-party/claude-desktop/bootstrap). A device that the console or a bootstrap server manages [ignores](/docs/third-party/claude-desktop/admin-console-migration#which-settings-apply-on-a-device-with-a-managed-profile) the MDM profile's value for this setting. Changes take effect at the app's next configuration check, without a relaunch.

> [tab] In-app configuration
>
> Turn on the **Skill and plugin security scanning** switch under **Capabilities** in the [in-app configuration window](/docs/third-party/claude-desktop/in-app-configuration), then click **Apply Changes**. The change takes effect after the app relaunches. Before Claude Desktop 20.10192.0, the switch is named **Scan user-created skills**.

### How a scan works

The app sends the text of the files in the skill or plugin to a Claude model on your organization's own inference provider, using the same credential that the user's sessions use. Your organization pays its inference provider for scans. A scan's tokens count toward the user's [token limit](/docs/third-party/claude-desktop/configuration#inferencemaxtokensperwindow). In Claude Desktop 20.12914.0 or later, while `skillScanningEnabled` is `true`, Claude also doesn't save a [memory note](/docs/third-party/claude-desktop/data-storage#memory) that a model couldn't check.

A scan ends in one of these results:

* **Pass**: the user can use the skill or plugin.
* **Caution**: the scan found something that could be unsafe but couldn't confirm that the skill or plugin is unsafe, or, in Claude Desktop 20.3155.0 or later, the skill or plugin contains certain [files that the scan can't open](#files-that-the-scan-can%E2%80%99t-open), such as programs. The user can use the skill or plugin.
* **Blocked**: the version that the user saved failed the scan, and the user can't use that version. The user can correct the skill or plugin and upload it again, which starts a new scan.
* **Not reviewed**: the scan didn't produce a result, and the user can't use the version that they saved. This happens, for example, when the provider returns an error or the user is over their token limit. Once the cause is fixed, the user can click **Retry** on the page of the skill or plugin. In Claude Desktop 20.12914.0 or later, Claude Desktop also repeats the scan by itself when the user opens the list of skills or plugins, after a wait that grows from 10 minutes to a day.

In Claude Desktop 20.24353.0 or later, you can allow a blocked skill or plugin if its page has the **Copy fingerprint for your admin** button. Read its files first. Then have the user click the button, and add the fingerprint to `skillScanningAllowedFingerprints`. If an earlier version blocked the skill or plugin, the user must upload it again first. Turning scanning off doesn't unblock a skill or plugin. But while scanning is off, a user who uploads a **Blocked** or **Not reviewed** skill or plugin again, or edits such a skill, can use it, because the app no longer scans it.

> [accordion] Which model runs a scan
>
> How well a scan detects a malicious skill or plugin depends on the model that runs it. From your [model list](/docs/third-party/claude-desktop/models#model-list-and-default-model), Claude Desktop prefers Opus, then Sonnet, then Haiku, then another model. A skill with a text file over 100 KB, or a skill or plugin with over 400 KB of text in total, is scanned by one of the [models that allow larger skills](#models-that-allow-larger-skills). In Claude Desktop 20.12914.0 or later, if your model list has no such model, the usual model scans the plugin in parts.
>
> If your model IDs don't contain "opus", "sonnet", or "haiku", set `anthropicFamilyTier` to one of those values on the `inferenceModels` entry that should run scans. `anthropicFamilyTier` also makes that model [stand in for its tier](/docs/third-party/claude-desktop/configuration#inferencemodels) in tasks and Code sessions.

### Collect scan results

The Enterprise Admin Console doesn't show scan results. To collect them, set [`otlpEndpoint`](/docs/third-party/claude-desktop/configuration#otlpendpoint). Claude Desktop then sends scan records to your own [OpenTelemetry collector](/docs/third-party/claude-desktop/telemetry-export) as log records whose body is `custom3p_skill_scan_completed` for a skill. In Claude Desktop 20.10192.0 or later, the body is `custom3p_plugin_scan_completed` for a plugin. Claude Desktop sends no scan records while [`otlpDesktopLogLevel`](/docs/third-party/claude-desktop/configuration#otlpdesktoploglevel) is `off`.

A scan record identifies the user and includes the name of the skill or plugin, the result, and the model's summary when there is one. The summary can quote the skill or plugin, and Claude Desktop sends it even when [content capture](/docs/third-party/claude-desktop/telemetry-export#content-capture) is off. To keep the summary out of your backend, drop the `scan_summary` attribute in the collector.

### Size and file type limits for skills

While skill scanning is on, Claude Desktop doesn't save a skill that contains any of these:

* More than 1 MB of text, if your model list has a [model that allows larger skills](#models-that-allow-larger-skills) under a recognized ID
* A text file over 100 KB, or more than 400 KB of text, with any other model list
* A file of an unknown kind that isn't UTF-8 text
* A `.zip` file inside the upload. Before Claude Desktop 20.10192.0, also a `.so`, `.pyc`, `.pyo`, or `.node` file
* A `.git` folder. Before Claude Desktop 20.24353.0, also any other version-control, build, or dependency folder, such as `dist`, `node_modules`, or `.venv`

In Claude Desktop 20.10192.0 or later, the app also doesn't save an uploaded plugin that contains any of these:

* More than 3.2 MB of text. Before Claude Desktop 20.12914.0, the limit is 1 MB, or 400 KB if your model list has no [model that allows larger skills](#models-that-allow-larger-skills).
* A text file of about 1 MB or more, or of about 400 KB or more if your model list has no model that allows larger skills
* A file of an unknown kind that isn't UTF-8 text
* A `.zip` file inside the upload, or a `.git` folder
* A file that the scan doesn't read, if `plugin.json` names it as something that Claude Code loads, such as hooks

The limits don't apply to [files that a scan skips](#what-skill-scanning-doesn%E2%80%99t-cover), such as PNG and JPEG images and PDFs. The app tells the user why it refused a skill or plugin, and sends no scan record. Before Claude Desktop 18.35363.0, the limits are 100 KB and 400 KB for every model list.

> [accordion] Models that allow larger skills
>
> Claude Desktop prefers these models for a larger skill, in this order: Claude Opus 5.6, Claude Opus 5.5, Claude Sonnet 5.6, and Claude Sonnet 5.5. Before Claude Desktop 19.56994.0, only Claude Opus 5.5 and Claude Sonnet 5.5 allow larger skills.
>
> The 1 MB limit needs a model ID that providers use, such as `claude-opus-5-5` or `us.anthropic.claude-sonnet-5-5`. For another ID that routes to one of these models, such as a gateway alias or an Amazon Bedrock application inference profile ARN, set `behavesAs` on the `inferenceModels` entry for that ID. Use the matching value: `claude-opus-5-6`, `claude-opus-5-5`, `claude-sonnet-5-6`, or `claude-sonnet-5-5`. `behavesAs` also changes [how sessions on that ID behave](/docs/third-party/claude-desktop/models#map-an-unrecognized-model-id-to-a-claude-model). `anthropicFamilyTier` doesn't change the size limits.
>
> To check which limits apply on a device that has scanning on, go to **Help > Troubleshooting > Generate Diagnostic Report**, click **Export to file**, and open `skills.txt` in the saved `.zip` file. The line that starts with `Scan size limits in force:` gives both limits in bytes.

> [accordion] Cost and context window for larger skills
>
> * **Cost**: each save starts a new scan, and one scan of a 1 MB skill or plugin can use several hundred thousand input tokens. Claude Desktop 20.12914.0 or later scans a longer plugin in parts, with at least one request for each part.
> * **Context window**: a 1 MB skill or plugin can be longer than 200K tokens, so its scan relies on the model's 1M-token context window. If your provider or your gateway rejects requests of that length, the scan fails and the skill or plugin shows **Not reviewed**. **Retry** fails in the same way. Before Claude Desktop 20.10192.0, the user then can't go back to the earlier version of a skill that they edited.

> [accordion] Keep the smaller size limits
>
> To keep the 100 KB and 400 KB limits for skills, and to have plugins scanned in parts under 400 KB, for example because your provider rejects requests over 200K tokens, set `supports1m` to `false` on each Claude Opus 5.5 and Claude Sonnet 5.5 entry in [`inferenceModels`](/docs/third-party/claude-desktop/configuration#inferencemodels). Before computers update to Claude Desktop 19.56994.0 or later, also set it on each Claude Opus 5.6 and Claude Sonnet 5.6 entry. Users' sessions and the model picker behave as if the entry didn't set `supports1m`.
>
> If you use [model discovery](/docs/third-party/claude-desktop/models#model-list-and-default-model), first list every model that you offer in `inferenceModels`. With a gateway, you can instead have the gateway return `supports_1m: false` for Claude Opus 5.5, Claude Sonnet 5.5, Claude Opus 5.6, and Claude Sonnet 5.6 in its [model list](/docs/third-party/claude-desktop/gateway#models).

### Changes to skill files after a scan

When a skill or plugin gets a **Pass** or **Caution** result, Claude Desktop changes some characters in its text files. For example, it converts Windows line endings to Unix line endings, replaces curly quotes and no-break spaces, and removes most invisible and control characters. The app doesn't tell the user or the administrator about the changes, and it doesn't keep a copy of the original files.

* **Why files change**: the model that runs a scan doesn't see some characters, but a program that runs the file acts on every character. Claude Desktop removes or replaces these characters before it sends the text to the model, and then saves the same text.
* **What stays the same**: file names and the [files that a scan skips](#what-skill-scanning-doesn%E2%80%99t-cover) don't change. A skill or plugin saved before you turned on scanning doesn't change until the user saves it again.

The changes can break a skill or plugin, such as one with a Windows batch file, a signed or hashed file, or a reference to a file name that contains a curly quote. You can't exempt a skill or plugin from these changes, and turning scanning off doesn't restore the original files. While scanning is off, a user can upload their own copy of the skill or plugin again, and Claude Desktop saves it unchanged.

To give users a skill that depends on these characters, [deliver it in a plugin](#provide-connectors-and-plugins) from your marketplace or your organization plugins directory. Claude Desktop doesn't scan these plugins or change their files, so review the skill's files yourself first.

### Files that the scan can't open

In Claude Desktop 20.3155.0 or later, Claude Desktop saves a skill that contains compiled programs, Word, Excel, or PowerPoint files, databases, or archives such as `.tar.gz`. From Claude Desktop 20.10192.0, this also applies to an uploaded plugin. The scan can't open these files, so the model that runs the scan sees at most their names. Nobody has checked what is in these files, and Claude can run a program among them in a session.

If the rest of the skill or plugin passes, the kind of file decides the result:

* **Programs, compiled libraries, archives, and Office files that can hold macros, such as `.docm`**: the skill or plugin gets the result **Caution**. In the scan record, the summary then begins with "The scan couldn’t open every file."
* **Other Office files, such as `.docx`, databases, and media files such as `.webp`**: in Claude Desktop 20.10192.0 or later, the skill or plugin gets the result **Pass**, unless the file doesn't begin as a file of its type does. Before that version, the skill gets the result **Caution**.

Before Claude Desktop 20.3155.0, Claude Desktop doesn't save a skill that contains any of these files.

### What skill scanning doesn't cover

The app doesn't scan these:

* Plugins from marketplaces and from your organization plugins directory, or the skills inside them. You can [stop users from adding their own marketplaces](#controlling-user-extensions). Before Claude Desktop 20.10192.0, the app doesn't scan uploaded plugins either.
* Skills and plugins that users saved before you turned on scanning. The app scans such a skill or plugin the next time the user saves it, but not when the user goes back to an earlier version with **Roll back**.
* Changes that someone makes directly to the files of a skill or plugin on disk.
* Files that the scan skips because of their file names, for example PNG and JPEG images, PDFs, and dependency lock files such as `package-lock.json`. In a skill, the scan doesn't look at what is in these files, so it doesn't read a script that is saved as `logo.png`. In a plugin, the scan reads an image or a PDF only if the file holds plain text.
* What is in the [files that the scan can't open](#files-that-the-scan-can%E2%80%99t-open), such as compiled programs and Office files.
* Skills that aren't saved in the app at all, for example [Claude Code skills](https://code.claude.com/docs/en/skills) in `.claude/skills` folders on the device. A [Code session](/docs/third-party/claude-desktop/code) in Claude Desktop loads those skills too.

A pass means that the scan found no sign that the skill or plugin is malicious. It isn't a guarantee that the skill or plugin is safe. A program can also read a file differently from the model.