# Features
Source: https://claude.com/docs/third-party/claude-desktop/feature-matrix

Feature comparison between Claude Enterprise and Claude Desktop on third-party (3P)

Claude Desktop on third-party (3P) is a deployment mode of Claude Desktop that routes all model inference through [a provider you configure](/docs/third-party/claude-desktop/overview). Pricing is token-based consumption billed by your cloud provider, with no seat licensing.

## Key differences from Claude Enterprise

The Claude Enterprise features in this table are enduring differences between Claude Enterprise and Claude Desktop on 3P. Anthropic doesn't have the technical ability to bring these features to Claude Desktop on 3P based on its local and third-party [architecture](/docs/third-party/claude-desktop/overview#architecture).

| Feature | Claude Enterprise | Claude Desktop on 3P |
| - | :-: | :-: |
| [Connect to your cloud provider for inference](/docs/third-party/claude-desktop/configuration#connection) |  No |  **Yes** |
| [Data residency in multiple regions](/docs/third-party/claude-desktop/overview#data-residency-and-international-deployment) |  No |  **Yes** |
| [Conversation history stored on device](/docs/third-party/claude-desktop/data-storage#where-data-lives) |  No |  **Yes** |
| Mobile and claude.ai web-based access |  **Yes** |  No |
| Sessions in Anthropic's cloud |  **Yes** |  No |
| Sharing between users |  **Yes** |  No |
| Voice mode |  **Yes** |  No |
| [Claude Tag](/docs/claude-tag/overview) |  **Yes** |  No |
| Claude Security |  **Yes** | Only as a [plugin](https://code.claude.com/docs/en/claude-security) in the Code tab |

## Features in Claude Desktop on 3P

Some features have limits or need setup, described in [Good to know about Claude Desktop on 3P](#good-to-know-about-claude-desktop-on-3p).

Claude Desktop on 3P is administered from the web-based [admin console](/docs/third-party/claude-desktop/admin-console), and can also be configured through [MDM](/docs/third-party/claude-desktop/mdm) or a [bootstrap server](/docs/third-party/claude-desktop/bootstrap).

> [card] Everyday work
>
> * [Chat](/docs/third-party/claude-desktop/chat)
> * [Claude tab](/docs/third-party/claude-desktop/unified-claude)
> * Projects
> * Artifacts
> * [Design and Slides](/docs/third-party/claude-desktop/design-and-slides)
> * [Memory](/docs/third-party/claude-desktop/data-storage#memory)
> * [Scheduled tasks](/docs/third-party/claude-desktop/scheduled-tasks)
> * [Code execution for analysis](/docs/third-party/claude-desktop/chat#advanced-file-analysis)
> * [File access, upload, and export](/docs/third-party/claude-desktop/local-access)
> * Global languages
> * [Auto mode in the Claude tab](/docs/third-party/claude-desktop/configuration#automodeenabled)

> [card] Web and browser
>
> * [Built-in browser](/docs/third-party/claude-desktop/browser#built-in-browser)
> * [Web search](/docs/third-party/claude-desktop/web-tools#web-search)
> * [Research](/docs/third-party/claude-desktop/unified-claude#research)
> * [Claude in Chrome](/docs/third-party/claude-desktop/browser#claude-in-chrome)

> [card] Connectors and extensions
>
> * [Microsoft 365](/docs/third-party/claude-desktop/connectors-m365) and [GitHub](/docs/third-party/claude-desktop/connectors-github) connectors
> * [Local MCP](/docs/third-party/claude-desktop/extensions#user-extensions)
> * [Remote MCP](/docs/third-party/claude-desktop/managed-mcp-servers)
> * [Skills, plugins, and hooks](/docs/third-party/claude-desktop/extensions)
> * [Plugin marketplaces](/docs/third-party/claude-desktop/plugin-marketplaces)

> [card] Code
>
> * [Code](/docs/third-party/claude-desktop/code)
> * [Auto mode in Code](/docs/third-party/claude-desktop/configuration#automodeenabled)
> * [Fast mode in Code](/docs/third-party/claude-desktop/models#offer-fast-mode-in-code)
> * [SSH remote Code sessions](/docs/third-party/claude-desktop/ssh-remote-sessions)
> * [iOS Simulator](/docs/third-party/claude-desktop/code#ios-simulator)

> [card] Administration
>
> * [Admin console](/docs/third-party/claude-desktop/admin-console)
> * [Endpoint or gateway configuration](/docs/third-party/claude-desktop/configuration#connection)
> * [Skills, hooks, and plugins distribution](/docs/third-party/claude-desktop/extensions#provide-connectors-and-plugins)
> * [Skill scanning](/docs/third-party/claude-desktop/extensions#skill-scanning)
> * [Status line](/docs/third-party/claude-desktop/status-line)
> * [Organization announcement](/docs/third-party/claude-desktop/configuration#organizationannouncement)
> * [MCP server allowlist](/docs/third-party/claude-desktop/extensions#controlling-user-extensions)
> * [Feature toggles](/docs/third-party/claude-desktop/configuration#capabilities)
> * [Ready-made projects for users](/docs/third-party/claude-desktop/unified-claude#give-users-ready-made-projects)
> * [Incognito chats for users](/docs/third-party/claude-desktop/unified-claude#let-users-start-incognito-chats)
> * [Auto-updates](/docs/third-party/claude-desktop/updates)
> * [Per-user usage caps](/docs/third-party/claude-desktop/configuration#inferencemaxtokensperwindow)
> * [User management via UI](/docs/third-party/claude-desktop/admin-console#connect-your-identity-provider)
> * [RBAC](/docs/third-party/claude-desktop/admin-console#per-group-permission-policies)

> [card] Monitoring and retention
>
> * [OpenTelemetry export](/docs/third-party/claude-desktop/telemetry-export)
> * [Turning off telemetry](/docs/third-party/claude-desktop/telemetry#telemetry-categories)
> * [Data retention policies](/docs/third-party/claude-desktop/data-storage#automatic-deletion-of-idle-sessions)

## Good to know about Claude Desktop on 3P

> [accordion] Notes on setup, limits, monitoring, and data handling
>
> | Topic | What to know |
> | - | - |
> | Sessions and scheduled tasks | Sessions are local, except [Code sessions over SSH](/docs/third-party/claude-desktop/ssh-remote-sessions), and the device must be awake to run long processes and scheduled tasks. If a [scheduled task](/docs/third-party/claude-desktop/scheduled-tasks) is missed because the device is asleep, it runs when the device wakes up. |
> | Memory | [Memory](/docs/third-party/claude-desktop/data-storage#memory) in Claude Desktop on 3P is stored on the device, not on Anthropic infrastructure. Nightly summary generation is not available in Chat on 3P. In Claude Desktop 19.56994.0 or later, Claude can [search the user's earlier chats and tasks](/docs/third-party/claude-desktop/data-storage#access-between-tasks) on the device. What Claude reads becomes part of the conversation, which goes to your inference provider. See [Data handling by provider](/docs/third-party/claude-desktop/overview#data-handling-by-provider). |
> | Web search | Amazon Bedrock deployments and gateways that do not forward Anthropic server tools need a [web search provider](/docs/third-party/claude-desktop/web-tools#web-search-options) configured first. |
> | Claude in Chrome | Claude in Chrome works with Claude Desktop on 3P only in organizations managed from the [Enterprise Admin Console](/docs/third-party/claude-desktop/admin-console). |
> | Auto mode in the Claude tab | A task in the Claude tab offers the **Auto** mode, which needs a [model that supports it](https://code.claude.com/docs/en/permission-modes#eliminate-prompts-with-auto-mode), when an administrator sets [`autoModeEnabled`](/docs/third-party/claude-desktop/configuration#automodeenabled) to `true`. A new task then starts in the mode that the user last picked on the device, or in **Manual** if the user hasn't picked one. Scheduled tasks have [their own permission mode](/docs/third-party/claude-desktop/scheduled-tasks#permission-mode-of-a-scheduled-task-in-the-claude-tab). |
> | Skip all approvals in the Claude tab | In Claude Desktop 20.3155.0 or later, a task in the Claude tab offers the **Skip all approvals** mode when an administrator sets [`skipApprovalsEnabled`](/docs/third-party/claude-desktop/configuration#tasks-that-skip-all-approvals) to `true`. |
> | User management via UI and RBAC | With the [Enterprise Admin Console](/docs/third-party/claude-desktop/admin-console), administrators add users and groups, connect single sign-on and SCIM, assign administrator roles, and set per-group permission policies from **Organization settings** on claude.ai. Deployments configured through MDM or a bootstrap server manage access through those channels. |
> | Monitoring | Many capabilities of the Compliance API and Analytics API can be achieved via [OpenTelemetry export](/docs/third-party/claude-desktop/telemetry-export) to your own collector. In organizations managed from the [Enterprise Admin Console](/docs/third-party/claude-desktop/admin-console), you can turn on the Compliance API and [read administrator activity](/docs/third-party/claude-desktop/admin-console-analytics#audit-administrator-changes) from its Activity Feed. |
> | Telemetry | Claude Desktop on 3P sends [crash reports and product analytics](/docs/third-party/claude-desktop/telemetry#telemetry-categories) to Anthropic by default. This telemetry contains no prompt or response content, and you can fully disable it via managed configuration. |
> | Data handling | [Data handling](/docs/third-party/claude-desktop/overview#data-handling-by-provider) at the inference endpoint depends on the provider you configure. |