# Firewall rules
Source: https://claude.com/docs/third-party/claude-desktop/firewall

Allow the hosts that Claude Desktop on 3P needs on your perimeter firewall, by inference provider, setting, and optional feature

Devices that run Claude Desktop on third-party (3P) need to reach a set of hosts that depends on your inference provider, your settings, and the features you turn on.

> [!NOTE]
>
> For what the app sends to Anthropic and how to turn it off, see [Telemetry and connections to Anthropic](/docs/third-party/claude-desktop/telemetry).

## Build your allowlist

**1. Export the list for your settings**

Open the [in-app configuration window](/docs/third-party/claude-desktop/in-app-configuration#open-the-configuration-window) and go to the **Egress** section. It computes the allowlist from your current settings and can export the list as a text file for your firewall team. Where that list and the tables on this page differ, go by that list for the version that you export it from, and also add the hosts in the next step.

**2. Add hosts to the exported list**

Add these hosts where they apply to your devices:

* **Optional features**: check [Hosts for optional features](#hosts-for-optional-features), and add the [hosts that the **Egress** list can leave out](#hosts-that-the-egress-list-can-leave-out)
* **In-app AWS sign-in**: see [Allow network egress](/docs/third-party/claude-desktop/bedrock#allow-network-egress)
* **An AWS profile that uses IAM Identity Center**: see your provider's tab under [Inference provider hosts](#inference-provider-hosts)
* **A credential helper**: add the hosts that the script calls
* **Enterprise Admin Console**: add the [console's required hosts](/docs/third-party/claude-desktop/admin-console#required-hosts)
* **Security updates for the virtual machine of tasks**: see [Updates inside the virtual machine](#updates-inside-the-virtual-machine)
* **Windows devices**: see [Certificate checks on Windows](#certificate-checks-on-windows)
* **Earlier versions of Claude Desktop**: see the [Sentry hosts](#essential-telemetry-hosts) and the [earlier update hosts and ports](#updates-inside-the-virtual-machine)

**3. Allow the hosts on your perimeter firewall**

Allowlist HTTPS traffic by hostname (SNI). Path-level rules aren't required.

* **Hosts that this page spells out**, such as `downloads.claude.ai`: traffic is HTTPS on port 443, unless the entry says otherwise, as for [plugin updates over SSH](#ports-for-plugin-updates)
* **URLs that you configure**, such as `inferenceGatewayBaseUrl` or `otlpEndpoint`: the URL can name another port, and `otlpEndpoint` can use plain `http://`. The exported list shows such an entry as `host:port`.

If devices connect through a proxy, see [Network proxy](/docs/third-party/claude-desktop/network-proxy) for the default behavior, the traffic that bypasses the proxy, and [TLS-intercepting proxies](/docs/third-party/claude-desktop/network-proxy#tls-intercepting-proxies).

## Perimeter firewall versus agent egress allowlist

Claude Desktop on 3P has two independent network boundaries:

* **Perimeter firewall**: your corporate network controls what the device can reach. Allow [the app's hosts](#build-your-allowlist) on this firewall.
* **Agent egress allowlist**: the [`allowedEgressHosts`](/docs/third-party/claude-desktop/configuration#allowedegresshosts) key controls what the agent's web-fetch and shell tools can reach. A host that the key allows still isn't reachable if your perimeter firewall blocks it.

The agent egress allowlist doesn't limit all traffic from a device, and the diagram shows only the main cases. For where the key applies, see [Web Fetch](/docs/third-party/claude-desktop/web-tools#web-fetch) and [How the egress allowlist applies in Code sessions](/docs/third-party/claude-desktop/web-tools#how-the-egress-allowlist-applies-in-code-sessions).

![Diagram of two network boundaries. On the user's device, Web Fetch in the Claude tab and sandboxed shell commands pass the agent egress allowlist, and then go to your perimeter firewall. Some other traffic, such as inference, hooks that run a command, unsandboxed shell commands, and Web Fetch in Code sessions, isn't blocked by the allowlist and goes to your perimeter firewall. The firewall lets traffic through to the hosts that you allow.](https://mintcdn.com/claude-ai/a6BdppoXz6Wm4vdx/images/third-party/diagrams/network-boundaries.svg?fit=max\&auto=format\&n=a6BdppoXz6Wm4vdx\&q=85\&s=371f7798b66e743249146ce16e43fe62)

## Always required hosts

Allow this host on devices that use the standard installer, whatever your settings are:

| Host | Purpose |
| - | - |
| `downloads.claude.ai` | VM workspace bundle and Claude CLI binary, fetched in the background or at session start |
| `downloads.claude.ai` | Claude Code model catalog (signed picker metadata), polled every 5–15 minutes |

Without this host reachable, chats, tasks, and Code sessions can't start on a device that hasn't yet downloaded the VM workspace bundle and the Claude CLI binary. App updates often change one or both of these components, and the app then downloads the new versions from the same host. Devices installed with the [offline installer variant](/docs/third-party/claude-desktop/offline-installation), which includes both components in the installer package, aren't affected.

The [model catalog](/docs/third-party/claude-desktop/telemetry#model-catalog) isn't needed to run the app. Devices installed with the offline installer request it too.

## Inference provider hosts

Allow the hosts for your configured provider. Conversation content goes to the host whose purpose is model inference.

> [tab] Google Cloud's Agent Platform
>
> | Host | Purpose |
> | - | - |
> | `<region>-aiplatform.googleapis.com` | Model inference for single regions. The `global` region uses `aiplatform.googleapis.com`, and the `eu` / `us` multi-regions use `aiplatform.eu.rep.googleapis.com` / `aiplatform.us.rep.googleapis.com`. Replaced by the host of `inferenceVertexBaseUrl` if set. |
> | `oauth2.googleapis.com` | Google auth token exchange |
> | `sts.googleapis.com` | Google auth token exchange |
> | `accounts.google.com` | Google auth token exchange |
> | `iamcredentials.googleapis.com` | Google auth token exchange |

> [tab] Google Cloud (Anthropic managed)
>
> | Host | Purpose |
> | - | - |
> | `claude.googleapis.com` | Model inference and the model list |
> | `oauth2.googleapis.com`, `sts.googleapis.com`, `accounts.google.com`, `iamcredentials.googleapis.com` | Google auth token exchange, including from a helper script that runs `gcloud` |

> [tab] Amazon Bedrock
>
> | Host | Purpose |
> | - | - |
> | `bedrock-runtime.<region>.amazonaws.com` | Model inference. Replaced by the host of `inferenceBedrockBaseUrl` if set. |
> | `bedrock.<region>.amazonaws.com` | Control plane (model discovery). In Claude Desktop 19.28495.1 or later, your own gateway's host in `inferenceBedrockBaseUrl` replaces it, unless devices use an Amazon Bedrock API key. |
> | `sts.amazonaws.com`, `sts.<region>.amazonaws.com` | STS token exchange (profile auth only) |
> | `portal.sso.<sso-region>.amazonaws.com`, `oidc.<sso-region>.amazonaws.com` | IAM Identity Center sign-in and token refresh, for [in-app AWS sign-in](/docs/third-party/claude-desktop/bedrock#in-app-aws-sign-in) and for named profiles that use IAM Identity Center. `<sso-region>` is `inferenceBedrockSsoRegion` (or the profile's `sso_region`) and can differ from the inference region. |
>
> For AWS GovCloud regions (`us-gov-*`), the app automatically uses the FIPS endpoints instead: `bedrock-runtime-fips.<region>.amazonaws.com` and `bedrock-fips.<region>.amazonaws.com`.

> [tab] Amazon Bedrock Mantle
>
> | Host | Purpose |
> | - | - |
> | `bedrock-mantle.<region>.api.aws` | Model inference. Replaced by the host of `inferenceBedrockBaseUrl` if set. |

> [tab] Claude Platform on AWS
>
> | Host | Purpose |
> | - | - |
> | `aws-external-anthropic.<region>.api.aws` | Model inference and the model list |
> | `sts.amazonaws.com`, `sts.<region>.amazonaws.com` | Temporary AWS credentials (AWS sign-in and AWS profiles only) |
> | `oidc.<sso-region>.amazonaws.com`, `portal.sso.<sso-region>.amazonaws.com` | IAM Identity Center sign-in (AWS sign-in and AWS profiles only). `<sso-region>` is the region where IAM Identity Center is turned on, which can differ from the workspace's region. |
>
> For IAM Identity Center sign-in, the browser also needs to reach your AWS access portal (such as `*.awsapps.com`) and your external identity provider, if IAM Identity Center uses one.

> [tab] Microsoft Foundry
>
> | Host | Purpose |
> | - | - |
> | `<resource>.services.ai.azure.com` | Model inference. Replaced by the host of `inferenceFoundryBaseUrl` if set. |
> | `login.microsoftonline.com` | Entra ID auth (interactive sign-in only) |

> [tab] Gateway
>
> | Host | Purpose |
> | - | - |
> | Host of `inferenceGatewayBaseUrl` | Model inference |

> [tab] Claude API
>
> | Host | Purpose |
> | - | - |
> | `api.anthropic.com` | Model inference; token exchange, renewal, and revocation for browser sign-in |
> | `platform.claude.com` | Browser sign-in page. Contacted only when no static key or credential helper is configured. Browser sign-in also needs the hosts listed for **Sign in with Claude Console** under [Hosts that the **Egress** list can leave out](#hosts-that-the-egress-list-can-leave-out). |

After a local Code session loses its connection to the model inference host, Claude Desktop sends that host `HEAD` requests with no API key, token, or conversation content. When the host answers, Claude Desktop sends **Try again** in the session, up to three times.

## Hosts for updates, telemetry, and services

To turn one of these connections off, see [Turn off connections to Anthropic](/docs/third-party/claude-desktop/telemetry#turn-off-connections-to-anthropic).

### Auto-update hosts

Allow these hosts while `disableAutoUpdates` is `false`:

| Host | Purpose |
| - | - |
| `claude.ai` | Update feed |
| `api.anthropic.com` | Update feed (releases.claude.com when updateViaUpdatesHost is set) |
| `api.anthropic.com` | Update feed (Linux) |
| `downloads.claude.ai` | Update binaries |

With [`updateViaUpdatesHost`](/docs/third-party/claude-desktop/configuration#updateviaupdateshost) set to `true`, the app reads the update feed from `releases.claude.com` instead of `api.anthropic.com`, so updates no longer need `api.anthropic.com`. Update binaries still come from `downloads.claude.ai`.

### Essential telemetry hosts

Allow these hosts while `disableEssentialTelemetry` is `false`:

| Host | Purpose |
| - | - |
| `claude.ai` | Crash and error reporting |
| `claude.ai` | Performance timing |
| `browser-intake-datadoghq.com` | Performance timing |
| `browser-intake-us3-datadoghq.com` | Performance timing |
| `browser-intake-us5-datadoghq.com` | Performance timing |
| `browser-intake-ap1-datadoghq.com` | Performance timing |
| `browser-intake-ap2-datadoghq.com` | Performance timing |
| `browser-intake-datadoghq.eu` | Performance timing |
| `browser-intake-ddog-gov.com` | Performance timing |

Claude Desktop 18.19841.0 and later send the app's crash and error reports to `claude.ai`, so blocking the Sentry hosts doesn't stop the reports from these versions. To stop the reports, set [`disableEssentialTelemetry`](/docs/third-party/claude-desktop/configuration#disableessentialtelemetry) to `true`. Earlier versions send the reports to Sentry, at `sentry.io`, `*.sentry.io`, and `*.ingest.us.sentry.io`, so keep those hosts allowed until every device has updated.

### Non-essential telemetry hosts

Allow these hosts while `disableNonessentialTelemetry` is `false`:

| Host | Purpose |
| - | - |
| `claude.ai` | Analytics events |
| `api.anthropic.com` | Claude Code usage telemetry, Anthropic’s list of plugins, which Claude Code checks for plugin updates, and, on Gateway and Claude API only, Anthropic’s list of MCP servers, which Claude Code reads when it starts |

### Non-essential service hosts

Allow these hosts while `disableNonessentialServices` is `false`:

| Host | Purpose |
| - | - |
| `www.google.com` | Connector and site icons |
| `*.gstatic.com` | Connector and site icons |
| `www.claudeusercontent.com` | Artifact preview iframe |
| `cdnjs.cloudflare.com` | Artifact preview asset CDNs |
| `fonts.googleapis.com` | Artifact preview asset CDNs |
| `cdn.jsdelivr.net` | Artifact preview asset CDNs |
| `*.claudemcpcontent.com` | MCP App widget iframe |
| `assets.claude.ai` | Fonts loaded by MCP App widget iframes |
| `redirector.gvt1.com` | Spellcheck dictionary download (Linux) |
| `*.gvt1.com` | Redirect targets of the spellcheck dictionary download (Linux) |

Each [MCP Apps](/docs/connectors/building/mcp-apps/getting-started) widget loads in a sandboxed iframe on its own generated subdomain of `claudemcpcontent.com`, so allowlist the wildcard.

## Hosts for optional features

Allow these hosts, and the [hosts that the **Egress** list can leave out](#hosts-that-the-egress-list-can-leave-out), for the features that you use.

| Required when | Host |
| - | - |
| [OpenTelemetry export](/docs/third-party/claude-desktop/telemetry-export) is configured | Host of `otlpEndpoint` |
| Python-based desktop extensions are enabled | `github.com`, `objects.githubusercontent.com`, `release-assets.githubusercontent.com`, `pypi.org`, `files.pythonhosted.org`, and, unless `disableAutoUpdates` is `true`, `downloads.claude.ai` |
| Managed MCP servers are configured | Hosts of each entry in `managedMcpServers` (server URL, plus `oauth.authorizationServer` and `login.microsoftonline.com` if configured, and `gmail.googleapis.com` for Google's Gmail server) |
| The [remote Microsoft 365 connector](/docs/third-party/claude-desktop/connectors-m365-remote) is configured | See [Allow the required network hosts](/docs/third-party/claude-desktop/connectors-m365-remote#allow-the-required-network-hosts) |
| [Built-in web search](/docs/third-party/claude-desktop/web-tools#built-in-web-search) is configured | Search provider host of a built-in `websearch` server (`api.search.brave.com`, `api.tavily.com`, `api.exa.ai`, or the host of your `customUrl`). [Image search with Brave](/docs/third-party/claude-desktop/web-tools#image-search-with-brave) also needs `imgs.search.brave.com`. |
| Sandbox web access is configured | Hosts in `allowedEgressHosts`. For `$packageManagers`, the in-app **Egress** section lists each host. With [public web pages open to Web Fetch](/docs/third-party/claude-desktop/web-tools#open-public-pages-or-package-sites), also the websites that Claude should open. |
| [Code](/docs/third-party/claude-desktop/code) sessions can use Web Fetch and [`skipWebFetchPreflight`](/docs/third-party/claude-desktop/configuration#skipwebfetchpreflight) is not `true` | `api.anthropic.com`, for Claude Code's Web Fetch [domain check](/docs/third-party/claude-desktop/web-tools#web-fetch) |
| The [built-in browser](/docs/third-party/claude-desktop/browser) is turned on (`builtinBrowserEnabled` set to `true`) | `releases.claude.com`, for its [site safety check](/docs/third-party/claude-desktop/browser#site-safety-check) |
| [Drawings](/docs/third-party/claude-desktop/telemetry#drawings-and-charts-in-conversations) load libraries, maps, and fonts (Claude Desktop 20.3155.0 or later, where `allowedEgressHosts` allows these sites) | `cdnjs.cloudflare.com`, `cdn.jsdelivr.net`, `unpkg.com`, `esm.sh`, `fonts.googleapis.com`, and `fonts.gstatic.com` |
| Users play [videos on slides](/docs/third-party/claude-desktop/design-and-slides#videos-on-slides) (Claude Desktop 20.3155.0 or later, with `artifactsEnabled` set to `true`) | `www.youtube-nocookie.com`, `player.vimeo.com`, `www.loom.com`, and `drive.google.com`, and the hosts that each of these sites serves its videos from. The sites choose those hosts, and Anthropic has no list of them. |
| [SSH remote sessions](/docs/third-party/claude-desktop/ssh-remote-sessions) are enabled (`sshHostAllowlist` set) | `downloads.claude.ai`. See [Network access](/docs/third-party/claude-desktop/ssh-hosts#network-access) for what devices and hosts download, and for the offline installer. |

### Hosts that the Egress list can leave out

Allow the hosts for these features even when the in-app **Egress** list doesn't show them.

| Required when | Host |
| - | - |
| The local Microsoft 365 connector is configured | `login.microsoftonline.com`, `graph.microsoft.com`, your tenant's SharePoint and OneDrive hosts, and `*.svc.ms`. For the GCC High and DoD hosts, see the network hosts step of [Set up the local connector](/docs/third-party/claude-desktop/connectors-m365-local#set-up-the-local-connector). |
| You want [automatic plugin updates](/docs/third-party/claude-desktop/extensions#automatic-plugin-updates-in-local-code-sessions) in local Code sessions to work | Host of each plugin marketplace that has auto-update on, and the hosts that its plugins come from, such as `github.com`. In Claude Desktop 20.3155.0 or later, or 19.39161.0 or later with the Enterprise Admin Console, an SSH host also needs to reach these hosts for the plugins that are installed on it. See [Ports for plugin updates](#ports-for-plugin-updates). |
| Users sign in with **Sign in with Claude Console** (the [Claude API](/docs/third-party/claude-desktop/claude-api) with no static key or credential helper), which opens the Claude Console sign-in and approval pages in the user's default browser | `platform.claude.com`, `hcaptcha.com`, `*.hcaptcha.com`, `challenges.cloudflare.com`, and, if users sign in to Claude Console with single sign-on, `api.workos.com`, `auth.workos.com`, and `sso.claude.com` |
| [Import from claude.ai](/docs/third-party/claude-desktop/import) is enabled (`claudeAiImport` with `enabled` set to `true`) | `claude.ai`, `assets-proxy.anthropic.com`, `captcha.claudeusercontent.com`, `hcaptcha.com`, `*.hcaptcha.com`, `challenges.cloudflare.com`, `api.anthropic.com`, `storage.googleapis.com`, and, if users sign in to claude.ai with single sign-on, `api.workos.com`, `auth.workos.com`, and `sso.claude.com` |

Import uses its hosts only while a user signs in to claude.ai and fetches an export in the import wizard. Importing a downloaded export file needs none of them. `storage.googleapis.com` serves the export download, and `assets-proxy.anthropic.com` serves the scripts of the claude.ai sign-in and approval pages.

The claude.ai and Claude Console sign-in and approval pages run a browser check from `hcaptcha.com` and `*.hcaptcha.com`. On claude.ai, the check also needs `captcha.claudeusercontent.com`. If a host that the check needs is blocked, signing in or approving can fail with a message that the browser couldn't be verified. Cloudflare can also check the browser, from `challenges.cloudflare.com`, before a page loads.

### Ports for plugin updates

For automatic plugin updates, Claude Code reaches a Git host on a port that depends on the marketplace's or the plugin's address:

* **An address that starts with `https://`**: HTTPS
* **An address that starts with `git@`**: SSH, port 22
* **A plugin that a marketplace lists only by a GitHub `owner/repo` name**: the plugin updates only over SSH, so it needs port 22 to `github.com` and a device with SSH set up for GitHub

If a host is blocked, sessions still start and a plugin that Claude Code can't fetch stays at its installed version.

## Certificate checks on Windows

Windows asks DigiCert whether the certificates that signed Claude Desktop are revoked, for example when you install the `.msix` package. The app's Windows service also has Windows run this check, even while the app is closed. Where you can, allow `ocsp.digicert.com`, `crl3.digicert.com`, and `crl4.digicert.com` over HTTP, port 80.

If you block these hosts, the app installs and runs without the revocation check, and shell commands in tasks can take longer to start. Set the blocking rule to reject connections immediately. If your firewall drops the connections without an answer, an install can take several minutes.

## Updates inside the virtual machine

The virtual machine that runs the shell commands of tasks checks these hosts for security updates to its own operating system, about once a day while the virtual machine is running.

| Host | Port | Used for |
| - | - | - |
| `archive.ubuntu.com`, `security.ubuntu.com` | HTTPS, port 443 | Ubuntu updates on x64 devices |
| `ports.ubuntu.com` | HTTPS, port 443 | Ubuntu updates on Arm devices, including Macs with Apple silicon |

These requests connect directly from the device. They don't use your [proxy](/docs/third-party/claude-desktop/network-proxy#what-is-and-is-not-routed), and `allowedEgressHosts` doesn't limit them. If your firewall blocks the hosts, tasks keep working, and the virtual machine's operating system gets updates only when a Claude Desktop update brings a new version of the virtual machine.

Earlier versions differ:

* **Before Claude Desktop 19.9903.0**: the virtual machine reaches the three Ubuntu hosts over HTTP, port 80
* **Before Claude Desktop 19.28495.1**: the virtual machine also checks `deb.nodesource.com` over HTTPS, port 443, for the Node.js package list