# Deploy Claude Desktop on 3P with Microsoft Foundry
Source: https://claude.com/docs/third-party/claude-desktop/foundry

Set up Microsoft Foundry, choose an authentication path for your organization, and configure Claude Desktop on 3P to use Claude models on Microsoft Foundry

This page is for IT administrators who deploy Claude Desktop on 3P with Microsoft Foundry. If you only need the list of configuration keys, skip to [Configuration keys](#configuration-keys).

> [!NOTE]
>
> Microsoft Foundry offers Claude models in two hosting options, Hosted on Azure and Hosted on Anthropic, and you choose one when you configure the model deployment in Microsoft Foundry. Under both options, Anthropic operates the Claude models and handles conversation data as an independent processor for Microsoft. Your use of Claude through Microsoft Foundry is subject to Anthropic's data use terms.
>
> * Deployments hosted on Azure run inference in an Anthropic-operated service on Azure infrastructure, not in your Azure tenant. For deployments hosted on Azure, Anthropic processes prompts and completions on Azure infrastructure and stores retained content there. Retained content includes content flagged by Anthropic's safety systems for Anthropic to review. Operational data that contains no prompts or completions is stored on Anthropic's systems outside Azure. Examples include safety classifier scores, identifiers, and usage and billing data.
> * Deployments hosted on Anthropic send prompts and completions to Anthropic's own infrastructure for inference.
>
> See [hosting options for Claude in Microsoft Foundry](https://platform.claude.com/docs/en/build-with-claude/claude-in-microsoft-foundry#hosting-options) for details.

## Choose an authentication approach

| Scenario | Use | Per-user identity | Notes |
| - | - | - | - |
| Proof of concept, single team | [API key](#api-key) (`inferenceFoundryApiKey`) | No (shared key) | A long-lived secret distributed in the managed profile. Simplest to start. |
| Broad rollout with per-user identity | [In-app Entra ID sign-in](#in-app-entra-id-sign-in) (`inferenceFoundryTenantId`, `inferenceFoundryClientId`, `inferenceFoundryAuthFlow`) | Yes | Users sign in with their Entra ID account inside the app, through a device code, the system browser, or the OS identity broker. |
| Your organization already has tooling that obtains a Microsoft Foundry credential | [Credential helper](/docs/third-party/claude-desktop/configuration#inferencecredentialhelper) (`inferenceCredentialHelper`) | Depends on what the helper obtains | An executable that prints the credential to stdout at runtime. |

## Set up Azure

Complete these steps once per Azure subscription. You need permission to create resources and, for in-app sign-in, to register an application in Microsoft Entra ID.

**1. Create a Microsoft Foundry resource**

In the Azure portal, create a Microsoft Foundry resource in your subscription. Record the **resource name**; the app constructs the endpoint as `<resource-name>.services.ai.azure.com`. If the app should reach Microsoft Foundry through a gateway or proxy you operate instead, see [Route requests through a gateway](#route-requests-through-a-gateway). The resource name is still required in that case.

**2. Deploy the Claude models**

In the Microsoft Foundry portal for your resource, deploy the Claude models you intend to serve. Record each **deployment name**; you will list these in `inferenceModels`.

**3. Obtain an API key (API-key approach only)**

If you chose the API-key approach, go to **Build > Models** in the Microsoft Foundry portal, with the **New Foundry** toggle on. Open your Claude deployment, and copy the **Key** from the **Details** tab. You will place the key in the managed configuration in [Configure the app](#configure-the-app).

**4. Register an Entra ID application (in-app sign-in only)**

If you chose in-app Entra ID sign-in, register an application in the [Microsoft Entra admin center](https://entra.microsoft.com) under **Identity → Applications → App registrations → New registration**. On the registration:

* Under **API permissions**, select **Add a permission**, find **Azure Cognitive Services** in the API picker, and add the **Delegated** permission **user_impersonation** so the issued token is accepted by your Microsoft Foundry resource. (The app requests this permission as the scope `https://cognitiveservices.azure.com/.default`.) All three sign-in flows need it. After adding the permission, select **Grant admin consent**; in tenants that disable user consent, sign-in fails with error code `AADSTS65001` until consent is granted.
* Under **Authentication**, complete the setup for the sign-in flow you plan to use (see [In-app Entra ID sign-in](#in-app-entra-id-sign-in) for how the flows differ):
  * For the device-code flow (the default), enable **Allow public client flows**. Entra ID rejects device-code sign-in without it.
  * For the browser flow (`inferenceFoundryAuthFlow` set to `browser`), select **Add a platform → Mobile and desktop applications** and add the redirect URI `http://127.0.0.1/callback`. Use the literal address `127.0.0.1`, not `localhost`: Entra ID matches the scheme, host, and path exactly and ignores only the port. The browser flow completes sign-in without **Allow public client flows**. Conditional Access policies that block the device-code authentication flow do not apply to the browser flow.
  * For the broker flow (`inferenceFoundryAuthFlow` set to `broker`), enable **Allow public client flows** and add the platform's broker redirect URI under **Mobile and desktop applications**. See [Register the Entra ID application](/docs/third-party/claude-desktop/entra-broker#register-the-entra-id-application) on the OS identity broker page for the redirect URI values and why the public-client setting is required.

Record the **Directory (tenant) ID** and **Application (client) ID**.

Grant the users or groups who will sign in a role on the Microsoft Foundry resource that permits inference (for example, **Cognitive Services User**).

## Prepare devices

### API key

No per-device preparation is required. Place the resource's API key in the managed configuration as `inferenceFoundryApiKey`.

### In-app Entra ID sign-in

Distribute `inferenceFoundryTenantId` and `inferenceFoundryClientId` in the managed configuration. To use the browser or broker flow instead of the default device-code flow, also set `inferenceFoundryAuthFlow` to `browser` or `broker`.

The device-code and browser flows need no per-device preparation. The broker flow signs in through the operating system's native Microsoft identity broker, so each device must meet the platform requirements on the [OS identity broker](/docs/third-party/claude-desktop/entra-broker#prepare-devices) page.

When the tenant and client IDs are set and `inferenceCredentialKind` is `interactive`, the app shows a **Sign in with Microsoft** page at first launch. Clicking the button starts a sign-in against `login.microsoftonline.com`; what the user sees depends on `inferenceFoundryAuthFlow`:

* **Device code** (the key is unset or `device-code`): the app displays a short verification code and opens the Microsoft sign-in page in the default browser, where the user enters the code and approves access.
* **Browser** (the key is `browser`): the app opens the Microsoft sign-in page in the default browser, where the user signs in and approves access. The browser shows a confirmation page and the user switches back to the app; there is no code to enter.
* **Broker** (the key is `broker`): the app opens the operating system's native Microsoft account picker, where the user selects or signs in to a work account. The dialog closes and the app closes the sign-in page; nothing opens in the browser. Because the broker issues the token, sign-in satisfies Conditional Access policies that require a compliant or managed device or token protection, which the other two flows cannot satisfy on their own. See [Sign in through the OS identity broker](/docs/third-party/claude-desktop/entra-broker) for what the broker is and when to choose it.

For where the app stores the credential, see [Entra ID token storage and renewal](#entra-id-token-storage-and-renewal).

> [!NOTE]
>
> If you manage this configuration from the Enterprise Admin Console, and developers sign in to your organization from Claude Code in the terminal, Claude Code 2.1.345 and later also signs developers in with Entra ID, unless `inferenceFoundryAuthFlow` is `broker` and you haven't [allowed browser sign-in](/docs/third-party/claude-desktop/entra-broker#allow-browser-sign-in-where-your-gateway-uses-the-entra-broker). Where Claude Code signs developers in, their own Azure credentials and Microsoft Foundry keys don't sign model requests. See [Prepare in-app sign-in to your cloud provider](/docs/third-party/claude-desktop/admin-console-claude-code#prepare-in-app-sign-in-to-your-cloud-provider) before developers update.

`inferenceFoundryTenantId`, `inferenceFoundryClientId`, and `inferenceFoundryAuthFlow` can be set through the [Enterprise Admin Console](/docs/third-party/claude-desktop/admin-console#choose-how-users-authenticate-to-your-provider), an MDM profile, or a [bootstrap server](/docs/third-party/claude-desktop/bootstrap). When a bootstrap server delivers `inferenceFoundryResource`, `inferenceFoundryTenantId`, or `inferenceFoundryClientId`, these keys are among the [keys that require user consent](/docs/third-party/claude-desktop/bootstrap#keys-that-require-user-consent), so users may see a one-time approval dialog depending on how `bootstrapUrl` reached the device.

#### Allow network egress

The sign-in flow reaches `login.microsoftonline.com` in addition to your Microsoft Foundry endpoint. Both hosts are included automatically in the **Egress** section of the in-app configuration window when `inferenceFoundryResource` and `inferenceFoundryTenantId` are set. When you [route requests through a gateway](#route-requests-through-a-gateway), the gateway's host replaces the resource host in the **Egress** section.

## Configure the app

1. On an evaluation device, open the [in-app configuration window](/docs/third-party/claude-desktop/in-app-configuration#open-the-configuration-window) (**Developer > Configure Third-Party Inference…**).
2. In the **Connection** section, set **Inference provider** to **Foundry**.
3. In the **Foundry credentials** card, fill in the [connection fields](#connection-fields).
4. Under **Models**, add at least one **Model list** entry using the Microsoft Foundry deployment name.
5. Click **Export** to produce a `.mobileconfig` (macOS) or `.reg` (Windows) file, and [deploy the file with MDM](/docs/third-party/claude-desktop/mdm).

### Connection fields

Enter the values for the authentication approach that you chose:

| Field | API key | In-app Entra ID sign-in |
| - | - | - |
| Credential kind | **Static API key** | **Interactive sign-in** |
| Azure AI Foundry resource name | `your-foundry-resource` | `your-foundry-resource` |
| Azure AI Foundry API key | your resource key | *field hidden* |
| Entra ID tenant ID | *field hidden* | `00000000-0000-0000-0000-000000000000` |
| Entra ID client ID | *field hidden* | `11111111-1111-1111-1111-111111111111` |
| Entra ID sign-in flow | *field hidden* | `browser` or `broker`, or leave empty for the default device-code flow |
| Azure AI Foundry base URL | *optional*, see [Route requests through a gateway](#route-requests-through-a-gateway) | *optional* |

For a [credential helper](/docs/third-party/claude-desktop/configuration#inferencecredentialhelper), set **Credential kind** to **Helper script**.

### Configuration keys

Set `inferenceProvider` to `foundry`, supply the resource name, and provide exactly one credential source.

[Entry labels](/docs/third-party/claude-desktop/configuration#entry-labels) says what each label means.

#### `inferenceFoundryResource`

string

Consent required (A value that a bootstrap server delivers applies only after the user approves it, unless machine-scoped device management set that server's address. The trustBootstrapDelivery key overrides that default. A value set in an MDM profile, the local configuration file or the Enterprise Admin Console needs no approval.)

Since 1.2581.0

**Azure AI Foundry resource name.** Azure AI Foundry resource name used to construct the endpoint URL.

***

#### `inferenceFoundryBaseUrl`

string

Consent required (A value that a bootstrap server delivers applies only after the user approves it, unless machine-scoped device management set that server's address. The trustBootstrapDelivery key overrides that default. A value set in an MDM profile, the local configuration file or the Enterprise Admin Console needs no approval.)

Origin-pinned (A URL that a bootstrap server delivers must share the origin of bootstrapUrl, or Claude Desktop drops it. The limit is lifted when bootstrapOidc is set, and it does not apply to a value set in an MDM profile, the local configuration file or the Enterprise Admin Console.)

Since 2.110.0

**Azure AI Foundry base URL.** Full base URL for a gateway or proxy in front of Foundry, path included (replaces [https://RESOURCE.services.ai.azure.com/anthropic](https://RESOURCE.services.ai.azure.com/anthropic)).

> [accordion] More detail
>
> Point it only at a gateway or proxy that you run. Requests carry the credential that the app would send to Foundry: the user's Entra ID token, the API key or the helper script's output.
>
> Use the value that you would give Claude Code as `ANTHROPIC_FOUNDRY_BASE_URL`. `inferenceFoundryResource` is still required and should name the resource behind the gateway.

***

#### `inferenceFoundryApiKey`

stringSince 1.2581.0

**Azure AI Foundry API key.** API key for Azure AI Foundry inference.

***

#### `inferenceFoundryTenantId`

string

Consent required (A value that a bootstrap server delivers applies only after the user approves it, unless machine-scoped device management set that server's address. The trustBootstrapDelivery key overrides that default. A value set in an MDM profile, the local configuration file or the Enterprise Admin Console needs no approval.)

Since 1.9255.0

**Entra ID tenant ID.** Directory (tenant) ID of the Entra ID app registration that has the Cognitive Services scope.

***

#### `inferenceFoundryClientId`

string

Consent required (A value that a bootstrap server delivers applies only after the user approves it, unless machine-scoped device management set that server's address. The trustBootstrapDelivery key overrides that default. A value set in an MDM profile, the local configuration file or the Enterprise Admin Console needs no approval.)

Since 1.9255.0

**Entra ID client ID.** Application (client) ID of the Entra ID app registration. Device-code sign-in requires the app to allow public client flows.

***

#### `inferenceFoundryAuthFlow`

enumSince 1.19367.0

**Entra ID sign-in flow.** How Entra sign-in runs: device code (default), system browser, or the OS identity broker.

One of: `device-code`, `browser`, `broker`

> [accordion] More detail
>
> * **`device-code`:** shows a code to enter at microsoft.com/devicelogin. The app registration must have **Allow public client flows** enabled.
> * **`browser`:** register `http://127.0.0.1/callback` under **Mobile and desktop applications**. It works with **Allow public client flows** disabled. Conditional Access policies that block device-code sign-in do not affect it.
> * **`broker`:** uses Web Account Manager on Windows or Company Portal on macOS, and does not work on Linux. It can satisfy Conditional Access device and token-protection policies. Add the redirect URIs from [Register the Entra ID application](https://claude.com/docs/third-party/claude-desktop/entra-broker#register-the-entra-id-application).

***

You must also set `inferenceModels` to a list of Microsoft Foundry deployment names. See the [Configuration reference](/docs/third-party/claude-desktop/configuration#inferencemodels).

### Keep Auto mode working after the built-in safety check ends

In [**Auto mode**](/docs/third-party/claude-desktop/configuration#automodeenabled), a safety check reviews Claude's actions and blocks the ones it judges risky. Sessions ask your model provider for the review. Each request that asks for the review describes the session to the provider, with details such as folder paths and a user name.

Claude Code, which runs Claude Desktop's sessions, has a built-in safety check that reviews actions when your provider doesn't. The built-in safety check ends on February 16, 2027, at 10 AM Pacific Time (18:00 UTC), for all organizations. In announcements about this change, "client-side checks" means the built-in safety check, and "server-side checks" means the provider's review.

After the built-in safety check ends, sessions that get the provider's review work as before. An action that needs a review and doesn't get one [waits for a user's approval or doesn't run](/docs/third-party/claude-desktop/gateway-auto-mode#what-users-see-after-the-built-in-safety-check-ends). To keep Auto mode working, do the following before the check ends:

1. **Confirm that your provider reviews actions.** For each model that your users can select, follow [Test Auto mode checks on one device](/docs/third-party/claude-desktop/gateway-auto-mode#test-auto-mode-checks-on-one-device), starting at the step **Start a Code session in Auto mode**. Skip any instruction about the **Server-side Auto mode checks** setting, which has no effect with this provider. The test passes when the diagnostic report shows a `verdict` line and doesn't show a `no_verdict` line.

   Where the [results table](/docs/third-party/claude-desktop/gateway-auto-mode#auto-mode-check-results-in-the-diagnostic-report) tells you to check a gateway, check the proxy that you set with a base URL key, if you use one.

2. **Update Claude Desktop to 19.9903.1 or later on every device.** After the check ends, turns in Auto mode can fail on earlier versions. If you install Claude Code on SSH hosts yourself, [update those hosts first](/docs/third-party/claude-desktop/ssh-remote-sessions#install-new-versions-before-devices-update).

If, by the time the built-in safety check ends, your provider doesn't review actions for a model that your users need, turn off **Allow Auto mode** ([`autoModeEnabled`](/docs/third-party/claude-desktop/configuration#automodeenabled)). This removes Auto mode from the Claude tab and the Code tab once each user [quits and reopens Claude Desktop](/docs/third-party/claude-desktop/configuration-format#when-a-configuration-change-on-a-device-takes-effect).

After the built-in safety check ends, sessions ask your provider for the review even if the `CLAUDE_CODE_AUTO_MODE_SERVER` variable is `0`. If you rely on that variable to stop Code sessions from sending session details to your provider, turn off **Allow Auto mode** before the check ends.

### Review of shell commands in Manual mode

In Claude Desktop 19.39161.1 or later, a session in the Claude tab in **Manual** mode asks your inference provider to review Claude's shell commands and the sub-agents that Claude starts, even where [`autoModeEnabled`](/docs/third-party/claude-desktop/configuration#automodeenabled) is `false`. That includes a scheduled task's runs, and a chat where [advanced file analysis](/docs/third-party/claude-desktop/chat#advanced-file-analysis) is on. No Claude Desktop setting turns this review off.

* **What the provider receives**: each request of such a session describes the session, with details such as folder paths and a user name.
* **If the review flags a command**: the command doesn't run, and Claude doesn't ask the user.
* **If a command gets no verdict**: your [`builtinToolPolicy`](/docs/third-party/claude-desktop/configuration#builtintoolpolicy) decides. By default, the command runs, but Claude can refuse it if the request's content prevented the review, for example because the request was too long. With `Bash` set to `"ask"`, Claude asks the user first.
* **If you send requests through your own proxy**: have the proxy pass each request through unchanged. If the proxy refuses requests that ask for the review, turns in the Claude tab can fail.

## Route requests through a gateway

To send Microsoft Foundry traffic through a gateway or proxy you operate, such as Azure API Management in front of the resource, set `inferenceFoundryBaseUrl` (**Azure AI Foundry base URL**) to the gateway's base URL including any path, for example `https://llm-gateway.example.com/foundry`. `inferenceFoundryResource` is still required.

* **Effect**: the gateway's base URL replaces the default `https://<resource-name>.services.ai.azure.com/anthropic` endpoint in the Claude and Code tabs.
* **Value**: `inferenceFoundryBaseUrl` takes the same value as Claude Code's `ANTHROPIC_FOUNDRY_BASE_URL`, so you can use one value for both settings. The value must use `https`, except that a value from an MDM profile or the local configuration file may use `http` for a proxy that listens on the device's own loopback address. A bootstrap server response cannot deliver a loopback value.
* **Delivery**: you can set `inferenceFoundryBaseUrl` in an MDM profile, in the local configuration file, or from a [bootstrap server](/docs/third-party/claude-desktop/bootstrap). From a bootstrap server, `inferenceFoundryBaseUrl` is one of the [keys that require user consent](/docs/third-party/claude-desktop/bootstrap#keys-that-require-user-consent).

The app sends the gateway the same credential it would send Microsoft Foundry: the API key, the credential helper's output, or, with in-app sign-in, each user's Entra ID token issued for the Azure Cognitive Services audience. A gateway that validates tokens must therefore accept that audience. If you want users to sign in against your own API's app registration instead, for example to map app roles to gateway policy, use the [gateway provider](/docs/third-party/claude-desktop/gateway) with its [Entra ID sign-in](/docs/third-party/claude-desktop/gateway-sso) rather than the Microsoft Foundry provider.

The Claude add-in for Microsoft 365 does not apply `inferenceFoundryBaseUrl` yet and keeps calling the resource endpoint directly. If the add-in must also go through your gateway, see [Route Foundry direct through your own gateway](/docs/office-agents/third-party-platforms#route-foundry-direct-through-your-own-gateway) in the add-in's setup guide.

## Entra ID token storage and renewal

After a user completes [in-app Entra ID sign-in](#in-app-entra-id-sign-in), the app closes the sign-in page and keeps the user signed in:

* **Device-code and browser flows**: the app stores the refresh token encrypted with the operating system's secure storage (Keychain on macOS, DPAPI on Windows). Both flows store the same token against the same app registration, so switching between them later does not itself prompt users to sign in again.
* **Broker flow**: the operating system's broker holds the credential, and the app stores only a reference to the signed-in account.

If the app can no longer renew the credential silently, it shows a **Sign in again** prompt; clicking it reopens the configured sign-in flow. For the device-code and browser flows this happens when the stored refresh token expires or is revoked. For the broker flow it happens when the broker can no longer renew the token silently.

## Troubleshoot

To check each key's value and whether the provider settings are valid, see [Verifying the deployment](/docs/third-party/claude-desktop/installation#verifying-the-deployment). To find out why the app doesn't enter 3P mode, see [Troubleshoot installation and setup](/docs/third-party/claude-desktop/installation-troubleshooting#the-app-shows-the-claude-ai-sign-in-screen). Application log locations are listed in [User identity and local data](/docs/third-party/claude-desktop/data-storage#where-data-lives).

### Entra ID sign-in fails

Find the error in this list. To change the app registration, open it under **App registrations** in the [Microsoft Entra admin center](https://entra.microsoft.com).

* **A failure at the token step**: confirm the **Azure Cognitive Services** permission is granted and consented on the app registration. For the device-code flow, also confirm **Allow public client flows** is enabled.
* **`AADSTS650057`**: the **user_impersonation** permission is missing from the app registration. Add it under **API permissions**.
* **`AADSTS65001`**: neither an administrator nor the user has consented to the **user_impersonation** permission. Select **Grant admin consent** on the **API permissions** page, or have the user accept the consent prompt if your tenant allows user consent.
* **`AADSTS50011` in the browser, with the browser flow**: the redirect URI is missing from the app registration or does not match. Add `http://127.0.0.1/callback` under **Authentication > Mobile and desktop applications**, using the literal address `127.0.0.1`, not `localhost`.
* **`AADSTS7000218` in the application logs, after the browser shows the confirmation page**: the redirect URI is registered under the **Web** platform. Move it under **Mobile and desktop applications**.
* **A failure with the broker flow**: for `AADSTS50011`, `AADSTS900971`, `AADSTS7000218`, or a message that the OS identity broker is unavailable, see [Troubleshoot](/docs/third-party/claude-desktop/entra-broker#troubleshoot) on the OS identity broker page. To unblock a device that cannot meet the broker requirements, set `inferenceFoundryAuthFlow` to `browser` for that device instead.

Each sign-in attempt has a time limit: five minutes for the device-code and broker flows and ten minutes for the browser flow. If the user does not finish within the limit, the attempt fails and the user can click **Sign in with Microsoft** to start again.