# Deploy Claude Desktop on 3P with an LLM gateway
Source: https://claude.com/docs/third-party/claude-desktop/gateway

Configure Claude Desktop on 3P to use Claude models on a self-hosted gateway that implements the Anthropic Messages API

Claude Desktop on third-party (3P) can use an LLM gateway that you host, such as LiteLLM, Portkey, or an in-house proxy, as its inference provider. Sessions in the Claude and Code tabs send their model requests to your gateway, which forwards them to the provider that serves the Claude models. With [single sign-on](/docs/third-party/claude-desktop/gateway-sso), users sign in at your identity provider, and you configure your gateway to check the signature, audience, and issuer of the token that the app sends.

![Diagram of the request path through an LLM gateway. Claude Desktop sends model requests with a credential to the gateway that you host. The gateway forwards the requests to the model provider, and the responses come back through the gateway. With single sign-on only, the user signs in at your identity provider, which issues the token that the app sends, and the gateway checks the token's signature, audience, and issuer.](https://mintcdn.com/claude-ai/Qee3oBM33zKlZUxY/images/third-party/diagrams/gateway-request-path.svg?fit=max\&auto=format\&n=Qee3oBM33zKlZUxY\&q=85\&s=f457dc89fce5b0d46e7804bd94031574)

## Connect Claude Desktop to your gateway

Build and test the configuration on one device, then export it for your fleet.

**1. Prepare your gateway**

The gateway must implement the Anthropic [Messages API](https://docs.claude.com/en/api/messages):

* **`POST /v1/messages`** is required, with [streaming](https://docs.claude.com/en/api/streaming) and [tool use](https://docs.claude.com/en/docs/tool-use)
* **`GET /v1/models`** is optional. If the gateway implements it, Claude Desktop discovers the available models. If not, [list the models yourself](#models).
* **`GET /api/oauth/usage`** is optional. If the gateway implements it, users [see their own limits](/docs/third-party/claude-desktop/gateway-spend-limits#show-users-their-limits), and a notice when they're near one. It isn't used with a static API key.

Then check your gateway against the [gateway requirements](/docs/third-party/claude-desktop/gateway-requirements).

**2. Choose how users authenticate**

Pick the credential that the app sends to your gateway:

* **Static API key**: for a proof of concept, or where your gateway already issues per-team keys. Generate the key in your gateway. Devices need no preparation. The key is a long-lived secret that you distribute in the managed profile, as `inferenceGatewayApiKey`.
* **Single sign-on**: for per-user attribution and your identity provider's enforcement, such as MFA and conditional access. Each user signs in with their own work account. Follow [Set up single sign-on for an LLM gateway](/docs/third-party/claude-desktop/gateway-sso) in place of the **Configure the app** step.
* **Credential helper**: where you already have tooling that obtains a gateway credential. The [helper](/docs/third-party/claude-desktop/credential-helper) (`inferenceCredentialHelper`) is an executable that prints the credential to stdout at runtime.

If your gateway requires mutual TLS, also [set up a client certificate](#set-up-a-client-certificate) before you test the connection.

**3. Configure the app**

Open the [in-app configuration window](/docs/third-party/claude-desktop/in-app-configuration#open-the-configuration-window) (**Developer > Configure Third-Party Inference…**). In the **Connection** section, set **Inference provider** to **Gateway**, then fill in the **Gateway credentials** card:

* **Credential kind**: select **Static API key**, or **Helper script** for a [credential helper](/docs/third-party/claude-desktop/configuration#inferencecredentialhelper)
* **Gateway base URL**: enter your gateway's address, such as `https://llm-gateway.example.corp`. Leave out `/v1` at the end, because the app adds `/v1/messages`.
* **Gateway API key**: with **Static API key**, enter your gateway key, or a placeholder if your gateway has none
* **Helper script**: with that credential kind, enter the absolute path to your helper
* **Gateway auth scheme**: select **Bearer** (default) or **x-api-key**

**4. Test the connection**

Click **Test connection** to send a test request to your gateway. To try real sessions on this device, click **Apply Changes** and **Save & Restart**, then send a message in the Claude tab and in the Code tab. If either fails, see [Troubleshoot an LLM gateway](/docs/third-party/claude-desktop/gateway-troubleshooting).

Also [test Auto mode checks](/docs/third-party/claude-desktop/gateway-auto-mode#test-auto-mode-checks-on-one-device).

**5. Export and deploy the configuration**

[Open the configuration window](/docs/third-party/claude-desktop/in-app-configuration#open-the-configuration-window) again, and click **Export** to produce a `.mobileconfig` (macOS) or `.reg` (Windows) file for your MDM. See [Deploy with MDM](/docs/third-party/claude-desktop/mdm).

## Set up a client certificate

If your gateway requires a TLS client certificate (mutual TLS, or mTLS), each device needs a certificate in two places. The app uses the operating system's certificate store for its own requests, such as **Test connection**. Sessions run on Claude Code, which reads the certificate and its private key from files.

For Code sessions over SSH or in Windows Subsystem for Linux (WSL), also [give Claude Code a certificate](https://code.claude.com/docs/en/network-config#mtls-authentication) on the SSH host or in the WSL distribution. If you use managed settings, follow [Add a key to Claude Code managed settings](/docs/third-party/claude-desktop/code-managed-settings), because new managed settings can replace Claude Desktop's policy, including the sandbox.

On each device:

1. Install the certificate and its private key in the operating system's certificate store, such as the keychain on macOS.

2. Save the certificate and its private key as PEM files, and limit read access to the users who run Claude Desktop on the device. If you can't export the key from the store, issue a separate certificate as files. Commands in a Code session may be able to read the files, so give each device its own certificate.

3. Add the absolute paths of both files to `env` in [Claude Code managed settings](/docs/third-party/claude-desktop/code#interaction-with-claude-code%E2%80%99s-own-managed-settings). The paths apply to every user of the device. For example, on macOS:

   ```json /Library/Application Support/ClaudeCode/managed-settings.json theme={null}
   {
     "env": {
       "CLAUDE_CODE_CLIENT_CERT": "/path/to/client-cert.pem",
       "CLAUDE_CODE_CLIENT_KEY": "/path/to/client-key.pem"
     },
     "parentSettingsBehavior": "merge"
   }
   ```

   In a device's first managed settings, include `parentSettingsBehavior`, or they can replace Claude Desktop's policy, including the sandbox. In existing settings, leave that key as it is. Follow [Add a key to Claude Code managed settings](/docs/third-party/claude-desktop/code-managed-settings).

   If the private key is encrypted, also set `CLAUDE_CODE_CLIENT_KEY_PASSPHRASE`. The settings hold the passphrase in plain text that the device's users can read.

4. Configure the app for [an API key or a helper](#configure-the-app) or for [single sign-on](/docs/third-party/claude-desktop/gateway-sso#set-up-single-sign-on), then click **Apply Changes** and **Save & Restart**. The app presents the certificate only after you apply the gateway's address. If the app is already configured, quit and reopen it.

5. To check the certificate in the store, click **Test connection** in the [configuration window](/docs/third-party/claude-desktop/in-app-configuration#open-the-configuration-window). To check the files, send a message in the Claude tab and in the Code tab, and confirm that Claude replies.

## Models

The model picker gets its models in one of these ways:

* **Discovered from your gateway**: when `inferenceModels` is unset, the app fills the picker from your gateway's `GET /v1/models` response. It shows only models whose IDs are recognizably Claude.
* **Listed by you**: set [`inferenceModels`](/docs/third-party/claude-desktop/configuration#models) to replace discovery with an explicit list. Use the model IDs that your gateway expects, for example `bedrock/us.anthropic.claude-opus-5` for a LiteLLM-style routing prefix.

### Gateways without a model list

If your gateway doesn't implement `GET /v1/models`, give every `inferenceModels` entry the full model ID your gateway accepts. The app then skips the `/v1/models` call, unless `modelDiscoveryEnabled` is `true`.

A bare tier alias such as `sonnet` can't be resolved without discovery, so a list that contains one keeps discovery on. If discovery stays on and your gateway answers the call with an error, the app falls back to the `inferenceModels` list immediately. A gateway that accepts the call and hangs delays the model list at launch by up to 30 seconds in Claude Desktop 19.56994.0 or later, and by up to 10 seconds in earlier versions.

### Routing aliases

If your gateway serves Claude models under routing aliases, list each alias in `inferenceModels` and set `behavesAs` on its entry to the ID of the Claude model it routes to, such as `claude-sonnet-5`. Requires Claude Desktop 4.29.0 or later.

* **An alias without a model version**: users get that model's **Effort** control, and sessions assume that model's [context window](/docs/third-party/claude-desktop/gateway-context-window)
* **An alias that contains a model version**: see [Map an unrecognized model ID to a Claude model](/docs/third-party/claude-desktop/models#map-an-unrecognized-model-id-to-a-claude-model)

### Optional fields in the model list

The app reads these optional fields on each model object in your gateway's `/v1/models` response:

* **`anthropic_family_tier`**: marks the Claude tier that the model serves, such as `sonnet` or `opus`. The app and its sessions use the marked model when they need that tier, such as for a sub-agent that asks for `sonnet`, even if the user picked another model.
* **`is_family_default: true`**: marks the model to use when several models map to the same tier
* **`display_name`**: sets the picker label when the app can't derive one from the model ID
* **`description`**: adds a one-line description beneath the label
* **`supports_1m: true`, or a `max_input_tokens` value of 1,000,000 or more**: marks a discovered model as supporting the 1M-token context window, as `supports1m` does on an `inferenceModels` entry

These fields have no effect when the app [skips the `/v1/models` call](#gateways-without-a-model-list) because every `inferenceModels` entry is a full model ID. In that case, use the fields of the [`inferenceModels`](/docs/third-party/claude-desktop/configuration#inferencemodels) entries, such as `anthropicFamilyTier` and `supports1m`.

## Auto mode checks

In [**Auto mode**](/docs/third-party/claude-desktop/configuration#automodeenabled), a safety check reviews Claude's actions and blocks the ones it judges risky.

If you manage the gateway, follow the steps in [Keep Auto mode working after the built-in safety check ends](/docs/third-party/claude-desktop/gateway-auto-mode#keep-auto-mode-working-after-the-built-in-safety-check-ends).

> [!NOTE]
>
> If one of these messages in Claude Desktop sent you here:
>
> * **Auto mode switched to its built-in safety check for this session**: you can keep working. Where Code shows these words on a card, the turn waits until you select **Continue**.
> * A message that gives an end date for Auto mode's built-in safety check: you can keep working. Your administrator needs to [prepare your organization's gateway and devices](/docs/third-party/claude-desktop/gateway-auto-mode#keep-auto-mode-working-after-the-built-in-safety-check-ends) before the check ends.
> * **Auto mode can't check actions in this session**: Claude Code's built-in safety check [has ended](/docs/third-party/claude-desktop/gateway-auto-mode#what-users-see-after-the-built-in-safety-check-ends), so Code asks you to approve the actions that the check used to review. No safety check has reviewed these actions, so read each one before you select **Allow once**. **Deny** ends the turn. In a task, in a scheduled task, and where Auto mode block rules are set, Claude Desktop refuses these actions instead of asking.
>
> Share this section with whoever manages Claude Desktop or the gateway for you.

By default, sessions ask the model provider behind your gateway for the review. Each request that asks for the review describes the session to your gateway and your provider, with [details such as folder paths and a user name](/docs/third-party/claude-desktop/gateway-auto-mode#gateway-requirements-for-auto-mode-checks). For which sessions ask and how to stop the requests, see [Turn off server-side Auto mode checks](/docs/third-party/claude-desktop/gateway-auto-mode#turn-off-server-side-auto-mode-checks) and [Review of shell commands in Manual mode](/docs/third-party/claude-desktop/gateway-auto-mode#review-of-shell-commands-in-manual-mode).

For more, see [Auto mode checks on an LLM gateway](/docs/third-party/claude-desktop/gateway-auto-mode):

* [Gateway requirements for Auto mode checks](/docs/third-party/claude-desktop/gateway-auto-mode#gateway-requirements-for-auto-mode-checks)
* [Test Auto mode checks on one device](/docs/third-party/claude-desktop/gateway-auto-mode#test-auto-mode-checks-on-one-device), and [read the results](/docs/third-party/claude-desktop/gateway-auto-mode#auto-mode-check-results-in-the-diagnostic-report)
* What users see [when no verdict arrives](/docs/third-party/claude-desktop/gateway-auto-mode#what-users-see-when-no-auto-mode-verdict-arrives) and [after the built-in safety check ends](/docs/third-party/claude-desktop/gateway-auto-mode#what-users-see-after-the-built-in-safety-check-ends)

## Related gateway tasks

Follow the guide for your task:

* Set up single sign-on [with Okta](/docs/third-party/claude-desktop/gateway-sso#use-okta-as-the-identity-provider), or [map users at the gateway](/docs/third-party/claude-desktop/gateway-sso#map-users-at-the-gateway)
* Control [refresh tokens and session lifetime](/docs/third-party/claude-desktop/gateway-sso#refresh-tokens-and-session-lifetime), or write the [single sign-on configuration keys](/docs/third-party/claude-desktop/gateway-sso#single-sign-on-configuration-keys) yourself, including the **Identity provider sign-in (OIDC)** credential kind
* Let sessions use the [full context window](/docs/third-party/claude-desktop/gateway-context-window), including [Code sessions on 1M models](/docs/third-party/claude-desktop/gateway-context-window#compaction-in-code-sessions-on-1m-models) and [model IDs that sessions don't recognize](/docs/third-party/claude-desktop/gateway-context-window#context-window-for-unrecognized-model-ids)
* Meet the requirements for [preserved thinking](/docs/third-party/claude-desktop/gateway-requirements#gateway-requirements-for-preserved-thinking)
* Turn [MCP tool search](/docs/third-party/claude-desktop/gateway-requirements#mcp-tool-search) on or off
* [Block requests at a spend limit](/docs/third-party/claude-desktop/gateway-spend-limits) with your own message, or [warn users first](/docs/third-party/claude-desktop/gateway-spend-limits#warn-users-before-the-spend-limit)
* [Refuse a message under your content policy](/docs/third-party/claude-desktop/gateway-requirements#refuse-a-message-under-your-content-policy) with your own message
* [Troubleshoot](/docs/third-party/claude-desktop/gateway-troubleshooting) gateway errors

## Configuration keys

To write the configuration yourself, set `inferenceProvider` to `gateway`, and supply the base URL and credentials with these keys.

To send additional HTTP headers on every inference request (tenant routing, org IDs, and similar), set [`inferenceCustomHeaders`](/docs/third-party/claude-desktop/configuration#inferencecustomheaders), which applies to all providers. To send a value that differs by chat, task, or Code session, such as a client's code, give a tag a [`header`](/docs/third-party/claude-desktop/usage-tags#see-cost-by-tag-at-your-gateway-or-provider).

[Entry labels](/docs/third-party/claude-desktop/configuration#entry-labels) says what each label means.

#### `inferenceGatewayBaseUrl`

string

Consent required (A value that a bootstrap server delivers applies only after the user approves it, unless machine-scoped device management set that server's address. The trustBootstrapDelivery key overrides that default. A value set in an MDM profile, the local configuration file or the Enterprise Admin Console needs no approval.)

Origin-pinned (A URL that a bootstrap server delivers must share the origin of bootstrapUrl, or Claude Desktop drops it. The limit is lifted when bootstrapOidc is set, and it does not apply to a value set in an MDM profile, the local configuration file or the Enterprise Admin Console.)

Since 1.2581.0

**Gateway base URL.** Full URL of the inference gateway endpoint.

***

#### `inferenceGatewayApiKey`

stringSince 1.2581.0

**Gateway API key.** API key for the configured inference gateway.

***

#### `inferenceGatewayAuthScheme`

enumDefault: bearerSince 1.3036.0

**Gateway auth scheme.** How the gateway credential is sent on the wire (Authorization: Bearer vs x-api-key header).

One of: `bearer` (default), `x-api-key`

> [!WARNING]
>
> **Deprecated**
>
> * `inferenceGatewayAuthScheme: "sso"`; use inferenceCredentialKind: "interactive". The original value will keep working, and no end date has been set.

***

#### `inferenceGatewayOidcAuthFlow`

enumSince 1.25927.0

**Gateway sign-in flow.** How the IdP sign-in runs: system browser (default) or the OS Microsoft Entra broker.

One of: `browser`, `broker`

> [!WARNING]
>
> **Deprecated**
>
> * Use inferenceIdpAuthFlow together with inferenceIdpOidc once every desktop in the fleet is on a release that reads them. The original key will keep working, and no end date has been set.

> [accordion] More detail
>
> * **`browser`:** register the redirect URI `http://127.0.0.1:<port>/callback` with your identity provider (for Entra, `http://127.0.0.1/callback`).
> * **`broker`:** uses Web Account Manager on Windows or Company Portal on macOS, and does not work on Linux. It can satisfy Conditional Access device and token-protection policies.
>
> `broker` needs Microsoft Entra ID, with the `issuer` in `inferenceGatewayOidc` set to `https://login.microsoftonline.com/{tenant-id}/v2.0`. Add the redirect URIs from [Register the Entra ID application](https://claude.com/docs/third-party/claude-desktop/entra-broker#register-the-entra-id-application).

***

#### `inferenceGatewayOidc`

object

Consent required (A value that a bootstrap server delivers applies only after the user approves it, unless machine-scoped device management set that server's address. The trustBootstrapDelivery key overrides that default. A value set in an MDM profile, the local configuration file or the Enterprise Admin Console needs no approval.)

Since 1.6889.0

**Gateway SSO IdP (OIDC).** External IdP for gateway sign-in. The user’s token from this issuer is sent to the gateway as the Bearer credential.

> [!WARNING]
>
> **Deprecated**
>
> * Use inferenceIdpOidc with inferenceCredentialKind: "external-idp" once every desktop in the fleet is on a release that reads them. The original key will keep working, and no end date has been set.

> [accordion] More detail
>
> Used with `inferenceCredentialKind` set to `interactive`. Leave it unset for a gateway that runs its own sign-in and serves `<baseUrl>/.well-known/oauth-authorization-server`.
>
> Your gateway must check the token's audience (`aud`). Otherwise it accepts any token from your tenant.
>
> Register the redirect URI given under `inferenceGatewayOidcAuthFlow`.

> [accordion] Child attributes (12)
>
> **clientId** `string` *required*
>
> OAuth client ID of the desktop app registration at your identity provider (public client, PKCE).
>
> **issuer** `string`
>
> HTTPS issuer with OIDC discovery. Set this, or set the authorization and token URLs instead.
>
> > [accordion] More detail
> >
> > Enter your identity provider's discovery URL without `/.well-known/openid-configuration`. End it with a slash if the `issuer` value in the discovery document ends with a slash.
>
> **authorizationUrl** `string`
>
> HTTPS authorization endpoint. Used with the token URL when no issuer is set.
>
> **tokenUrl** `string`
>
> HTTPS token endpoint. Used with the authorization URL when no issuer is set.
>
> **bearerTokenType** `enum` (default: id_token)
>
> Which token to send as the bearer. Use access token for a gateway, proxy, or server that validates as an OAuth resource server.
>
> One of: `id_token` (default), `access_token`
>
> > [accordion] More detail
> >
> > An ID token's audience (`aud`) is `clientId`. An access token's audience must be your gateway, proxy, or server.
> >
> > With Entra ID the scopes decide the audience, so add its API scope to `scopes`, such as `api://<server-app-id>/.default`.
>
> **scopes** `string`
>
> Space-separated. Access-token mode: add your gateway, proxy, or server’s API scope, and the app adds offline_access unless turned off below.
>
> > [accordion] More detail
> >
> > When unset, the browser sign-in requests `openid profile email offline_access`.
> >
> > In ID-token mode, `offline_access` is not added to scopes that you set. Include it yourself, or users sign in again each time the token expires.
>
> **appendOfflineAccess** `boolean` (default: true)
>
> In access-token mode, add offline_access to scopes so the identity provider returns a refresh token for silent refresh.
>
> > [accordion] More detail
> >
> > Turn off only if your authorization server rejects `offline_access` as an unknown scope. Then add the server’s own refresh-token scope to `scopes`.
>
> **resource** `string`
>
> Access-token audience of the gateway or proxy: an https URL or an AD FS relying-party identifier. Leave unset for Entra ID.
>
> > [accordion] More detail
> >
> > Use it only with `bearerTokenType` set to `access_token`, and only if your identity provider supports RFC 8707. After you change it, users must sign in again.
> >
> > For AD FS, enter one of the relying-party trust's identifiers. A value with no scheme is sent as `https://<value>`, so a plain name or GUID does not match. Add an `https://…` or `urn:…` identifier to the trust and enter that.
>
> **redirectPort** `integer`
>
> Fixed loopback port for the sign-in redirect. Leave unset to use a free port each time.
>
> > [accordion] More detail
> >
> > Leave unset for Entra ID, which accepts any loopback port. Set it for an identity provider that requires an exact port match, such as Okta. Register `http://127.0.0.1:<port>/callback` there, or `http://localhost:<port>/callback` if `redirectHost` is `localhost`.
>
> **redirectHost** `enum`
>
> Use localhost only if your IdP’s registered redirect URI specifies it.
>
> One of: `127.0.0.1`, `localhost`
>
> **additionalRedirectReferrerHosts** `string`
>
> Space-separated hostnames also accepted as the referrer of the sign-in callback, besides the authorization URL’s host.
>
> > [accordion] More detail
> >
> > If the app rejects the sign-in callback because of its referrer, the app log names the rejected host. Add that hostname here.
>
> **browserFallback** `boolean`
>
> With the broker sign-in flow, continue in the system browser if the OS broker is missing or reports a fault.
>
> > [accordion] More detail
> >
> > Register the redirect URIs of both flows, and leave `resource` unset. After a fallback, the app stores any refresh token that the identity provider returns. A Conditional Access policy that checks the device can refuse the browser sign-in.

***

#### `inferenceIdpAuthFlow`

enumSince 2.7032.0

**Identity provider sign-in flow.** How the identity-provider sign-in runs: system browser (default) or the OS Microsoft Entra broker.

One of: `browser`, `broker`

> [accordion] More detail
>
> * **`browser`:** register the redirect URI `http://127.0.0.1:<port>/callback` with your identity provider (for Entra, `http://127.0.0.1/callback`).
> * **`broker`:** uses Web Account Manager on Windows or Company Portal on macOS, and does not work on Linux. It can satisfy Conditional Access device and token-protection policies.
>
> `broker` needs Microsoft Entra ID, with the `issuer` in `inferenceIdpOidc` set to `https://login.microsoftonline.com/{tenant-id}/v2.0`. Add the redirect URIs from [Register the Entra ID application](https://claude.com/docs/third-party/claude-desktop/entra-broker#register-the-entra-id-application).

***

#### `inferenceIdpOidc`

object

Consent required (A value that a bootstrap server delivers applies only after the user approves it, unless machine-scoped device management set that server's address. The trustBootstrapDelivery key overrides that default. A value set in an MDM profile, the local configuration file or the Enterprise Admin Console needs no approval.)

Since 2.7032.0

**Identity provider (OIDC).** Your organization’s OpenID Connect identity provider. The user’s token is sent as the Bearer credential to your gateway, proxy, or server.

> [accordion] More detail
>
> Used when `inferenceCredentialKind` is `external-idp`. Register the redirect URI given under `inferenceIdpAuthFlow` with your identity provider.
>
> Your gateway, proxy, or server must check the token's audience (`aud`). Otherwise it accepts any token from your tenant.
>
> On Bedrock, set `inferenceBedrockBaseUrl` to a proxy that checks the token, because Amazon Bedrock itself does not accept it. Also list your models in `inferenceModels`.

> [accordion] Child attributes (12)
>
> **clientId** `string` *required*
>
> OAuth client ID of the desktop app registration at your identity provider (public client, PKCE).
>
> **issuer** `string`
>
> HTTPS issuer with OIDC discovery. Set this, or set the authorization and token URLs instead.
>
> > [accordion] More detail
> >
> > Enter your identity provider's discovery URL without `/.well-known/openid-configuration`. End it with a slash if the `issuer` value in the discovery document ends with a slash.
>
> **authorizationUrl** `string`
>
> HTTPS authorization endpoint. Used with the token URL when no issuer is set.
>
> **tokenUrl** `string`
>
> HTTPS token endpoint. Used with the authorization URL when no issuer is set.
>
> **bearerTokenType** `enum` (default: id_token)
>
> Which token to send as the bearer. Use access token for a gateway, proxy, or server that validates as an OAuth resource server.
>
> One of: `id_token` (default), `access_token`
>
> > [accordion] More detail
> >
> > An ID token's audience (`aud`) is `clientId`. An access token's audience must be your gateway, proxy, or server.
> >
> > With Entra ID the scopes decide the audience, so add its API scope to `scopes`, such as `api://<server-app-id>/.default`.
>
> **scopes** `string`
>
> Space-separated. Access-token mode: add your gateway, proxy, or server’s API scope, and the app adds offline_access unless turned off below.
>
> > [accordion] More detail
> >
> > When unset, the browser sign-in requests `openid profile email offline_access`.
> >
> > In ID-token mode, `offline_access` is not added to scopes that you set. Include it yourself, or users sign in again each time the token expires.
>
> **appendOfflineAccess** `boolean` (default: true)
>
> In access-token mode, add offline_access to scopes so the identity provider returns a refresh token for silent refresh.
>
> > [accordion] More detail
> >
> > Turn off only if your authorization server rejects `offline_access` as an unknown scope. Then add the server’s own refresh-token scope to `scopes`.
>
> **resource** `string`
>
> Access-token audience of the gateway or proxy: an https URL or an AD FS relying-party identifier. Leave unset for Entra ID.
>
> > [accordion] More detail
> >
> > Use it only with `bearerTokenType` set to `access_token`, and only if your identity provider supports RFC 8707. After you change it, users must sign in again.
> >
> > For AD FS, enter one of the relying-party trust's identifiers. A value with no scheme is sent as `https://<value>`, so a plain name or GUID does not match. Add an `https://…` or `urn:…` identifier to the trust and enter that.
>
> **redirectPort** `integer`
>
> Fixed loopback port for the sign-in redirect. Leave unset to use a free port each time.
>
> > [accordion] More detail
> >
> > Leave unset for Entra ID, which accepts any loopback port. Set it for an identity provider that requires an exact port match, such as Okta. Register `http://127.0.0.1:<port>/callback` there, or `http://localhost:<port>/callback` if `redirectHost` is `localhost`.
>
> **redirectHost** `enum`
>
> Use localhost only if your IdP’s registered redirect URI specifies it.
>
> One of: `127.0.0.1`, `localhost`
>
> **additionalRedirectReferrerHosts** `string`
>
> Space-separated hostnames also accepted as the referrer of the sign-in callback, besides the authorization URL’s host.
>
> > [accordion] More detail
> >
> > If the app rejects the sign-in callback because of its referrer, the app log names the rejected host. Add that hostname here.
>
> **browserFallback** `boolean`
>
> With the broker sign-in flow, continue in the system browser if the OS broker is missing or reports a fault.
>
> > [accordion] More detail
> >
> > Register the redirect URIs of both flows, and leave `resource` unset. After a fallback, the app stores any refresh token that the identity provider returns. A Conditional Access policy that checks the device can refuse the browser sign-in.

***

#### `inferenceStreamIdleTimeoutSec`

integerRange: 300–1,800Since 1.44121.1

**Stream idle timeout.** Extra seconds to wait for model output on a streaming response that is sending only keep-alive pings. Gateway provider only. Default 300.

> [accordion] More detail
>
> While pings arrive (SSE `ping` events or `:` comment lines), sessions wait at least about five minutes, then this many seconds more. With no pings, each attempt fails a minute or so after this many seconds of silence. An attempt with no response headers fails after 15 minutes at most. On the Code tab, 16 minutes of silence ends the session, so a value above 900 has no further effect on that tab.
>
> While this key is set, it takes priority over `CLAUDE_STREAM_IDLE_TIMEOUT_MS` in Claude Code's managed settings for sessions the app starts.

***

#### `inferenceGatewayAutoModeServerChecks`

booleanSince 4.16336.0

**Server-side Auto mode checks.** Sends session details so your provider checks risky actions. Deprecated for Auto mode: off will cover only shell commands outside it.

> [accordion] More detail
>
> While off, Manual shell commands in the Claude tab get no check. A built-in check reviews other risky actions until Anthropic ends it. Apps then ignore off for those. This setting is deprecated in favor of **Allow Auto mode**: turn that off to keep session details from your provider in Code.
>
> While on, Auto and Claude tab Manual requests carry an `anthropic-beta` value and `safeguards`, session details such as rules, folder paths and a user name. Once that check ends, wherever Auto mode is allowed, other modes can send them too, for browser actions.
>
> Your gateway must forward both, and return `safeguard_results` and tool-use IDs, unchanged. Without the built-in check, a dropped result can block safe actions. If messages fail, turn both settings off and have users restart.

***