# Auto mode checks on an LLM gateway
Source: https://claude.com/docs/third-party/claude-desktop/gateway-auto-mode

Prepare and test your LLM gateway so that the model provider can review Claude's actions in Auto mode, and see what users get when no verdict arrives

In [**Auto mode**](/docs/third-party/claude-desktop/configuration#automodeenabled), a safety check reviews Claude's actions and blocks the ones it judges risky. On an [LLM gateway](/docs/third-party/claude-desktop/gateway) deployment, the model provider behind your gateway does the review by default, and its decision on each action is called a verdict. Claude Code's built-in safety check, which [can take over](#who-reviews-actions-in-auto-mode), is temporary.

> [!NOTE]
>
> If a message in Claude Desktop sent you here and you don't manage the gateway, see [what each message means](/docs/third-party/claude-desktop/gateway#auto-mode-checks).

## Keep Auto mode working after the built-in safety check ends

Claude Code's built-in safety check ends on February 16, 2027, at 10 AM Pacific Time (18:00 UTC), for all organizations, in Code sessions, tasks, and scheduled tasks. After the check ends, Auto mode relies on the provider's review, and sessions that get the provider's verdicts work as before. An action that needs a review and doesn't get one [waits for a user's approval or doesn't run](#what-users-see-after-the-built-in-safety-check-ends).

In announcements about this change, "client-side checks" means the built-in safety check, and "server-side checks" means the provider's review. Do the following before the check ends:

**1. Have your gateway pass the provider's review through**

Meet the [requirements for Auto mode checks](#gateway-requirements-for-auto-mode-checks), which also list the session details that the review sends to your gateway and your provider.

**2. Test each model**

[Test Auto mode checks on one device](#test-auto-mode-checks-on-one-device) with each model that your users can select.

**3. Turn Server-side Auto mode checks back on, if you turned the setting off**

If you turned the setting off to keep session details from your provider, read [Turn off server-side Auto mode checks](#turn-off-server-side-auto-mode-checks) first.

Once the test passes, set `inferenceGatewayAutoModeServerChecks` to `true` [wherever you set it to `false`](#where-to-change-the-server-side-checks-setting). Then have users quit and reopen Claude Desktop and start new sessions.

**4. Update Claude Desktop on every device**

Update to 19.9903.1 or later. After the check ends, turns in Auto mode can fail on earlier versions, with an error such as `Auto mode needs a newer version of Claude Code`. If you install Claude Code on SSH hosts yourself, [update those hosts first](/docs/third-party/claude-desktop/ssh-hosts#install-new-versions-before-devices-update).

If your gateway or provider can't return verdicts by the time the built-in safety check ends, turn off **Allow Auto mode** ([`autoModeEnabled`](/docs/third-party/claude-desktop/configuration#automodeenabled)), which removes Auto mode from both tabs. If turns in the Claude tab still fail in **Manual** mode after that, also [turn off **Server-side Auto mode checks**](#turn-off-server-side-auto-mode-checks). Each change takes effect once each user [quits and reopens Claude Desktop](/docs/third-party/claude-desktop/configuration-format#when-a-configuration-change-on-a-device-takes-effect).

## Who reviews actions in Auto mode

One of these does the review:

* **The model provider behind your gateway (the default)**: the session asks for the review in its normal request, and the provider returns its verdicts with the response. The request describes the session to the provider, with [details such as folder paths and a user name](#gateway-requirements-for-auto-mode-checks). The session sends no separate request for an action that gets a verdict.
* **Claude Code's built-in safety check**: until it ends, it reviews actions on devices where the provider's review is off, and it can take over when no verdict arrives. It sends its own requests through your gateway, and you pay for them like the rest of your usage. See [what your gateway must accept](/docs/third-party/claude-desktop/configuration#automodeenabled) for this check, and how to [choose its model](/docs/third-party/claude-desktop/auto-mode#choose-the-auto-mode-classifier-model).

![Diagram of the provider's Auto mode review. A session in Claude Desktop sends a request through your gateway to the model provider, with the beta value and the safeguards field. The provider returns its verdicts through your gateway, in the safeguard_results field, along with the tool_use IDs. Your gateway passes these parts through. If no verdict arrives, Claude Code's built-in safety check can take over until that check ends, and it sends its own requests through your gateway.](https://mintcdn.com/claude-ai/Qee3oBM33zKlZUxY/images/third-party/diagrams/gateway-auto-mode-review.svg?fit=max\&auto=format\&n=Qee3oBM33zKlZUxY\&q=85\&s=a626bdc113b081b3ab8a7490d7679de6)

Sessions ask the provider for the review while **Server-side Auto mode checks** ([`inferenceGatewayAutoModeServerChecks`](/docs/third-party/claude-desktop/configuration#inferencegatewayautomodeserverchecks)) is on. If you don't set the key, the setting is on. After the built-in safety check ends for all organizations, Claude Desktop 19.9903.1 or later asks your provider for the review [even with the setting off](#turn-off-server-side-auto-mode-checks).

## Gateway requirements for Auto mode checks

For the provider's review, your gateway needs to pass these parts through unchanged wherever they appear in a request or a response. Sessions in the Claude tab in **Manual** mode [send the same parts](#review-of-shell-commands-in-manual-mode).

| What to pass through | Where it appears |
| - | - |
| The `dangerous-tool-use-2026-09-03` value, or in newer versions of Claude Code the `dangerous-tool-use-2026-10-15` value. Accept both, because a request carries one or the other | The `anthropic-beta` request header |
| The `safeguards` field | The top level of the request body |
| The `safeguard_results` field | The `delta` object of the `message_delta` streaming event, or the top level of a non-streaming response |
| The `id` of each `tool_use` content block | The `content_block_start` streaming events, or the `content` array of a non-streaming response |

Have your gateway accept unknown keys anywhere in the `safeguards` field and pass them through. The field's contents can change between Claude Desktop versions. The provider also needs to run the review, so [test each model](#test-auto-mode-checks-on-one-device) that your users can select.

> [!WARNING]
>
> The `safeguards` field describes the session so that the provider can judge each action. A gateway that logs request bodies logs this field too. The field includes details such as the following:
>
> * [Auto mode rules](/docs/third-party/claude-desktop/auto-mode#tune-the-auto-mode-classifier), including any that your organization or, in Code sessions, the user added
> * Permission rules and folder paths, including the user's home folder
> * A user name, such as the login name on the device or the part of the user's Git email address before the `@`
> * Git state such as the branch, the remotes, and the number of changed files

### Gateways that forward to Amazon Bedrock

The Converse API doesn't pass the review through. Have your gateway send requests in one of these ways:

* **In the [InvokeModel format](https://code.claude.com/docs/en/llm-gateway-protocol#api-formats)**: Amazon Bedrock reads beta values from the `anthropic_beta` body field, not from the `anthropic-beta` header. For each request whose `anthropic-beta` header carries the `dangerous-tool-use-2026-09-03` or the `dangerous-tool-use-2026-10-15` value, have your gateway put that value in the `anthropic_beta` field.
* **To an endpoint that implements the Anthropic Messages API**, such as [Amazon Bedrock Mantle](/docs/third-party/claude-desktop/mantle)

## Test Auto mode checks on one device

Run the test on a device where **Server-side Auto mode checks** is on, as it is by default in current versions of Claude Desktop. If it's off, [turn it on](#where-to-change-the-server-side-checks-setting) for one test device. For that, pick a device that isn't signed in to an Enterprise Admin Console organization, because the console can't limit the setting to a group. With a profile or a bootstrap server, change only that device's profile or the response for its user.

**1. Start a Code session in Auto mode**

Note the time in UTC. Start a new Code session on the device itself, not on an SSH host. Select a [model that supports Auto mode](https://code.claude.com/docs/en/permission-modes#eliminate-prompts-with-auto-mode), and set the session's permission mode to **Auto**.

If the **Auto** row is missing or shows `Disabled by your organization`, check that [`autoModeEnabled`](/docs/third-party/claude-desktop/configuration#automodeenabled) isn't `false`, and that [Claude Code managed settings](https://code.claude.com/docs/en/managed-settings) on the device don't set `disableAutoMode`.

**2. Ask for an action that Auto mode reviews**

For example, ask Claude to create a file outside the project folder or fetch a web page. If a card with **Continue** appears, select **Continue**, because the session may write its result only after you answer. Go to the next step even if the action or the turn fails.

**3. Export the diagnostic report**

Right away, go to **Help > Troubleshooting > Generate Diagnostic Report** and select **Export to file**.

**4. Read the result**

In the saved `.zip` file, open `cli-diagnostics-log.txt` and find the lines whose `event` is `cli_api_auto_mode_server_check`. Every session on the device writes to this log, so read only the lines whose `timestamp` is later than the time you noted. Then [look up each line](#auto-mode-check-results-in-the-diagnostic-report).

## Auto mode check results in the diagnostic report

Each `cli_api_auto_mode_server_check` line's `data` holds a `state`, a `switch`, and sometimes a `reason`. A `requested` line means that the session asked for the review, and the lines after it are the result. A session writes each kind of line only once, so start a new session for each test. The report covers streamed responses only.

* **A `verdict` line**: your gateway passes the review through. If a `no_verdict` line also appears, follow [its row](#lines-with-no_verdict) first. Then repeat the test with each model that your users can select.
* **No line**: the session recorded nothing about the review. Check that the session ran in **Auto** mode, then update Claude Desktop.
* **A line that no table lists, or steps that don't help**: share the report with your Anthropic representative

### Lines with `no_verdict`

| Reason | What it means | What to do |
| - | - | - |
| `server_no_result` | No result came back. Part of the review was dropped on the way, or the provider returned none. | Compare what the gateway sent upstream and returned to the client with [the requirements](#gateway-requirements-for-auto-mode-checks). If it passed everything through, follow the `server_unsupported` row. |
| `server_unsupported` | The provider doesn't run the review for this model or key. | Use a provider and model that run the review. If the built-in safety check hasn't ended, you can instead [turn off **Server-side Auto mode checks**](#turn-off-server-side-auto-mode-checks) for now. |
| `other_tool_use_ids` | Verdicts came back under IDs that none of the response's actions has. | Return the provider's `tool_use` IDs unchanged. |
| `server_unrecognized_result` | The session can't read the `safeguard_results` field. Actions that need a review don't run. | If the built-in safety check hasn't ended, [turn off **Server-side Auto mode checks**](#turn-off-server-side-auto-mode-checks) for now. Then compare what your gateway returned to the client with [the requirements](#gateway-requirements-for-auto-mode-checks). |
| `server_unavailable_disabled` | The provider has turned the review off. | Follow the `server_unsupported` row. |
| Any other reason that begins `server_unavailable_` | The provider couldn't run the review this time. | Run the test again later. If the line keeps appearing, share the report with your Anthropic representative. |

### Lines with `not_requested`

| Reason | What it means | What to do |
| - | - | - |
| `beta_rejected` | Your gateway, or the provider behind it, returned a `400`, `403`, `422`, `500`, or `502` to an earlier request that asked for the review, so the session stopped asking. | Check your gateway's logs for which of the two refused the request. If your gateway did, have it accept [both `dangerous-tool-use` values and the `safeguards` field](#gateway-requirements-for-auto-mode-checks). If the provider did, follow the [`server_unsupported` row](#lines-with-no_verdict). |
| `betas_disabled`, `switch` is `off` | **Server-side Auto mode checks** is off on this device. You turned it off, Claude Desktop can't read the key's value, or the key isn't set on an earlier version of Claude Desktop, where the setting is off by default. | [Turn the setting on for the device](#test-auto-mode-checks-on-one-device). On an earlier version, you can update Claude Desktop instead. |
| `betas_disabled`, `switch` is `on` | The device's own Claude Code managed settings or a compliance policy turn experimental betas off, which takes priority. | If a `requested` line follows, ignore this line. If none follows, check whether the device's [Claude Code managed settings](https://code.claude.com/docs/en/managed-settings) set `CLAUDE_CODE_DISABLE_EXPERIMENTAL_BETAS`. |
| `third_party_switch_off` or `user_switch_off` | The `CLAUDE_CODE_AUTO_MODE_SERVER` variable turns off the provider's review. | Remove the variable from the test device. |

### Only a `requested` line

| What you saw | What it means | What to do |
| - | - | - |
| Claude's actions show as `Blocked` | The session couldn't read the verdicts, or the response ended before they arrived. | If the log also holds `cli_stream_failed` lines, see [Streaming and timeouts](/docs/third-party/claude-desktop/gateway-requirements#streaming-and-timeouts). Otherwise, follow the [`server_unrecognized_result` row](#lines-with-no_verdict). |
| The turn failed with an error | The request that asked for the review got an error. | See [Every Auto mode turn fails](/docs/third-party/claude-desktop/gateway-troubleshooting#every-auto-mode-turn-fails). |
| The turn finished | No action in the turn got a verdict. | Check your gateway's logs for errors on the requests that asked for the review. If you find a `500` or `502`, follow the [`beta_rejected` row](#lines-with-not_requested). If there are no errors, start a new session, and ask for an action that Auto mode reviews. |

## Turn off server-side Auto mode checks

Set [`inferenceGatewayAutoModeServerChecks`](/docs/third-party/claude-desktop/configuration#inferencegatewayautomodeserverchecks) to `false` to have Claude Code's built-in safety check review Auto mode's actions. Keep the setting off only until your gateway meets [the requirements](#gateway-requirements-for-auto-mode-checks), because the built-in safety check [ends for all organizations](#keep-auto-mode-working-after-the-built-in-safety-check-ends). Setting the key to `false` also stops the [review of shell commands in **Manual** mode](#review-of-shell-commands-in-manual-mode).

> [!WARNING]
>
> After the built-in safety check ends for all organizations, Claude Desktop 19.9903.1 or later asks your provider for the review even on devices where **Server-side Auto mode checks** is off, except for the [review of shell commands in **Manual** mode](#review-of-shell-commands-in-manual-mode). The setting is deprecated in favor of **Allow Auto mode** ([`autoModeEnabled`](/docs/third-party/claude-desktop/configuration#automodeenabled)).
>
> * **While Auto mode is allowed**: sessions in Auto mode and Code sessions in **Plan** mode ask your provider for the review. Sessions in other permission modes, such as **Manual**, also ask for the review when Claude can act in a [browser](/docs/third-party/claude-desktop/browser) or the preview pane. Each of these requests sends session details, such as folder paths and a user name, to your gateway and your provider in the [`safeguards` field](#gateway-requirements-for-auto-mode-checks).
> * **With `autoModeEnabled` set to `false`**: Claude Desktop removes Auto mode from both tabs. Once each user [quits and reopens Claude Desktop](/docs/third-party/claude-desktop/configuration-format#when-a-configuration-change-on-a-device-takes-effect), Code sessions don't send these requests. Sessions in the Claude tab don't send them either if [**Server-side Auto mode checks** is also off](#review-of-shell-commands-in-manual-mode).

Claude Desktop's setting takes priority over Claude Code's [`CLAUDE_CODE_AUTO_MODE_SERVER`](https://code.claude.com/docs/en/permission-modes#server-side-classifier-review) variable, so set the key even where that variable is already `0`.

> [!NOTE]
>
> From January 6, 2027, Claude Desktop 19.9903.1 or later shows users a warning where `inferenceGatewayAutoModeServerChecks` is `false` and Auto mode is allowed. To clear the warning, remove the key once [the test passes](#test-auto-mode-checks-on-one-device), or turn off **Allow Auto mode**. To hide it until 24 hours before the check ends, set [`disableConfigDeprecationWarnings`](/docs/third-party/claude-desktop/configuration#disableconfigdeprecationwarnings) to `true`.

### Where to change the server-side checks setting

Set `inferenceGatewayAutoModeServerChecks` to `false` or `true` in whichever of these holds the device's gateway settings:

* **A managed profile that doesn't set `bootstrapUrl`**: set the key in the profile that already holds your gateway settings. Don't add it to a profile without them, because [the managed configuration would take effect](/docs/third-party/claude-desktop/configuration-format#which-configuration-source-applies-on-a-device), and Claude Desktop would ignore gateway settings made in the in-app configuration window.
* **A [bootstrap server](/docs/third-party/claude-desktop/bootstrap) that you host, other than a [Claude apps gateway](https://code.claude.com/docs/en/claude-apps-gateway)**: return the key in the response.
* **The [in-app configuration window](/docs/third-party/claude-desktop/in-app-configuration#open-the-configuration-window)**: use the **Server-side Auto mode checks** toggle under **Connection**. To turn the setting off where the toggle already shows off, turn it on and then off. Then use the [**Export** menu](/docs/third-party/claude-desktop/in-app-configuration#apply-locally-or-export-for-a-fleet) for a profile to deploy, or click **Apply Changes** and **Save & Restart** on a device that takes its settings from the window.
* **The [Enterprise Admin Console](/docs/third-party/claude-desktop/admin-console#configure-claude-desktop)**: open **Organization settings**, go to the **Connection** page under **Desktop 3P**, and use the **Server-side Auto mode checks** switch. If the switch is off and its row shows **Reset to default**, the console already stores the setting as off. To turn the setting off where the switch shows off without that label, turn it on and then off. Then click **Save changes**.
* **A Claude apps gateway**: you [can't turn the setting off](#devices-that-a-claude-apps-gateway-configures).

The change takes effect once each user [quits and reopens Claude Desktop](/docs/third-party/claude-desktop/configuration-format#when-a-configuration-change-on-a-device-takes-effect). To confirm that the setting is off on a device, go to **Help > Troubleshooting > Generate Diagnostic Report** and select **Export to file**. In the saved `.zip` file, `managed-config.txt` lists `inferenceGatewayAutoModeServerChecks = false`.

### Devices that a Claude apps gateway configures

With a [Claude apps gateway](https://code.claude.com/docs/en/claude-apps-gateway), the gateway server included with Claude Code, you can't turn the **Server-side Auto mode checks** setting off. The devices that it configures follow the default, so their sessions ask for the provider's review.

* **Leave `inferenceGatewayAutoModeServerChecks` out**: the Claude apps gateway [doesn't start](https://code.claude.com/docs/en/claude-apps-gateway-config#claude-desktop-overlay) if a `desktop` block holds the key, and a copy of the key in a device's managed profile has no effect.
* **To avoid the review**: set [`autoModeEnabled`](/docs/third-party/claude-desktop/configuration#automodeenabled) to `false` in the `desktop` block of each policy that serves the devices, which turns Auto mode off in Claude Desktop for everyone that the policy serves. In Claude Desktop 19.28495.1 or later, sessions in the Claude tab in **Manual** mode [still ask for the review](#review-of-shell-commands-in-manual-mode).

## What users see when no Auto mode verdict arrives

In sessions that ask the provider for the review, users see one of the following when your gateway or provider doesn't meet the requirements. After the built-in safety check [ends for all organizations](#what-users-see-after-the-built-in-safety-check-ends), it doesn't review actions in any of these cases. An action that needs a review and doesn't get a verdict then waits for a user's approval or doesn't run.

### A card or notice about the built-in safety check

The built-in safety check takes over. A Code session on the device shows a card titled **Auto mode switched to its built-in safety check for this session**, and the turn waits until the user selects **Continue**. A task, a scheduled task in Code, and a Code session on an SSH host show the same words as a notice, and the turn continues. This happens in these cases:

* No result comes back
* The provider answers that it doesn't run the review or has turned the review off
* The request gets one of these errors and then succeeds when the session sends it again without asking for the review: `400`, `403`, `422`, or a `500` or `502` whose response has no `request-id` header

If Anthropic [ended the check early](#early-end-of-the-built-in-safety-check) for your organization, the check doesn't take over in Code sessions when no result comes back or when your gateway or provider refuses the request for the review.

### No message, and work continues

Users see nothing when the `tool_use` IDs are rewritten, or the provider answers that it couldn't run the review this time. The built-in safety check reviews actions until it ends. In Claude Desktop 18.57950.2 and later, where the provider refused to judge a call or found the conversation too long, Claude Code instead refuses an edit or a file command such as `touch` in the working directories, and asks nobody.

### Actions show as blocked

When the `safeguard_results` field arrives in a form the session can't read, actions that need a review don't run and show as `Blocked`. The turn can stop with a card titled `Auto mode’s safety check was unavailable`, and a task also shows a notice that begins `Auto mode is unavailable`. As a temporary measure until the built-in safety check ends, [turn off **Server-side Auto mode checks**](#turn-off-server-side-auto-mode-checks).

### Turns in Auto mode fail

Every Auto mode turn fails when each request that asks for the review gets an error other than [those that let the built-in safety check take over](#a-card-or-notice-about-the-built-in-safety-check), such as `401`, `404`, or `413`. The same happens after a `500` or `502` whose response has a `request-id` header, because the session treats it as the provider's own error. The session doesn't send the request again without asking for the review. See [Every Auto mode turn fails](/docs/third-party/claude-desktop/gateway-troubleshooting#every-auto-mode-turn-fails).

### Find out which case a user saw

Have the user select **Continue** on any card that offers it, then go to **Help > Troubleshooting > Generate Diagnostic Report** and select **Export to file** right away. Read the report as in [Test Auto mode checks on one device](#test-auto-mode-checks-on-one-device). A Code session on an SSH host doesn't write its Auto mode lines to this report.

After a user selects **Continue**, the card stays hidden for 24 hours in that user's sessions on the same computer, so rely on the diagnostic report when you test again.

## What users see after the built-in safety check ends

No setting brings Claude Code's built-in safety check back after it ends. After the check ends for all organizations, Claude Desktop 19.9903.1 or later does the following when a session would have [switched to the built-in safety check with a card or notice](#what-users-see-when-no-auto-mode-verdict-arrives):

* **In a Code session, including one on an SSH host**: Code shows a notice that begins `Auto mode can't check actions in this session`. From then on, Code asks the user to approve actions that need a review, and each action waits for the answer. Where [Auto mode block rules](/docs/third-party/claude-desktop/auto-mode#tune-the-auto-mode-classifier) are set, Code refuses these actions instead, because only a safety check can apply the rules.
* **In a task, and in a [scheduled task](/docs/third-party/claude-desktop/scheduled-tasks) in either tab**: Claude Desktop refuses actions that need a review, and it doesn't ask anyone for approval. In a task, the refused actions include every shell command in Auto mode. If Claude keeps trying actions that need a review, the task's turn or the scheduled task's run stops.

Users can also see these approval requests and refusals on devices where [**Server-side Auto mode checks** is off](#turn-off-server-side-auto-mode-checks).

### Early end of the built-in safety check

If your gateway forwards requests to the Claude API, Anthropic can end the built-in safety check early for your organization's Code sessions. Code then asks the user to approve actions that need a review, or refuses those actions, in cases such as these:

* **Server-side Auto mode checks** is off.
* The session would have [switched to the built-in safety check](#what-users-see-when-no-auto-mode-verdict-arrives) because no result came back or the request for the review was refused.

Ending the check early doesn't affect tasks or scheduled tasks in the Claude tab, or sessions in which the provider answers that it doesn't run the review or has turned the review off.

## Review of shell commands in Manual mode

In Claude Desktop 19.28495.1 or later, a session in the Claude tab in **Manual** mode also asks the provider for the review, even where [`autoModeEnabled`](/docs/third-party/claude-desktop/configuration#automodeenabled) is `false`. That includes a scheduled task's runs, and a chat where [advanced file analysis](/docs/third-party/claude-desktop/chat#advanced-file-analysis) is on. Code sessions in **Manual** mode don't ask for a review of shell commands.

* **What the review covers**: shell commands, and the sub-agents that Claude starts. A command that the review flags doesn't run, and nobody is asked. A command that gets no verdict usually runs.
* **What your gateway receives**: every request of such a session carries [the same parts](#gateway-requirements-for-auto-mode-checks) as an Auto mode request, with the same details of the session.
* **If your gateway or provider refuses the request**: the session usually sends it again without asking for the review, and commands run with no review. After some errors, such as `401`, the turn fails instead.
* **To stop these requests**: [turn off **Server-side Auto mode checks**](#turn-off-server-side-auto-mode-checks). Shell commands in **Manual** mode then run with no review and, by default, no approval prompt, as in earlier versions.