# Context window and compaction on an LLM gateway
Source: https://claude.com/docs/third-party/claude-desktop/gateway-context-window

Let Claude Desktop sessions use a model's full context window through an LLM gateway, and control when long conversations compact

Sessions in the Claude and Code tabs keep a long conversation within the model's context window by compacting it. To compact, the session sends one request that asks the model to summarize the conversation so far, then continues from the summary.

For compaction to work through your [LLM gateway](/docs/third-party/claude-desktop/gateway), the gateway needs to [stream responses](/docs/third-party/claude-desktop/gateway-requirements#streaming-and-timeouts), [return the provider's `usage` object](/docs/third-party/claude-desktop/gateway-requirements#usage-fields), and [forward errors unchanged](/docs/third-party/claude-desktop/gateway-requirements#error-forwarding).

## The context window that a session assumes

Through a gateway, a session can't read the model's real context window from the provider, so it assumes one from the model ID and the entry that the user picked in the model picker.

| Entry in the model picker | Model ID | Window that the session assumes |
| - | - | - |
| Standard entry | A model that the session recognizes as having a [native 1M context window](https://code.claude.com/docs/en/model-config#context-window-behind-a-gateway) | 1M tokens |
| Standard entry | Any other model ID without `behavesAs`, including an ID the session doesn't recognize | 200K tokens |
| **1M context window** entry, or the single entry from [`prefer1m`](/docs/third-party/claude-desktop/models#set-a-larger-context-window-for-a-model) or [`modelPrefer1mContext`](/docs/third-party/claude-desktop/configuration#modelprefer1mcontext) | Any model ID | 1M tokens |

For an `inferenceModels` entry that sets `behavesAs`, see [Map an unrecognized model ID to a Claude model](/docs/third-party/claude-desktop/models#map-an-unrecognized-model-id-to-a-claude-model). On Claude Desktop versions earlier than 2.19675.0, a session assumes 200K tokens on the standard entry for every model.

If the gateway or the provider accepts less than the window a session assumes, requests past that limit fail. The session then compacts and retries only when the provider's too-long error reaches it unchanged. To make sessions compact earlier, for example when your provider serves a natively 1M model with only a 200K window, see [Set the auto-compact window](https://code.claude.com/docs/en/model-config#set-the-auto-compact-window).

## Use the 1M context window

Follow these steps for each model that your provider serves with a 1M-token context window but a session assumes 200K tokens for.

1. Declare the larger window:
   * **If you list the models in `inferenceModels`**: [set a larger context window](/docs/third-party/claude-desktop/models#set-a-larger-context-window-for-a-model) for the model
   * **If the app discovers the models from your gateway**: [mark the model](/docs/third-party/claude-desktop/gateway#optional-fields-in-the-model-list) as supporting 1M tokens in your gateway's model list, and set `modelPrefer1mContext`
2. Where you use `supports1m` or mark the model, have your gateway accept the `context-1m-2025-08-07` value in the `anthropic-beta` request header.
3. From a new session that uses the 1M window, confirm in the gateway's logs that requests above 200K input tokens succeed. Where you use `supports1m` or mark the model, also confirm that requests carry the header value.

If the gateway rejects the header value, check the error that the gateway returns:

* **A `400` whose message contains `context-1m-2025-08-07`**: the session sends the request again without the value and assumes a 200K-token window.
* **A `400` with only your gateway's own text, such as `upstream rejected the request`**: the session doesn't remove the value, and the user's first message fails.

A [Claude apps gateway](https://code.claude.com/docs/en/claude-apps-gateway) doesn't accept `inferenceModels` in its policy's `desktop` block, so you can't set `behavesAs` or `prefer1m` on a model there. See [Extended context in Claude Desktop](https://code.claude.com/docs/en/claude-apps-gateway-config#extended-context-in-claude-desktop) instead.

## Compaction in Code sessions on 1M models

By default, a Code session compacts at an auto-compact window that Anthropic tunes per model. On a model ID that contains the name of a current model with a native 1M context window, such as `bedrock/us.anthropic.claude-opus-5`, a Code session compacts near 400K tokens. For the sessions that compact at a larger size, such as scheduled tasks, see [Sessions that run past 400K by default](https://code.claude.com/docs/en/model-config#sessions-that-run-past-400k-on-auto).

To let Code sessions use the full 1M tokens, add a `modelSettings` entry for each model version to [Claude Code managed settings](https://code.claude.com/docs/en/settings#settings-files) on each device. For the entry's format, see [Compaction near 400K on a 1M model](https://code.claude.com/docs/en/model-config#compaction-near-400k-on-a-1m-model).

New managed settings can replace Claude Desktop's policy, including the sandbox, so follow [Add a key to Claude Code managed settings](/docs/third-party/claude-desktop/code-managed-settings).

On Claude Desktop versions earlier than 18.19841.1, a Code session on these models compacts near the [context window that the session assumes](#the-context-window-that-a-session-assumes).

## Context window for unrecognized model IDs

On a model ID that it doesn't recognize, such as a routing alias whose `inferenceModels` entry doesn't set `behavesAs`, a session compacts near 200K tokens, even when your provider accepts more. If the summary request fails, the turn stops with `Prompt is too long`. The session doesn't send the request for Claude's reply to your gateway, even when your provider would accept it. See [`Your context window is full`](/docs/third-party/claude-desktop/gateway-troubleshooting#your-context-window-is-full).

If the model behind the ID accepts 1M-token requests, follow [Use the 1M context window](#use-the-1m-context-window).

### Declare a window other than 1M tokens

On each device, set [`CLAUDE_CODE_MAX_CONTEXT_TOKENS`](https://code.claude.com/docs/en/model-config#which-ids-claude_code_max_context_tokens-applies-to) to the window in tokens, such as `500000`, in the `env` block of [Claude Code managed settings](https://code.claude.com/docs/en/settings#settings-files). The variable changes the window only where a session would assume 200K tokens for an ID that the session doesn't recognize. The variable does that for every ID of that kind on the device, so use the smallest window among the models behind those IDs.

New managed settings can replace Claude Desktop's policy, including the sandbox, so follow [Add a key to Claude Code managed settings](/docs/third-party/claude-desktop/code-managed-settings).