# LLM gateway requirements
Source: https://claude.com/docs/third-party/claude-desktop/gateway-requirements

Check what an LLM gateway must forward for Claude Desktop on 3P: caching, streaming, usage, errors, preserved thinking, and MCP tool search

Sessions in the Claude and Code tabs run on Claude Code, which sends their requests to your [LLM gateway](/docs/third-party/claude-desktop/gateway). Check your gateway against each requirement before you roll Claude Desktop out:

* **[Implement the Messages API](/docs/third-party/claude-desktop/gateway#connect-claude-desktop-to-your-gateway)**: affects every session
* **[Forward `cache_control`](#prompt-caching)**: affects the cost and latency of each turn
* **[Stream responses without buffering](#streaming-and-timeouts)**: affects compaction of long conversations, and Auto mode verdicts
* **[Return the provider's `usage` object](#usage-fields)**: affects when a session compacts
* **[Forward the provider's errors unchanged](#error-forwarding)**: affects recovery from too-long errors and rejected thinking blocks
* **[Accept the 1M context header value](/docs/third-party/claude-desktop/gateway-context-window#use-the-1m-context-window)**: affects models that you mark as supporting 1M tokens
* **[Forward request content unchanged](#gateway-requirements-for-preserved-thinking)**: affects models with preserved thinking
* **[Accept the tool search headers and fields](#mcp-tool-search)**: affects MCP tool search, and every message if the gateway refuses them with a status other than 400 or 422
* **[Accept the per-turn control header value](#per-turn-control-header-value)**: affects messages on newer models, such as Claude Sonnet 5.5
* **[Pass the Auto mode review through](/docs/third-party/claude-desktop/gateway-auto-mode#gateway-requirements-for-auto-mode-checks)**: affects Auto mode, and the [review of shell commands in **Manual** mode](/docs/third-party/claude-desktop/gateway-auto-mode#review-of-shell-commands-in-manual-mode)

For the endpoints, headers, and body fields that Claude Code uses, see the [Claude Code gateway compatibility guide](https://code.claude.com/docs/en/llm-gateway-protocol). If your gateway forwards to a provider with a different request format, such as Amazon Bedrock, start with [Format mismatch with the upstream](https://code.claude.com/docs/en/llm-gateway-protocol#format-mismatch-with-the-upstream).

## Prompt caching

Have your gateway preserve [prompt caching](https://platform.claude.com/docs/en/build-with-claude/prompt-caching). Sessions send `cache_control` breakpoints with each turn. Forward these fields, or translate them for your upstream provider.

* **What fails without it**: a gateway that strips `cache_control`, or that changes the system prompt or tool list from one request to the next, makes the provider reprocess the whole conversation on every turn at full input-token cost and higher latency.
* **How to check**: read the [usage fields](https://platform.claude.com/docs/en/build-with-claude/prompt-caching#tracking-cache-performance) your gateway returns or logs for Claude Desktop traffic. After the first request of a session, `cache_read_input_tokens` should be well above zero on most requests. If it is zero on every request, review the gateway's request transformation and caching settings.

In the Claude tab, the main conversation's breakpoints ask for a one-hour lifetime (`"ttl": "1h"`). In Claude Desktop 19.28495.1 or later, a run that a scheduled task's schedule starts can ask for five minutes for the conversation, and still for an hour for the tools and the system prompt.

## Streaming and timeouts

[Stream responses](https://code.claude.com/docs/en/llm-gateway-protocol#streaming) through without buffering, including the provider's SSE `ping` events. Set the response timeout on every proxy and load balancer on the route longer than your slowest complete response.

The summary request that [compacts a conversation](/docs/third-party/claude-desktop/gateway-context-window) carries the whole conversation. While the provider works on it, pings can be the only bytes on the connection.

* **If a proxy buffers the pings**: the session sees no bytes, and each attempt fails after about five minutes, or later if you raised `inferenceStreamIdleTimeoutSec`.
* **If a proxy's response timeout is shorter than the response takes**: the proxy ends the request with its own error, such as `504`.
* **How to check**: in a terminal, run a streaming `POST /v1/messages` request with `curl -N` against the hostname clients use. Confirm that events print as they are generated, not in one burst at the end.

Raise [`inferenceStreamIdleTimeoutSec`](/docs/third-party/claude-desktop/configuration#inferencestreamidletimeoutsec) if your provider needs longer before its first output on a large request. The key's entry gives how long a session waits.

## Usage fields

Return the provider's `usage` object unchanged on every response, including `cache_creation_input_tokens` and `cache_read_input_tokens`.

* **What fails without it**: the session counts the conversation's tokens from the `usage` of the latest response. With the cache fields missing it undercounts, and requests reach the provider's limit before the session compacts.
* **How to check**: compare the `usage` object in the gateway's upstream response log with the one the client receives for the same request. They should be identical.

Also return the provider's `cache_creation` object in `usage`, with its `ephemeral_5m_input_tokens` and `ephemeral_1h_input_tokens` fields. Without that object, the [API request event](/docs/cowork/monitoring#api-request-event) in your OpenTelemetry export reports `0` for both `cache_creation_5m_tokens` and `cache_creation_1h_tokens`.

## Error forwarding

[Forward the provider's status code and error body unchanged](https://code.claude.com/docs/en/llm-gateway-protocol#automatic-retry-and-error-forwarding) when the provider rejects a request.

* **What fails without it**: where the provider's too-long error is the compaction trigger, the session compacts and retries only if that error reaches it unchanged.
* **How to check**: send an oversized request through the gateway and confirm that the client receives the provider's status code and error body.

## Gateway requirements for preserved thinking

On models with [preserved thinking](https://platform.claude.com/docs/en/build-with-claude/preserved-thinking), the provider ties each thinking block that Claude produces to the `system`, `tools`, and `messages` content that came before it. A session sends the thinking blocks from earlier turns back in later requests, and the provider [can reject the request](#when-a-provider-rejects-thinking-blocks) if that content has changed.

On these models, your gateway needs to do the following:

* **Forward the request content unchanged**: send `system`, `tools`, and `messages` to the provider as the session sent them, including the [attribution block](https://code.claude.com/docs/en/llm-gateway-protocol#system-prompt-attribution-block) that Claude Code puts first in the `system` array. To check, compare these fields in the request that the gateway received and in the one that it sent to the provider. Apart from `cache_control` markers, their content should be identical.
* **Forward the rejection unchanged**: when the provider's status code and error body reach the session unchanged, the session removes the earlier thinking blocks and retries. The user sees only the reply. To check, see [Error forwarding](#error-forwarding).

### When a provider rejects thinking blocks

The provider can answer with a `400` in cases such as these:

* **The earlier content has changed**: this can happen, for example, in your gateway or after a Claude Desktop update. The message says that the block is `bound to a different conversation`.
* **You routed an alias to a different model**: a conversation from before the change sends the earlier model's thinking blocks to the new model. The message says that a thinking block's signature is invalid. Before Claude Desktop 19.28495.1, a conversation that a user reopens after the change leaves those blocks out if your gateway's responses name the model behind the alias.

### When your gateway changes the rejection

If your gateway changes the rejection's status code or replaces its message, Claude Desktop 18.19841.1 or later handles the rejection as follows:

* **A `422` that keeps the provider's message**: the session removes the earlier thinking blocks and retries. The user sees only the reply.
* **A `400` or `422` with only your gateway's own text**: the session can [send the request two more times](#repeated-requests-after-your-gateway-refuses-a-request). If one of these requests succeeds, the user sees only the reply.
* **Another status code, such as `403` or `500`, or an error inside a response stream that started with `200`**: the user sees the error, and each later message in the conversation fails the same way.

Keep forwarding the rejection unchanged, because the session doesn't send the two extra requests in every case. In earlier versions of Claude Desktop, if your gateway changes the rejection's status code or replaces its message, each later message in the conversation fails.

### Repeated requests after your gateway refuses a request

In Claude Desktop 18.19841.1 or later, on any model, a `400` or `422` with only your gateway's own text can lead to [two more requests](https://code.claude.com/docs/en/llm-gateway-protocol#retry-unchanged-then-without-earlier-thinking), first unchanged and then without the earlier thinking blocks. This can happen when the refused request carries thinking blocks, even when the response carries `x-should-retry: false`. Examples are a refusal by your gateway's content filter without the [code for a content policy](#refuse-a-message-under-your-content-policy) and another provider error that your gateway rewrote, such as the too-long error.

* **What your gateway receives**: both requests go through your gateway, and the second one has no `thinking` or `redacted_thinking` blocks in its `messages`. A refusal at a later message can lead to two more requests.
* **What the user sees**: if your gateway refuses every request for one message this way, the user sees the error, which can end with `If other sessions work and this one keeps failing, start a new session.`

### Refuse a message under your content policy

To refuse a message for what it contains, for example under a data loss prevention rule, have your gateway answer `400` with `dlp_request_denied` in `error.details.error_code` and your own text in `error.message`:

```json theme={null}
{
  "type": "error",
  "error": {
    "type": "invalid_request_error",
    "message": "Account numbers can't be sent to Claude. Questions? Write to data-protection@example.com.",
    "details": { "error_code": "dlp_request_denied" }
  }
}
```

* **What the user sees**: the Claude and Code tabs show a **Blocked by your organization’s policy** card with your message as plain text. Keep the message under 1,000 characters, because the card cuts off a longer one.
* **What your gateway receives**: with this code, the session doesn't send the refused request again. The refused message stays in the conversation, so each later request carries it too, until the user edits the message in the Claude tab, selects **Rewind** in Code, or starts a new task or session. Have your gateway check the whole conversation in each request, not only the newest message.

When a user reaches a budget, use the [response for a spend limit](/docs/third-party/claude-desktop/gateway-spend-limits#block-requests-at-a-spend-limit) instead.

## MCP tool search

[MCP tool search](https://code.claude.com/docs/en/mcp#scale-with-mcp-tool-search) loads MCP tool schemas on demand instead of inlining every schema into the context window. With tool search on, sessions send experimental request headers and fields to your gateway or provider. On some deployments, tool search is [off by default](#deployments-with-tool-search-off-by-default).

### Tool search on most gateway deployments

In Claude Desktop 18.57950.1 or later, tool search is on unless you set [`toolSearchEnabled`](/docs/third-party/claude-desktop/configuration#toolsearchenabled) to `false`. Earlier versions leave tool search off unless you set the key to `true`.

With tool search on, sessions add the tool-search request shape: the `tool-search-tool-2025-10-19` value in the `anthropic-beta` header, deferred tool loading, and `tool_reference` content blocks. LiteLLM in passthrough mode and Cloudflare AI Gateway both forward `anthropic-beta` headers and `tool_reference` content blocks.

If your gateway refuses that shape with HTTP 400 or 422, the session sends the request again without tool search.

> [!WARNING]
>
> If your gateway refuses that shape with any other status, such as HTTP 403, each message fails until you set `toolSearchEnabled` to `false` and users [quit and reopen Claude Desktop](/docs/third-party/claude-desktop/configuration-format#when-a-configuration-change-on-a-device-takes-effect).

Claude Desktop turns off Claude Code's other experimental beta features on these deployments, apart from the provider's [Auto mode review](/docs/third-party/claude-desktop/gateway-auto-mode) and the [per-turn control and thinking values](#per-turn-control-header-value).

### Per-turn control header value

In Claude Desktop 19.28495.1 or later, sessions on newer models such as Claude Sonnet 5.5 also send the `per-turn-control-2026-07-01` value in the `anthropic-beta` header, unless `toolSearchEnabled` is `false`. This holds on [most gateway deployments](#tool-search-on-most-gateway-deployments) and on the deployments where [tool search is off by default](#deployments-with-tool-search-off-by-default). In Claude Desktop 20.24353.0 or later, these sessions can also send `thinking-token-count-2026-05-13` and `thinking-display-updates-2026-08-18`.

If your gateway or provider refuses one of these values with HTTP 400 or 422, the session sends the request again without that value. In Claude Desktop 19.39161.0 or later, the session also does so after an HTTP 403 whose error message names the value.

> [!WARNING]
>
> After any other refusal of one of these values, each message on those models fails until you set `toolSearchEnabled` to `false` and users quit and reopen Claude Desktop.

### Deployments with tool search off by default

On these deployments, Claude Desktop turns off tool search together with Claude Code's other experimental beta features, apart from the provider's [Auto mode review](/docs/third-party/claude-desktop/gateway-auto-mode) and the [per-turn control and thinking values](#per-turn-control-header-value):

* Microsoft Foundry
* A [Claude apps gateway](https://code.claude.com/docs/en/claude-apps-gateway) whose policy has `code` settings
* Any provider other than **Gateway** that is configured with a custom base URL, unless the URL is [at Amazon's or Google's own host](#tool-search-with-an-amazon-or-google-base-url)

To turn tool search on for these deployments, set [`toolSearchEnabled`](/docs/third-party/claude-desktop/configuration#toolsearchenabled) to `true`. Setting the `ENABLE_TOOL_SEARCH` environment variable to `true` doesn't turn it on.

> [!WARNING]
>
> On these deployments, setting the key to `true` lifts the experimental-beta suppression for the sessions, so requests also carry Claude Code's other experimental beta headers and fields for that provider. Set it to `true` only if your proxy or provider forwards and accepts what it will receive. When it doesn't, requests can fail with HTTP 400.

### Tool search with an Amazon or Google base URL

Tool search and Claude Code's experimental beta features are on by default when the base URL is at the provider's own host:

* **Amazon Bedrock and Amazon Bedrock Mantle**: Amazon's host, including a VPC endpoint
* **Google Cloud's Agent Platform**: Google's host, including a Private Service Connect name

To turn off tool search and the beta features, apart from the provider's [Auto mode review](/docs/third-party/claude-desktop/gateway-auto-mode), set [`toolSearchEnabled`](/docs/third-party/claude-desktop/configuration#toolsearchenabled) to `false`. Before Claude Desktop 19.56994.0, both are [off by default](#deployments-with-tool-search-off-by-default) with these URLs.

### Tool search on providers with no custom base URL

On Claude API, Google Cloud's Agent Platform, Amazon Bedrock, and Amazon Bedrock Mantle deployments with no custom base URL, tool search is on by default from Claude Desktop 1.49585.0 and `toolSearchEnabled` isn't needed. These versions leave Claude Code's experimental beta features on for those providers. On Google Cloud's Agent Platform, tool search applies to Claude 4.5 and later models. Tool search is also on by default on Claude Platform on AWS and Claude Models on Google Cloud (Anthropic managed).

To turn tool search off on these deployments, set `ENABLE_TOOL_SEARCH` to `false` in the `env` block of [Claude Code managed settings](https://code.claude.com/docs/en/settings#settings-files) on the device.

New managed settings can replace Claude Desktop's policy, including the sandbox, so follow [Add a key to Claude Code managed settings](/docs/third-party/claude-desktop/code-managed-settings).

On earlier app versions, these providers also have tool search off by default, and `toolSearchEnabled` turns it on.