# Spend limits on an LLM gateway
Source: https://claude.com/docs/third-party/claude-desktop/gateway-spend-limits

Show Claude Desktop users your own message when your LLM gateway blocks them at a budget or spend limit, and warn them before they reach it

If your [LLM gateway](/docs/third-party/claude-desktop/gateway) enforces a budget or spend limit, you can have Claude Desktop show your own message when a user reaches it. Before that, you can [show users their limits](#show-users-their-limits) or [warn them in your own words](#warn-users-before-the-spend-limit).

## Block requests at a spend limit

When your gateway blocks a user at the limit, return HTTP `402` with your message in a [Messages API error body](https://platform.claude.com/docs/en/api/errors#error-shapes):

```json theme={null}
{
  "type": "error",
  "error": {
    "type": "billing_error",
    "message": "You reached your monthly spend limit of $500. Ask your manager for an increase."
  }
}
```

Claude Desktop doesn't retry a `402`. Once your gateway accepts requests again, the user's next message in the same session goes through.

The Claude and Code tabs show a **Billing issue** card, with your message below the app's own explanation.

![Card titled Billing issue. The app's explanation reads: You won't be able to start tasks until your IT team adds credits or updates billing. Below it, in monospace, is the gateway's message: You reached your monthly spend limit of \$500. Ask your manager for an increase.](https://mintcdn.com/claude-ai/_XP3pgAHpW92TgGc/images/third-party/gateway-billing-issue-card.png?fit=max\&auto=format\&n=_XP3pgAHpW92TgGc\&q=85\&s=b54737876348e2fa4f53a0adc5d01a1d)

The Billing issue card in a task, with an example gateway message in monospace.

> [!NOTE]
>
> The **Billing issue** card in the Claude tab requires Claude Desktop 4.4212.0 or later. In earlier versions, the Claude tab shows your message in a **Something went wrong** card with a **Try again** button.

### Write the spend limit message

Keep `error.message` short and say who can raise the limit. The **Billing issue** card shows your message as plain text, so a URL or email address in it isn't clickable. To give users a clickable HTTPS link, set `linkUrl` on the [`banner`](/docs/third-party/claude-desktop/configuration#banner), the notice across the top of the app window.

Avoid phrases that the app looks for in errors, such as "usage limit", "hit your limit", "hit your monthly limit", "out of usage", "budget exceeded", and "credit balance is too low". If your message contains one, the app can show its own card or text instead.

### Other status codes at a spend limit

With these status codes, users can see a general error or a card about a different problem, and Code's card can hide or drop your message. In Claude Desktop 20.24353.0 or later, if the `type` of a `429` or `400` error is `budget_exceeded` and its message says "budget exceeded", Code shows **Spend limit reached** and the Claude tab shows **Stopped by a limit** instead.

* **`429`**: Claude Desktop can retry for about three minutes or longer before it shows an error, unless the response carries `x-should-retry: false`. Code then shows **Server is temporarily limiting requests**, and the Claude tab shows **Stopped by a limit**. When a [Claude apps gateway](https://code.claude.com/docs/en/claude-apps-gateway) blocks a user at a spend limit, Code shows another card instead:
  * **Local Code sessions outside WSL**: in Claude Desktop 4.23118.0 or later, **Spend limit reached** with the gateway's message
  * **Other Code sessions**: in Claude Desktop 19.9903.0 or later, the same card with `Ask your admin for a higher limit.` in place of the gateway's message
* **`401` or `403`**: Code shows a card about credentials, sign-in, or permissions.
* **`400`**: Code shows **Invalid request**.

## Show users their limits

Users can see their own limits under **Settings > Usage**: the share used, the reset time, and the spend. They also see a notice above the message box when they come close to a limit. In Claude Desktop 20.3155.0 or later, the notice appears from these shares:

* **5-hour limit**: 90%
* **Weekly limit**: 75%
* **Spend limit**: 75%, and again from 95%

If a user is past these shares on several limits, the notice is about the limit that they're closest to. Before Claude Desktop 20.3155.0, the notice appears from 75%, and again from 95%, of any limit.

A [Claude apps gateway](https://code.claude.com/docs/en/claude-apps-gateway) that sets a spend limit needs no further setup. On another gateway, [answer the usage request](#answer-the-usage-request). Support depends on how users authenticate:

* **[Single sign-on](/docs/third-party/claude-desktop/gateway-sso) with your identity provider, or a [credential helper](/docs/third-party/claude-desktop/credential-helper)**: requires Claude Desktop 19.56994.0 or later.
* **Sign-in that your gateway runs itself**: the notice requires Claude Desktop 19.56994.0 or later. Earlier versions show the limits under **Settings > Usage**.
* **A static API key, or the `x-api-key` auth scheme**: Claude Desktop doesn't request the limits.

### Let users request a higher spend limit

In Claude Desktop 20.10192.0 or later, users of a [Claude apps gateway](https://code.claude.com/docs/en/claude-apps-gateway) can ask for a higher limit. A user who is at or near their own weekly or monthly spend limit clicks **Request more** in the app. The button appears only if all of these are true:

* The gateway's version supports these requests
* The gateway's configuration sets `admin_groups`, and doesn't set `blocked_message`
* The user isn't a member of `admin_groups`

In Claude Desktop 20.12914.0 or later, a user can also click **Request more** when the shared budget of the user's group is used up, if the gateway's version supports that. Admins need this version too: an earlier one shows the request as one for the user's own limit, and raising that doesn't help.

The gateway sends no email about a request. Members of `admin_groups` see the number of open requests beside **Apps gateway admin** in Claude Desktop's account menu. On that page, they raise the user's limit or the group's budget, or dismiss the request. In Claude Desktop 20.10192.0 or later, the page also shows how many users a spend limit blocks now, if the gateway's version supports that. A click on the number lists those users.

In Claude Desktop 20.24353.0 or later, you can also send users to your own page to ask for more. Update your devices first, because an [earlier version doesn't recognize the key](/docs/third-party/claude-desktop/mdm#keys-that-an-earlier-version-does-not-recognize). Then set [`usageLimitRequestUrl`](/docs/third-party/claude-desktop/configuration#usagelimitrequesturl) to the page's address. When a user reaches a Claude apps gateway's spend limit or the [token limit](/docs/third-party/claude-desktop/configuration#inferencemaxtokensperwindow) and can't ask for more in the app, the app shows a **Request more** button that opens your page.

### Answer the usage request

Serve `GET /api/oauth/usage` under your gateway's base URL. For a base URL of `https://llm-gateway.example.corp/claude`, the address is `https://llm-gateway.example.corp/claude/api/oauth/usage`. Claude Desktop sends the user's credential as `Authorization: Bearer`. Version 19.56994.0 or later also sends your configured headers.

Answer `200` with that user's limits:

```json theme={null}
{
  "limits": [
    {"kind": "session", "percent": 42, "resets_at": "2027-01-05T15:00:00Z"},
    {"kind": "weekly_all", "percent": 18, "resets_at": "2027-01-11T00:00:00Z"},
    {
      "kind": "spend",
      "group": "monthly",
      "percent": 54,
      "resets_at": "2027-02-01T00:00:00Z",
      "is_active": true
    }
  ],
  "extra_usage": {
    "is_enabled": true,
    "monthly_limit": 50000,
    "used_credits": 27140,
    "utilization": 54,
    "currency": "USD"
  }
}
```

* **`limits`** is required. Send one entry for each limit, and leave out the kinds that you don't have: `session` is a 5-hour limit, `weekly_all` a weekly limit, and `spend` a spend limit. For a user with no limit, send an empty list.
* **`percent`** is the share used, from 0 to 100. For `spend`, Claude Desktop takes the share from `utilization` in `extra_usage` instead.
* **`resets_at`** is an ISO 8601 time. Without one in the future, the user sees the limit on the page but gets no notice.
* **`group`** gives the period of a spend limit: `daily`, `weekly`, or `monthly`. Claude Desktop shows one spend limit, the one with `"is_active": true`.
* **`extra_usage`** holds the amounts of that spend limit. All five fields are required. `monthly_limit` and `used_credits` are the amounts times 100, whatever the period, so `50000` is \$500.00. `is_enabled` must be `true`, and `currency` is a three-letter code in capitals. If a field is missing or malformed, users don't see the spend limit.

To show no limits, answer `404`. Also answer `404` if a credential helper prints one key for several users, because each of them would see the key's limits as their own. Don't forward the request to a model provider, because its answer isn't about the user.

### When Claude Desktop requests usage

Expect a request when Claude Desktop starts, when the user returns to the app, after a limit resets, and at these times:

* **After Claude's replies**: at most once a minute when the user is at 75% or more of a limit, and at most once every five minutes otherwise
* **When the user opens Settings > Usage**: right away, then every five minutes while the page is open in the active window

## Warn users before the spend limit

To show a line of your own, use one of these places:

* **Across the top of the app window**: set the [`banner`](/docs/third-party/claude-desktop/configuration#banner) configuration key to show a one-line notice. If you serve configuration per user, for example from a [bootstrap server](/docs/third-party/claude-desktop/bootstrap), each user's notice can show their own figure, such as "You have used 82% of your monthly budget."
* **Above the message box**: set up a [status line](/docs/third-party/claude-desktop/status-line). Claude Desktop runs a program that you install on the user's device and shows the line it prints.

Claude Desktop can also limit each user's tokens, separately from your gateway's budget, and warn users before they reach that limit. To set it up and check where it applies, see the [token limit keys](/docs/third-party/claude-desktop/configuration#inferencemaxtokensperwindow). In Claude Desktop 20.24353.0 or later, you can have every user's token count start over on the first of each month at 00:00 UTC. Update your devices, and then set [`inferenceTokenWindowPeriod`](/docs/third-party/claude-desktop/configuration#inferencetokenwindowperiod) to `monthly` and `inferenceTokenWindowHours` to `720`. A [Claude apps gateway](https://code.claude.com/docs/en/claude-apps-gateway) that doesn't know `inferenceTokenWindowPeriod` doesn't start with that key in its configuration.