# Set up single sign-on for an LLM gateway
Source: https://claude.com/docs/third-party/claude-desktop/gateway-sso

Have each Claude Desktop user sign in to your LLM gateway with their work account through Microsoft Entra ID, Okta, or another OIDC provider

With single sign-on, each user signs in with their own work account, and you distribute no shared API key for your [LLM gateway](/docs/third-party/claude-desktop/gateway). After the user signs in through their browser, the app sends a per-user token to your gateway on every request. Your gateway checks that token to confirm who the user is.

## Prerequisites for single sign-on

You need the following:

* An LLM gateway that can validate JSON Web Tokens (LiteLLM, Kong, Envoy, and Azure API Management all support this), and that meets the [gateway requirements](/docs/third-party/claude-desktop/gateway-requirements)
* Admin access to your identity provider to register a new application. The provider can be Microsoft Entra ID, Okta, or another OpenID Connect provider that doesn't require a client secret.
* A way to push managed configuration to user devices (your existing MDM)

> [!NOTE]
>
> Don't use Google Workspace as the identity provider. Google's token endpoint requires a client secret even for a client of the **Desktop app** type, and Claude Desktop doesn't send a client secret in this sign-in. To sign users in with Google, use a gateway that runs its own sign-in, such as a [Claude apps gateway](https://code.claude.com/docs/en/claude-apps-gateway-deploy#identity-provider-setup).

## Set up single sign-on

These steps use Microsoft Entra ID and sign users in through their browser.

* **For Okta**: take the values from [Use Okta as the identity provider](#use-okta-as-the-identity-provider)
* **For the OS identity broker in place of the browser**: read [the broker guide](/docs/third-party/claude-desktop/entra-broker) before you register the application

> [!NOTE]
>
> For a Microsoft Entra tenant in GCC High or DoD, register the application at `https://entra.microsoft.us`, and use `login.microsoftonline.us` wherever these steps show `login.microsoftonline.com`. These tenants sign in through the system browser, not the [OS identity broker](/docs/third-party/claude-desktop/entra-broker#gcc-high-and-dod-tenants).

**1. Register an application in Entra ID**

In the [Microsoft Entra admin center](https://entra.microsoft.com), go to **Identity > Applications > App registrations** and select **New registration**. Give it a name such as `Claude Desktop gateway`, choose **Accounts in this organizational directory only**, and select **Register**.

On the overview page, copy the **Application (client) ID** and **Directory (tenant) ID**.

Open the **Authentication** blade, select **Add a platform**, and choose **Mobile and desktop applications**. Under **Custom redirect URIs**, add exactly:

```text theme={null}
http://127.0.0.1/callback
```

Check these details:

* Use `127.0.0.1` (not `localhost`), and include the `/callback` path
* Add the URI under the **Mobile and desktop applications** platform. Entra allows any local port only on that platform, and the app picks a free port at sign-in.
* You don't need a client secret or any additional API permissions

If you manage this configuration from the Enterprise Admin Console, and developers also sign in to the gateway from Claude Code in the terminal, add a second redirect URI. See [Prepare your gateway](/docs/third-party/claude-desktop/admin-console-claude-code#prepare-your-gateway).

By default, anyone in your tenant can sign in to the application. To choose who can sign in, see Microsoft's guide to [restricting an app to a set of users](https://learn.microsoft.com/entra/identity-platform/howto-restrict-your-app-to-a-set-of-users).

**2. Configure your gateway to validate the token**

Tell your gateway to accept the bearer token only if it was issued by your tenant for this application.

In LiteLLM, this setup requires a LiteLLM Enterprise license, a database, and a master key. For the full configuration, see LiteLLM's [JWT-based Auth](https://docs.litellm.ai/docs/proxy/token_auth) guide. Merge these settings into your LiteLLM `config.yaml`:

```yaml theme={null}
environment_variables:
  JWT_PUBLIC_KEY_URL: https://login.microsoftonline.com/YOUR_TENANT_ID/discovery/v2.0/keys
  JWT_AUDIENCE: YOUR_CLIENT_ID
  JWT_ISSUER: https://login.microsoftonline.com/YOUR_TENANT_ID/v2.0

general_settings:
  enable_jwt_auth: true
  litellm_jwtauth:
    user_id_jwt_field: oid
    enforce_rbac: true
```

Replace `YOUR_TENANT_ID` and `YOUR_CLIENT_ID` with the values that you copied from Entra ID. `JWT_ISSUER` must match the `iss` claim of the token your gateway receives. By default the app sends an ID token, and its `iss` is the **Issuer URL** that you enter in the app.

> [!WARNING]
>
> The `JWT_AUDIENCE` line is required. Without it, your gateway accepts tokens issued to any application in your tenant, not just this one.

For Kong, Envoy, or Azure API Management, configure the equivalent JWT validation policy with the same JWKS URL, audience, and issuer.

**3. Create user records in LiteLLM**

Skip this step for other gateways. With `enforce_rbac` set to `true`, LiteLLM refuses a token that doesn't identify a user. LiteLLM also rejects a user who has no LiteLLM user record, so do one of these:

* Create each record with the user's `oid` value (`sub` for Okta) as its user ID
* [Create user records at first sign-in](#create-user-records-at-first-sign-in)

**4. Configure the app**

Open the [in-app configuration window](/docs/third-party/claude-desktop/in-app-configuration#open-the-configuration-window) (**Developer > Configure Third-Party Inference…**). In the **Connection** section, set **Inference provider** to **Gateway** and **Credential kind** to **Interactive sign-in**. Then fill in these fields:

* **Gateway base URL**: enter your gateway's address, such as `https://llm-gateway.example.corp`. Leave out `/v1` at the end, because the app adds `/v1/messages`.
* **Gateway SSO IdP (OIDC)**:
  * **Client ID**: `YOUR_CLIENT_ID`
  * **Issuer URL**: `https://login.microsoftonline.com/YOUR_TENANT_ID/v2.0`
  * **Scopes**: leave empty for the default
  * **Redirect port**: leave empty

**5. Test and deploy the configuration**

Continue from **Test the connection** in [Connect Claude Desktop to your gateway](/docs/third-party/claude-desktop/gateway#connect-claude-desktop-to-your-gateway). When you click **Test connection**, the app can open your browser for the sign-in.

**6. Check the sign-in on a device**

When a user next opens Claude Desktop, they see a **Sign in with your organization** button. The button opens your Entra sign-in page in their browser. If the sign-in fails, see [Sign-in errors](/docs/third-party/claude-desktop/gateway-troubleshooting#sign-in-errors).

The app keeps users signed in and refreshes the token in the background. If the session is revoked or expires under your tenant's policy, the app shows a **Sign in again** prompt, which reopens the sign-in page in the browser.

## Use Okta as the identity provider

Follow [Set up single sign-on](#set-up-single-sign-on) with these changes.

**1. Register an application in Okta**

In the Okta Admin Console, create a **Native** application with the **Authorization Code** and **Refresh Token** grant types. Okta requires the redirect URI to match exactly, including the port, so pick a fixed port (for example `53180`) and register `http://127.0.0.1:53180/callback`.

The [second redirect URI for Claude Code in the terminal](/docs/third-party/claude-desktop/admin-console-claude-code#register-the-redirect-uri-for-the-terminal) uses the same port.

**2. Configure your gateway to validate the token**

In your gateway's JWT validation, set the JWKS URL to `https://YOUR_ORG.okta.com/oauth2/v1/keys`, or for a custom authorization server, to the `jwks_uri` value from its metadata document. Set the audience to the Okta client ID and the issuer to your **Issuer URL**. In LiteLLM, also set `user_id_jwt_field` to `sub`:

```yaml theme={null}
environment_variables:
  JWT_PUBLIC_KEY_URL: https://YOUR_ORG.okta.com/oauth2/v1/keys
  JWT_AUDIENCE: YOUR_CLIENT_ID
  JWT_ISSUER: https://YOUR_ORG.okta.com

general_settings:
  enable_jwt_auth: true
  litellm_jwtauth:
    user_id_jwt_field: sub
    enforce_rbac: true
```

**3. Configure the app**

In **Gateway SSO IdP (OIDC)**, enter the Okta client ID, set **Issuer URL** to `https://YOUR_ORG.okta.com`, and set **Redirect port** to the port that you registered.

> [!NOTE]
>
> Use the issuer value, not the **Metadata URI** (ending in `/.well-known/openid-configuration`). If you are unsure, open the metadata URI in a browser and copy the `"issuer"` field from the JSON response. For a custom Okta authorization server the issuer is `https://YOUR_ORG.okta.com/oauth2/AUTH_SERVER_ID`.

## Map users at the gateway

Claude Desktop forwards the identity provider's token to your gateway verbatim. Claude Desktop doesn't add, remove, or rewrite any claims.

With the default scopes (`openid profile email offline_access`), the ID token your gateway receives contains the standard OIDC `sub`, `email`, and `name` claims, plus whatever your provider includes for the `profile` scope. To confirm exactly what is present, base64-decode the middle segment of the `Authorization: Bearer` value your gateway receives.

Key the gateway's user record on the provider's immutable user ID rather than email, so the record survives email or name changes:

* **Entra ID**: `oid`
* **Okta and most other OIDC providers**: `sub`

### Create user records at first sign-in

If your gateway has no existing user records to preserve, you can have it create them at first sign-in. For LiteLLM, add `user_id_upsert: true` under `litellm_jwtauth`, and keep the rest of the settings that validate the token.

### Send more claims to the gateway

If you need additional claims (for example, a `groups` claim for team-level budgets), add them on your identity provider's authorization server. To request a non-default scope, set `scopes` in [`inferenceGatewayOidc`](/docs/third-party/claude-desktop/gateway#inferencegatewayoidc).

## Refresh tokens and session lifetime

Silent token refresh requires the `offline_access` scope on the authorization request. Check how you set `scopes` and `bearerTokenType`:

* **`scopes` left unset**: the default (`openid profile email offline_access`) includes the scope.
* **`bearerTokenType: "access_token"`**: Claude Desktop automatically appends `offline_access` to whatever `scopes` value you supply, unless `appendOfflineAccess` is set to `false`.
* **`bearerTokenType: "id_token"` (the default) with `scopes` set explicitly**: Claude Desktop doesn't add `offline_access` for you. Include it in your `scopes` value if you want silent refresh. Without it, users are prompted to sign in again each time the ID token expires (commonly about one hour).

Keep the automatic append for Entra ID, Okta, and Auth0. If your authorization server rejects `offline_access` with an `invalid_scope` error, set `appendOfflineAccess` to `false` and include your provider's own refresh-token scope in `scopes`.

### Limit how long a sign-in stays valid

To limit how long a sign-in stays valid, set a limit at your identity provider that applies to refresh tokens and counts from when the user signs in. To show users a re-authenticate banner before they reach that limit, set [`inferenceSessionLifetimeSec`](/docs/third-party/claude-desktop/configuration#inferencesessionlifetimesec) to the same length of time, in seconds. Claude Desktop uses this key only to time the banner and doesn't sign users out when the key's time runs out.

## Single sign-on configuration keys

To turn on single sign-on, set `inferenceCredentialKind` to `interactive` and also supply `inferenceGatewayOidc`. `interactive` alone (without `inferenceGatewayOidc`) selects a different mode where the gateway itself acts as the authorization server.

> [!WARNING]
>
> `inferenceGatewayOidc` is one MDM key whose value is a JSON string, not separate keys like `inferenceGatewayOidc.clientId`. See [how object-typed keys are encoded](/docs/third-party/claude-desktop/configuration-format#value-types). The in-app **Export** produces the correct format automatically.

In a macOS `.mobileconfig` payload, the keys for Okta look like this:

```xml theme={null}
<key>inferenceCredentialKind</key>
<string>interactive</string>
<key>inferenceGatewayOidc</key>
<string>{"issuer":"https://YOUR_ORG.okta.com","clientId":"YOUR_CLIENT_ID","redirectPort":53180}</string>
```

For every field, see [`inferenceGatewayOidc`](/docs/third-party/claude-desktop/gateway#inferencegatewayoidc). [`inferenceGatewayOidcAuthFlow`](/docs/third-party/claude-desktop/gateway#inferencegatewayoidcauthflow) can run the sign-in through the [OS identity broker](/docs/third-party/claude-desktop/entra-broker).

You can also come across these values:

* **`external-idp`**: you can write the equivalent `inferenceCredentialKind: "external-idp"`, the **Identity provider sign-in (OIDC)** credential kind, with [`inferenceIdpOidc`](/docs/third-party/claude-desktop/configuration#inferenceidpoidc) and `inferenceIdpAuthFlow`. [Amazon Bedrock identity provider sign-in](/docs/third-party/claude-desktop/bedrock#sign-in-with-your-identity-provider) uses the same keys. `interactive` with `inferenceGatewayOidc` keeps working, so keep that form until every device runs Claude Desktop 2.7032.0 or later.
* **`sso`**: `inferenceGatewayAuthScheme: "sso"` is deprecated, so set `inferenceCredentialKind: "interactive"` instead. The [configuration changelog](/docs/third-party/claude-desktop/configuration-changelog#v2-26454-0) says which app versions read the deprecated value.