# Troubleshoot an LLM gateway
Source: https://claude.com/docs/third-party/claude-desktop/gateway-troubleshooting

Fix sign-in, certificate, model picker, context window, and Auto mode errors in Claude Desktop on 3P with an LLM gateway

If Claude Desktop on third-party (3P) doesn't work with your [LLM gateway](/docs/third-party/claude-desktop/gateway), start with the message that the app shows.

> [!NOTE]
>
> These cases are covered on other pages:
>
> * **Problems that aren't specific to a gateway**: see [Troubleshoot installation and setup](/docs/third-party/claude-desktop/installation-troubleshooting)
> * **Cards about billing or limits**: see [Spend limits on an LLM gateway](/docs/third-party/claude-desktop/gateway-spend-limits)

## Sign-in errors

For the setup steps, see [Set up single sign-on for an LLM gateway](/docs/third-party/claude-desktop/gateway-sso).

### `This server isn’t set up for sign-in`

The sign-in page shows this message, and `main.log` in the [logs directory](/docs/third-party/claude-desktop/data-storage#where-data-lives) has `gateway SSO: server does not advertise device_authorization_endpoint`. The app couldn't read your `inferenceGatewayOidc` value, so it fell back to treating the gateway itself as the sign-in server.

Almost always this means the value is missing or not valid JSON, for example because it was written as separate dotted keys instead of one `inferenceGatewayOidc` value. Re-export from the in-app configuration window, or copy the `.mobileconfig` example under [Single sign-on configuration keys](/docs/third-party/claude-desktop/gateway-sso#single-sign-on-configuration-keys).

### `OIDC discovery failed (HTTP 404)` or `(HTTP 405)`

The `issuer` value is not the issuer base URL. Most often the metadata URI (ending in `/.well-known/openid-configuration`) was pasted instead, which doubles the path. Remove that suffix so `issuer` is `https://YOUR_ORG.okta.com`, or the equivalent for your provider.

### `no credential configured for provider "gateway"`

The full message is `no credential configured for provider "gateway": set inferenceCredentialKind or one of the credential fields`. `inferenceCredentialKind: "interactive"` isn't present in the configuration Claude Desktop is using. Add it where Claude Desktop gets its configuration:

* **A managed profile that doesn't set `bootstrapUrl`**: add the key to the profile you push to devices.
* **A [bootstrap server](/docs/third-party/claude-desktop/bootstrap)**: return the key in the response, then quit and reopen Claude Desktop. A copy of the key in the managed profile has no effect. A message that also includes `bootstrap response failed validation` comes from this case.

A [Claude apps gateway](https://code.claude.com/docs/en/claude-apps-gateway) is a bootstrap server that sets the connection keys in its response itself, so you can't add this key in the gateway's configuration. Earlier gateway versions send `inferenceGatewayAuthScheme: "sso"` in place of this key. [Upgrade the gateway](https://code.claude.com/docs/en/claude-apps-gateway-deploy#upgrades) to the current Claude Code version, then quit and reopen Claude Desktop. Or update Claude Desktop to a version that [reads `inferenceGatewayAuthScheme: "sso"`](/docs/third-party/claude-desktop/configuration-changelog#v2-26454-0).

### `Token exchange failed (HTTP 401)`

You see this message, or the browser shows "Connected" but the app reports that the sign-in failed. This usually means the identity provider's application is registered as a confidential (Web) client, which expects a client secret. Claude Desktop is a public PKCE client and doesn't send one.

Register a public/native client instead: **Native Application** in Okta, or the **Mobile and desktop applications** platform in Entra ID. Application type generally can't be changed after creation, so you may need to create a new one. If your identity provider is Google Workspace, see [Prerequisites for single sign-on](/docs/third-party/claude-desktop/gateway-sso#prerequisites-for-single-sign-on).

### The sign-in succeeds, and the gateway refuses requests

Check the audience, issuer, and keys that your gateway validates against [the token that it receives](/docs/third-party/claude-desktop/gateway-sso#map-users-at-the-gateway). LiteLLM also rejects a user who has no LiteLLM user record. See **Create user records in LiteLLM** under [Set up single sign-on](/docs/third-party/claude-desktop/gateway-sso#set-up-single-sign-on).

## Certificate errors

These errors come from the chain of TLS certificates behind your gateway's address, or from a missing client certificate.

### `SSL certificate verification failed (UNABLE_TO_VERIFY_LEAF_SIGNATURE)`

Sessions in the Claude tab fail with this message. Claude Code couldn't find the certificate authority (CA) that issued your gateway's certificate. A gateway that doesn't send its intermediate certificate and a private CA that the device doesn't trust can both produce this message. A passing connection test in the app doesn't rule out a missing intermediate certificate, because the app can fetch one itself and Claude Code can't.

To see which certificates your gateway sends, run this command in a terminal on a machine that connects to the gateway directly. Use your gateway's host name in place of `llm-gateway.example.corp`:

```bash theme={null}
openssl s_client -connect llm-gateway.example.corp:443 -servername llm-gateway.example.corp -showcerts </dev/null
```

If the output doesn't include the intermediate certificate that issued the gateway's certificate, configure the gateway, or the load balancer in front of it, to send its full certificate chain. For a private CA, see [TLS-intercepting proxies](/docs/third-party/claude-desktop/network-proxy#tls-intercepting-proxies).

### `Unable to connect to API (INVALID_PURPOSE)`

A certificate in your gateway's chain isn't valid for its purpose. Either a root or intermediate certificate isn't marked as a certificate authority, or a certificate's extended key usage leaves out server authentication. See [Check private root and intermediate certificates](/docs/third-party/claude-desktop/network-proxy#check-private-root-and-intermediate-certificates).

### `Unable to connect to API (EPROTO)` or `No required SSL certificate was sent`

Sessions can fail with either message when your gateway requires a client certificate and Claude Code has none, even if **Test connection** passes. [Set up a client certificate](/docs/third-party/claude-desktop/gateway#set-up-a-client-certificate) on the device.

If the Code tab works and the Claude tab fails, check whether `CLAUDE_CODE_CLIENT_CERT` and `CLAUDE_CODE_CLIENT_KEY` are set in `~/.claude/settings.json`. Sessions in the Claude tab don't read that file, so [move each `CLAUDE_CODE_CLIENT_*` variable to Claude Code managed settings](/docs/third-party/claude-desktop/gateway#set-up-a-client-certificate).

## Model picker problems

For where the picker's entries come from, see [Models](/docs/third-party/claude-desktop/gateway#models).

### The model picker is empty or missing models

Check your gateway's `GET /v1/models` response and your `inferenceModels` list. When `/v1/models` is unreachable or returns an error, the picker falls back to the `inferenceModels` list. If that list is empty, so is the picker.

### The 1M context window entry is missing from the picker

`supports1m` takes effect only when the entry's `name` matches the model ID the picker uses. Setting it on a bare alias (for example `sonnet`) while discovery returns full model IDs produces no match. Set `supports1m` on an entry whose `name` is the exact ID your gateway's `/v1/models` endpoint returns. With `prefer1m` or `modelPrefer1mContext` set, a model whose `name` matches has one entry and no **1M context window** label.

## Conversation errors

Have your gateway's logs at hand.

### `Your context window is full`

The app shows this card when Claude Code reports `Prompt is too long · automatic compaction failed: …`. A session tried to shorten the conversation by summarizing it ([compacting](/docs/third-party/claude-desktop/gateway-context-window)), and the summary request failed. In the Claude tab, the card also reads `Couldn’t compact this conversation to free up space. Try again, or start a new session.` On Claude Desktop versions earlier than 2.37337, a task shows `This conversation is too long to continue. Start a new session, or remove some tools to free up space.` for the same failure.

#### Find why the summary request failed

Look in the gateway's logs for the response to the session's last `POST /v1/messages` request before the failure. Match its error to a cause:

* **A timeout, `504`, or `524`**: a proxy or load balancer on the route closed the summary response before it finished. See [Streaming and timeouts](/docs/third-party/claude-desktop/gateway-requirements#streaming-and-timeouts).
* **`401`, `402`, or `403`**: the gateway credential expired, or the gateway's quota for the user is spent. For an expired credential, have the user sign in again, or issue a new key. For a spent quota, raise the quota.
* **`API returned an empty or malformed response`**: after certain streaming failures, such as a stream that stops partway, Claude Code sends the summary request again with the `stream` field set to `false`. This message means that the non-streaming request got a success status but a body that wasn't a Messages API response, for example an empty body, an HTML page, a stream of server-sent events, or JSON in another format. Find that request in the gateway's logs and check what the gateway returned for it. If the request isn't in the logs, something in front of the gateway, such as a proxy, firewall, or sign-in page, answered it.
* **`400` with your gateway's own error text**: the gateway rejected the summary request itself, for example on a request-size or token limit of its own. Raise or remove that limit for these requests.

#### Continue the conversation

The conversation isn't lost. After you fix the cause, the user's next message in the same session retries compaction. Each tab also does the following:

* **Code**: before the card appears, the session runs `/compact` itself, up to two times. If one run succeeds, Claude continues with no action from the user.
* **The Claude tab**: after you fix the cause, **Try again** compacts the conversation and finishes the stopped turn. While summary requests still fail, **Go back** removes the user's last message and puts its text back in the message box, so the user can go on with a smaller request.

#### Sessions that compact near 200K tokens

On a routing alias or another model ID that sessions don't recognize, [declare a larger window](/docs/third-party/claude-desktop/gateway-context-window#context-window-for-unrecognized-model-ids) if the model accepts more. Then have the user relaunch Claude Desktop and start a new session. If you already set `supports1m` or marked the model, check that your gateway [accepts the header value](/docs/third-party/claude-desktop/gateway-context-window#use-the-1m-context-window).

### `Prompt is too long` without a compaction error

For `Prompt is too long` without `automatic compaction failed`, or your gateway's own request-too-large error shown in the session, check the requirements for [usage fields](/docs/third-party/claude-desktop/gateway-requirements#usage-fields) and [error forwarding](/docs/third-party/claude-desktop/gateway-requirements#error-forwarding) first. [Prompt is too long](https://code.claude.com/docs/en/errors#prompt-is-too-long) in the Claude Code error reference covers the other causes.

### Every message in one conversation fails, and new conversations work

In Claude Desktop 18.19841.1 or later, the error can end with `If other sessions work and this one keeps failing, start a new session.` In Code, the user selects **View details** on the error card to see the error's text.

1. In the gateway's logs, find the provider's response to a failed request that carries earlier thinking blocks.
2. If its message says that a thinking block is `bound to a different conversation`, or that a thinking block's signature is invalid, compare it with the response that your gateway returned for that request.
3. If the status code or the error body differs, see [Gateway requirements for preserved thinking](/docs/third-party/claude-desktop/gateway-requirements#gateway-requirements-for-preserved-thinking).

Once your gateway forwards the error unchanged, the user's next message in the same conversation goes through.

## Auto mode errors

To see what happened to the provider's review, [test Auto mode checks on one device](/docs/third-party/claude-desktop/gateway-auto-mode#test-auto-mode-checks-on-one-device).

### `Auto mode’s safety check was unavailable` or `Auto mode is unavailable`

These messages follow actions that show as `Blocked`. The session can't read the verdicts of the provider's [Auto mode review](/docs/third-party/claude-desktop/gateway-auto-mode). Follow the `server_unrecognized_result` row under [Auto mode check results in the diagnostic report](/docs/third-party/claude-desktop/gateway-auto-mode#auto-mode-check-results-in-the-diagnostic-report). If Code shows `Connection problem` cards instead, or a task shows `API Error: Connection lost mid-response` first, the responses end before the verdicts arrive. See [Streaming and timeouts](/docs/third-party/claude-desktop/gateway-requirements#streaming-and-timeouts).

### Every Auto mode turn fails

If new Code sessions in **Manual** mode work, your gateway, or the provider behind it, rejects the requests that ask for the provider's [Auto mode review](/docs/third-party/claude-desktop/gateway-auto-mode). The built-in safety check [doesn't take over after such errors](/docs/third-party/claude-desktop/gateway-auto-mode#what-users-see-when-no-auto-mode-verdict-arrives).

When a turn fails, users see messages such as these, which don't name Auto mode or **Server-side Auto mode checks**:

* **`401` with a static API key**: Code shows `Credentials rejected` right away.
* **`401` where users sign in through an identity provider**: the session can first retry for a few minutes, and Code then shows `Authentication failed`.
* **`404`**: Code shows `Model isn’t available`, and a task shows `This model isn’t available`.
* **`500` with a `request-id` header**: the session retries for about three minutes. Code then shows `Server error`, and a task shows `Claude is temporarily unavailable. Try again in a moment.`

Until the gateway meets [the requirements](/docs/third-party/claude-desktop/gateway-auto-mode#gateway-requirements-for-auto-mode-checks), use one of these to stop the failures:

* Set `inferenceGatewayAutoModeServerChecks` to `false`, as described in [Turn off server-side Auto mode checks](/docs/third-party/claude-desktop/gateway-auto-mode#turn-off-server-side-auto-mode-checks). This works only until the built-in safety check ends.
* Have users start new sessions in **Manual** mode. This doesn't stop the failures in every case:
  * **The Claude tab**: in Claude Desktop 19.28495.1 or later, this may not help, because **Manual** mode [asks for the review too](/docs/third-party/claude-desktop/gateway-auto-mode#review-of-shell-commands-in-manual-mode).
  * **After the built-in safety check ends**: new sessions in **Manual** mode also ask for the review when Claude can act in a browser or the preview pane.
  * **A Code session where turns already failed**: switching to **Manual** mode may not stop the failures, because the session keeps sending [the review's `anthropic-beta` value](/docs/third-party/claude-desktop/gateway-auto-mode#gateway-requirements-for-auto-mode-checks).
  * **Plan mode**: this mode doesn't stop the failures. While Auto mode is available, Code sessions in **Plan** mode ask for the review too, and Claude can enter **Plan** mode on its own.
* Turn off both **Allow Auto mode** ([`autoModeEnabled`](/docs/third-party/claude-desktop/configuration#automodeenabled)), which removes Auto mode from both tabs, and [**Server-side Auto mode checks**](/docs/third-party/claude-desktop/gateway-auto-mode#turn-off-server-side-auto-mode-checks). Then have users quit and reopen Claude Desktop. These steps stop the failures even after the built-in safety check ends.

### `Auto mode needs a newer version of Claude Code`

The [built-in safety check has ended](/docs/third-party/claude-desktop/gateway-auto-mode#keep-auto-mode-working-after-the-built-in-safety-check-ends), but an earlier version of Claude Desktop still tries to use it. Update Claude Desktop to 19.9903.1 or later. Until you update, have users work in **Manual** mode and avoid asking Claude to use a browser or the preview pane.

### `Auto isn’t available for this task. Switched to Manual.` or `Couldn’t switch to Auto.`

Claude Code can't run Auto mode for the task, for example because the task's model [doesn't support it](https://code.claude.com/docs/en/permission-modes#eliminate-prompts-with-auto-mode). Have the user pick a model that does, and then pick **Auto**. A scheduled task keeps its stored mode, so each run on a model that doesn't support Auto mode switches to **Manual** again. Some installs still show `Automatically approve` and `Manually approve` in these messages.