# Deploy Claude Desktop on 3P with Claude Models on Google Cloud (Anthropic managed)
Source: https://claude.com/docs/third-party/claude-desktop/google-cloud-anthropic-managed

Connect Claude Desktop on 3P to Claude Models on Google Cloud (Anthropic managed) with in-app Google sign-in, gcloud, a credentials file, or a helper script

Claude Models on Google Cloud (Anthropic managed) is the Claude API, operated by Anthropic and billed through Google Cloud. If your organization subscribes to the service, you can connect Claude Desktop on 3P to one of your Claude workspaces.

> [!NOTE]
>
> These cases are covered on other pages:
>
> * **You use Google Cloud's Agent Platform (formerly Vertex AI), which Google manages**: see [Deploy with Google Cloud's Agent Platform](/docs/third-party/claude-desktop/vertex)
> * **You buy the Claude API from Anthropic directly**: see [Deploy with the Claude API](/docs/third-party/claude-desktop/claude-api)

## Conversation data handling

Your users' conversations are sent to Anthropic and governed by Anthropic's [Commercial Terms of Service](https://www.anthropic.com/legal/commercial-terms).

Anthropic's [BAA](/docs/third-party/claude-desktop/overview#hipaa) doesn't cover Claude Desktop on Claude Platform on AWS or Claude Models on Google Cloud (Anthropic managed), even with HIPAA readiness enabled. Keep PHI out of sessions that use these providers.

Every workspace uses `global` as its [default inference geography](https://platform.claude.com/docs/en/manage-claude/data-residency#workspace-level-restrictions), and the setting is read-only. To select a region for inference, use [Google Cloud's Agent Platform](/docs/third-party/claude-desktop/vertex).

## Before you begin

You need:

* **Claude Desktop 19.9903.0 or later** on each device. For [in-app Google sign-in](#set-up-in-app-google-sign-in), each device needs 19.28495.1 or later.&#x20;
* **A Google Cloud project that's set up for the service.** See [Set up your account](https://platform.claude.com/docs/en/build-with-claude/claude-models-on-google-cloud/anthropic-managed#set-up-your-account).
* **Your Claude workspace ID.** [Open the Claude Console from Google Cloud](https://platform.claude.com/docs/en/build-with-claude/claude-models-on-google-cloud/anthropic-managed#using-the-claude-console) and go to **Settings > Workspaces**. Opening the Claude Console takes a role such as `roles/claude.admin`, so ask someone with that role for the ID if you need to.
* **The `roles/claude.user` role** on the project, for each person or service account that connects. The role applies to every workspace in the project. See [IAM roles](https://platform.claude.com/docs/en/build-with-claude/claude-models-on-google-cloud/anthropic-managed#iam-roles).

Configure this provider in the app, with MDM, with a bootstrap server, or in the [Enterprise Admin Console](#configure-the-provider-in-the-enterprise-admin-console).

## Choose how Claude Desktop authenticates

Claude Desktop gets Google credentials through one of these methods:

| Method | When to use it | Models |
| - | - | - |
| [In-app Google sign-in](#set-up-in-app-google-sign-in) | Your users have their own Google accounts, and you don't want to install tools or distribute a credentials file | You list them |
| [gcloud sign-in](#sign-in-with-the-gcloud-cli) | Your users have the gcloud CLI and their own Google accounts | You list them |
| [Credentials file](#distribute-a-credentials-file) | You distribute a Google credentials file to devices | You list them |
| [Helper script](#install-a-helper-script) | Your own tooling gets Google access tokens | Claude Desktop finds them |

### Set up in-app Google sign-in

With in-app Google sign-in, users click **Sign in with Google Cloud** in Claude Desktop and sign in through their browser. The sign-in uses an OAuth client that you create in your Google Cloud project. Claude Desktop [stores each user's Google token on their device](/docs/third-party/claude-desktop/data-storage#credentials).

1. Update every device to Claude Desktop 19.28495.1 or later before you deploy this method.&#x20;
2. In the Google Cloud project that's set up for the service, [configure the OAuth consent screen](https://developers.google.com/workspace/guides/configure-oauth-consent). Under **Audience**, select a user type:
   * **Internal**: select this type if the project belongs to the same Google organization as your users
   * **External**: select this type otherwise, and add each user under **Test users**. A test user's sign-in expires after seven days. For the other limits, and for publishing the app, see Google's [Manage App Audience](https://support.google.com/cloud/answer/15549945).
3. In the Google Cloud console, go to **APIs & Services > Credentials**, click **Create credentials > OAuth client ID**, and select **Desktop app** as the application type. Create a new client even if you have one for Google Cloud's Agent Platform, so that Claude Desktop doesn't reuse an earlier sign-in that has broader access.
4. Copy the client ID and the client secret. You enter both when you [configure the app](#configure-the-app).
5. Tell your users that Google can show a checkbox labeled **See, create, edit, and delete your Anthropic-managed Claude Platform resources**. Users must select that checkbox to finish signing in.

If your organization restricts which apps can access Google data, ask your Google administrator to allow the OAuth client under **Security > Access and data control > API controls** in the Google Admin console. Have the administrator choose **Specific Google data** with the scopes that Claude Desktop requests by default: `openid`, `email`, `profile`, and `https://www.googleapis.com/auth/claude.api`.

### Sign in with the gcloud CLI

Install the [gcloud CLI](https://cloud.google.com/sdk/docs/install) on each device. Have each user run this command in their terminal and sign in when the browser opens:

```bash theme={null}
gcloud auth application-default login
```

The command saves the user's Application Default Credentials on the device. Claude Desktop uses those credentials when you [configure the app](#configure-the-app) with no credentials file path. When the sign-in expires, the user runs the command again.

### Distribute a credentials file

Put a Google credentials JSON file, such as a service account key, at the same absolute path on each device. You enter that path when you [configure the app](#configure-the-app). For the accepted file formats, see [Credentials file](/docs/third-party/claude-desktop/vertex#credentials-file) on the Agent Platform page.

> [!WARNING]
>
> A service account key is a long-lived secret. Anyone who can read the file can act as that service account.

### Install a helper script

Install an executable on each device that prints a Google access token. For example, on macOS or Linux, this script prints a token for a user who has [signed in with the gcloud CLI](#sign-in-with-the-gcloud-cli). That token carries all of the user's Google Cloud permissions, so don't use this script if your users run [Code sessions over SSH](#code-sessions-over-ssh).

```bash theme={null}
#!/bin/bash
exec gcloud auth application-default print-access-token
```

For the output format, caching, and Windows paths, see [Write a credential helper](/docs/third-party/claude-desktop/credential-helper).

## Configure the app

First, [set up your authentication method](#choose-how-claude-desktop-authenticates) for the device that you're configuring.

**1. Enter the connection**

Open the [in-app configuration window](/docs/third-party/claude-desktop/in-app-configuration#open-the-configuration-window) (**Developer > Configure Third-Party Inference…**). In the **Connection** section, set **Inference provider** to **Claude Models on Google Cloud (Anthropic managed)**. Fill in the **Google Cloud project ID** and **Claude workspace ID** fields.

**2. Select the credential**

Set **Credential kind** for your method:

* **In-app Google sign-in**: select **Interactive sign-in**, fill in **Google OAuth client ID** and **Google OAuth client secret**, and leave **Google OAuth scopes** empty
* **gcloud sign-in**: select **Cloud vendor profile** and leave **GCP credentials file path** empty
* **Credentials file**: select **Cloud vendor profile** and enter the file's absolute path in **GCP credentials file path**
* **Helper script**: select **Helper script** and enter the script's absolute path

With **Interactive sign-in** or **Cloud vendor profile**, also add at least one full model ID under **Models**. Model IDs are the same as on the Claude API, such as `claude-sonnet-5-5`.

**3. Test and apply**

Check the connection for your method:

* **In-app Google sign-in**: click **Apply Changes** and **Save & Restart**. After the app restarts, click **Sign in with Google Cloud**, complete the sign-in, and send a message. A reply from Claude confirms the connection. The **Test connection** button can't check this method.
* **Other methods**: click **Test connection**. When the test passes, click **Apply Changes** and **Save & Restart**.

If you get an error, see [Troubleshoot a failed connection](#troubleshoot-a-failed-connection).

To set up other devices, [open the configuration window](/docs/third-party/claude-desktop/in-app-configuration#open-the-configuration-window) again, click **Export**, and deploy the file as described in [Deploy with MDM](/docs/third-party/claude-desktop/mdm).

### Configuration keys

If you write the configuration yourself instead of exporting it from the app, set these keys:

| Configuration key | Needed for | Value |
| - | - | - |
| `inferenceProvider` | All methods | `anthropicGoogleCloud` |
| `inferenceAnthropicGoogleCloudProjectId` | All methods | The project's ID or number. If the ID contains a colon, use the number. |
| `inferenceAnthropicGoogleCloudWorkspaceId` | All methods | The ID that starts with `wrkspc_` |
| `inferenceCredentialKind` | All methods | `interactive` for in-app Google sign-in, `vendor-profile` for gcloud sign-in or a credentials file, or `helper-script` |
| `inferenceModels` | In-app Google sign-in, gcloud sign-in, credentials file | A [model list](/docs/third-party/claude-desktop/configuration#inferencemodels) with at least one full model ID |
| `inferenceVertexOAuthClientId` | In-app Google sign-in | Your OAuth client's ID |
| `inferenceVertexOAuthClientSecret` | In-app Google sign-in | Your OAuth client's secret |
| `inferenceVertexCredentialsFile` | Credentials file | The file's absolute path |
| `inferenceCredentialHelper` | Helper script | The script's absolute path |

Google Cloud's Agent Platform shares the key names in this table that start with `inferenceVertex`. If you move from Agent Platform, write a new configuration that uses Claude API model IDs. Claude Desktop sends this provider's requests to the `global` location at `claude.googleapis.com`, even if `inferenceVertexRegion` or `inferenceVertexBaseUrl` is set.

If you use a bootstrap server, the project ID, the workspace ID, the OAuth client ID, and both paths are [keys that require user consent](/docs/third-party/claude-desktop/bootstrap#keys-that-require-user-consent).

## Configure the provider in the Enterprise Admin Console

If you use the [Enterprise Admin Console](/docs/third-party/claude-desktop/admin-console), enter the connection in the console instead of exporting a file from the app.

> [!WARNING]
>
> Before you save Claude Models on Google Cloud (Anthropic managed) as the provider, check whether your organization manages these products from the console:
>
> * **Claude Code outside Claude Desktop**: Claude Code doesn't use this connection. It uses the provider and credentials that the computer sets, and doesn't start if the computer sets no provider.
> * **Claude for Microsoft 365**: the add-in can't connect through this connection.

1. Update every device to Claude Desktop 19.9903.0 or later. For in-app Google sign-in, update every device to 19.28495.1 or later.&#x20;
2. [Allow network access](#allow-network-access-to-google-cloud) from your devices.
3. [Set up your authentication method](#choose-how-claude-desktop-authenticates), and [test the connection in the app](#configure-the-app) on a device that the console doesn't manage.
4. On claude.ai, switch to your deployment's organization. Go to **Organization settings > Desktop 3P > Connection** and set **Inference provider** to **Claude Models on Google Cloud (Anthropic managed)**.
5. Fill in **Google Cloud project ID** and **Claude workspace ID**.
6. Set **Credential kind** and its fields as you did in your test. For gcloud sign-in, make sure that **GCP credentials file path** is empty. For a credentials file, the path must exist on every device. For a helper script on both macOS and Windows devices, put the Windows path in **Helper script (Windows)**.
7. Unless you use a helper script, add at least one full model ID under **Models**, such as `claude-sonnet-5-5`. Changing the provider clears the **Models** settings, so with any method, enter the settings that you still want and update any permission policy that selects models.
8. Click **Save changes**, then [onboard your users](/docs/third-party/claude-desktop/admin-console#set-up-the-admin-console).

## Allow network access to Google Cloud

In your firewall, allow the hosts on the **Google Cloud (Anthropic managed)** tab under [Inference provider hosts](/docs/third-party/claude-desktop/firewall#inference-provider-hosts).

## Review of shell commands in Manual mode

In Claude Desktop 19.39161.1 or later, a session in the Claude tab in **Manual** mode asks your inference provider to review Claude's shell commands and the sub-agents that Claude starts, even where [`autoModeEnabled`](/docs/third-party/claude-desktop/configuration#automodeenabled) is `false`. That includes a scheduled task's runs, and a chat where [advanced file analysis](/docs/third-party/claude-desktop/chat#advanced-file-analysis) is on. No Claude Desktop setting turns this review off.

* **What the provider receives**: each request of such a session describes the session, with details such as folder paths and a user name.
* **If the review flags a command**: the command doesn't run, and Claude doesn't ask the user.
* **If a command gets no verdict**: your [`builtinToolPolicy`](/docs/third-party/claude-desktop/configuration#builtintoolpolicy) decides. By default, the command runs, but Claude can refuse it if the request's content prevented the review, for example because the request was too long. With `Bash` set to `"ask"`, Claude asks the user first.
* **If you send requests through your own proxy**: have the proxy pass each request through unchanged. If the proxy refuses requests that ask for the review, turns in the Claude tab can fail.

Your inference provider is Claude Models on Google Cloud (Anthropic managed), which Anthropic operates. Your users' conversations are [sent to Anthropic](#conversation-data-handling).

## Code sessions in WSL

In Claude Desktop 20.10192.0 or later, Code sessions in Windows Subsystem for Linux (WSL) work with in-app Google sign-in, if you leave **Google OAuth scopes** empty. Claude Code in the WSL distribution then gets the user's short-lived access token. An earlier version can refuse to start these sessions. With gcloud sign-in or a credentials file, Claude Desktop refuses them, so use a helper script instead.

## Code sessions over SSH

In Claude Desktop 20.12914.0 or later, [SSH remote sessions](/docs/third-party/claude-desktop/ssh-remote-sessions) work as follows:

* **In-app Google sign-in, with Google OAuth scopes left empty or no wider than the default**: Claude Desktop passes the user's access token to the host and renews it. The token lasts an hour and gives access only to Claude on Google Cloud and to the user's name and email address.
* **gcloud sign-in, a credentials file, or in-app Google sign-in with wider scopes**: on a macOS or Linux host, users [sign in to Google on the host](/docs/third-party/claude-desktop/ssh-remote-sessions#sign-in-on-the-host-with-aws-or-google). A credentials file must be below the user's home directory, at the same place on the device and on the host. For a Windows host, use a helper script on the user's device.
* **With [a launcher](/docs/third-party/claude-desktop/code-launcher) on the host**: Claude Desktop passes no credential. Put a credentials file on the host and have the launcher set `GOOGLE_APPLICATION_CREDENTIALS` to that file's path.

In an earlier version, SSH sessions work only with a launcher on the host or with a helper script on the user's device.

For a credentials file on the host and for the helper script's token, use an identity whose only role is `roles/claude.user`, such as a dedicated service account. Claude Desktop uses the helper script's identity for sessions on the device too.

> [!WARNING]
>
> Unless a launcher starts the session, Claude Desktop passes the helper script's token, or the token of in-app Google sign-in with the default scopes, to the SSH host. The SSH user or a root user can get that token, and can read a credentials file or gcloud sign-in on the host. Commands, hooks, and local MCP servers on the host may be able to use the file too. A service account key is a long-lived secret, so put the file only on hosts that you trust, readable only by the SSH user.
>
> A file or token from a user's gcloud sign-in carries that user's other Google Cloud permissions too. An identity with only `roles/claude.user` can still read and change resources in every workspace in the project. List only hosts that you trust in `sshHostAllowlist`, as described under [Inference credentials on the remote host](/docs/third-party/claude-desktop/ssh-remote-sessions#inference-credentials-on-the-remote-host).

## Troubleshoot a failed connection

If a message fails, click **View details** on the error to see Google's response. In the first column, find that response, or the error from **Test connection** or from signing in:

| What you see | What to check |
| - | - |
| An "Access blocked" page from Google | The OAuth client ID is right, the client's user type includes this user, and your Google administrator has [allowed the OAuth client](#set-up-in-app-google-sign-in) |
| `Token exchange failed` | The OAuth client secret belongs to the OAuth client ID |
| `Claude didn’t get the access it needs` | The user selected the checkbox on Google's permission page |
| HTTP 400, such as `Invalid workspace ID` | The workspace ID matches the one in the Claude Console, and the project ID and model ID are right |
| HTTP 401 or an expired session, with in-app Google sign-in | The user has signed in again. If the error continues, ask your Google administrator whether a Context-Aware Access rule blocks the OAuth client. |
| HTTP 401 or missing or expired credentials, with another method | The user has a current [gcloud sign-in](#sign-in-with-the-gcloud-cli), the helper script prints a current token, or the credential that the credentials file holds or points to is still valid |
| HTTP 403 | The project ID is right, `claude.googleapis.com` is enabled on the project, and the account has `roles/claude.user` there |
| HTTP 404 | The project ID, workspace ID, and model ID are right, and your organization has access to the model |
| An error that names the credentials file | The file exists at that path on the device |
| `invalid_client` | With in-app Google sign-in, the OAuth client ID is right. With a credentials file, the file holds valid Google credentials. |