# Deploy and restrict hooks
Source: https://claude.com/docs/third-party/claude-desktop/hooks

Run a hook for every user of Claude Desktop on 3P, turn off the hooks that users add, and make hooks work on Windows devices without Git.

[Hooks](https://code.claude.com/docs/en/hooks) run at set points in a session, for example to log each prompt or block a tool call. As an administrator, you can [run a hook for every user](#run-a-hook-for-every-user) and [turn off users' own hooks](#turn-off-user-hooks).

## Run a hook for every user

Deliver the hook in Claude Code managed settings or in a plugin. Either way, it runs in tasks, chats, and local Code sessions. Use managed settings for a hook that users must not be able to turn off or change.

> [tab] Claude Code managed settings
>
> 1. Write the hooks under the [`hooks`](https://code.claude.com/docs/en/settings-reference#hooks) key of the Claude Code [managed settings](/docs/third-party/claude-desktop/code#interaction-with-claude-code%E2%80%99s-own-managed-settings).
> 2. Put the hooks' scripts on the device, where users can't change them.
> 3. Follow [Add a key to Claude Code managed settings](/docs/third-party/claude-desktop/code-managed-settings) to deploy the hooks to each device, because new managed settings can replace Claude Desktop's policy, including the sandbox.
> 4. If Code sessions get server-managed settings or a Claude apps gateway's `code` settings, add the hooks to those settings too, because the sessions follow those settings by default.
>
> A user's `disableAllHooks` setting doesn't stop these hooks.

> [tab] Plugin
>
> 1. Put the hook in a plugin's `hooks/` folder or manifest.
> 2. Add the plugin's marketplace to [`allowedPluginMarketplaces`](/docs/third-party/claude-desktop/plugin-marketplaces#configure-the-marketplace) with `installationPreference` set to [`"required"`](/docs/third-party/claude-desktop/plugin-marketplaces#marketplace-installation-preferences).
>
> Once Claude Desktop has fetched the marketplace, the hooks run in each session, from its first message at the latest. In a local Code session, a user can turn them off with [`disableAllHooks`](https://code.claude.com/docs/en/settings-reference#disableallhooks) in their own or a project's Claude Code settings.

Check your hook against these cases:

* **Shell commands in the Claude tab**: a hook whose `if` names a shell command, such as `Bash(git push *)`, doesn't run. Leave out `if`, keep `Bash` as the matcher, and have the hook's script check `tool_input.command`. The script sees the tool name `mcp__workspace__bash`.
* **Hooks that ask the user**: in Claude Desktop 20.10192.0 or later, when a `PreToolUse` hook returns `ask` for one of Claude's file tools in the Claude tab, the user gets an approval prompt with the hook's reason. Earlier versions refuse the step without asking the user. Claude Desktop still refuses the step when a scheduled task runs at its scheduled time.
* **Hooks that check output**: in Claude Desktop 20.24353.0 or later, if the user sends a message while a shell command runs in a Code session, a `PostToolUse` hook can run before the command ends and get no output. To prevent this, set `CLAUDE_CODE_DISABLE_BACKGROUND_TASKS` to `1` in the `env` of [Claude Code managed settings](/docs/third-party/claude-desktop/code-managed-settings). In tasks, a `PostToolUse` hook on the `Agent` tool gets the subagent's start, not its report.
* **SSH remote sessions**: Claude Code on the host doesn't read the device's managed settings. For a hook that has to run in every remote session, deploy Claude Code managed settings [on the host](https://code.claude.com/docs/en/managed-settings#where-each-mechanism-stores-the-policy) in the same way.
* **Blocked prompts**: a `UserPromptSubmit` hook that blocks a prompt stops that turn and shows the hook's reason to the user. A blocked first message still reaches your inference provider, because Claude Desktop sends each session's first message in a separate request to generate the session's title. That request has no tools and doesn't pass through hooks.
* **Early start**: a new session can start while the user types the first message. `SessionStart` hooks and MCP servers then run even if the user never sends the message, but Claude begins no turn before the user sends it. No configuration key turns the early start off.
  * Tasks can start early in Claude Desktop 19.56994.0 or later.
  * Code sessions can start early in Claude Desktop 19.28495.1 or later, in a folder on the device that the user already trusts. A Code session with the worktree option on, or through a [corporate launcher](/docs/third-party/claude-desktop/code-launcher), still starts at the first message.
    * Code sessions over SSH and in WSL can also start early in Claude Desktop 20.3155.0 or later, in a folder that the user already trusts and, for SSH, on a host that Claude Desktop is connected to. The SSH host then gets your [inference credential](/docs/third-party/claude-desktop/ssh-remote-sessions#inference-credentials-on-the-remote-host) even if the user never sends the message. In earlier versions, these sessions start at the first message.
* **Enterprise Admin Console**: in Claude Desktop 19.56994.0 or later, the console's Claude Code settings can [add hooks to local Code sessions, or turn off your plugins' hooks in them](/docs/third-party/claude-desktop/admin-console-claude-code#add-claude-code-settings-as-json).

## Plugin hooks

A plugin's source decides where its hooks run:

| Plugin source | Tasks and chats | Code sessions |
| - | - | - |
| Your [marketplaces](/docs/third-party/claude-desktop/plugin-marketplaces) | Yes | Yes |
| The [`org-plugins/` directory](/docs/third-party/claude-desktop/organization-plugins) | Yes | No |
| Uploaded by the user | Yes | Yes |
| Installed by the user from another marketplace | If installed outside **Code** | If installed for Claude Code. In local Code sessions in Claude Desktop 20.12914.0 or later, also [most plugins installed outside **Code**](/docs/third-party/claude-desktop/extensions#user-extensions) |

Hooks in chats require Claude Desktop 1.52386.0 or later, and marketplace hooks in Code sessions require 1.32352.0 or later. In an SSH session, plugin hooks [run on the remote host, within limits](/docs/third-party/claude-desktop/ssh-plugins#plugin-hooks-on-the-remote-host).

Setting `disableAllHooks` in a device's Claude Code managed settings turns off plugin hooks and your managed hooks. To keep your own hooks, [turn off user hooks](#turn-off-user-hooks) instead.

> [!NOTE]
>
> For what a plugin's [mod](https://code.claude.com/docs/en/plugins/mods/overview) can do without the user's approval, and how to stop users' own mods from loading, see [Claude Code mods](/docs/third-party/claude-desktop/code-mods).

## Turn off user hooks

To stop users' own hooks, set [`allowManagedHooksOnly`](https://code.claude.com/docs/en/settings-reference#what-runs-under-allowmanagedhooksonly) to `true` in the Claude Code [managed settings](/docs/third-party/claude-desktop/code#interaction-with-claude-code%E2%80%99s-own-managed-settings) on each device. For SSH sessions, also deploy this section's example file on the host.

In Claude Desktop 20.24353.0 or later, on a device without Claude Code managed settings, you can instead set Claude Desktop's own [`allowManagedHooksOnly`](/docs/third-party/claude-desktop/configuration#allowmanagedhooksonly) key to `true`, which also stops every plugin's hooks.

In managed settings, `allowManagedHooksOnly` also stops the hooks of the plugins that Claude Desktop delivers, including plugins from a `"required"` marketplace. Hooks under the managed settings' own `hooks` key keep running, and so do the hooks of a plugin that the same managed settings install and turn on.

**1. Write the managed settings**

This example turns off users' hooks and keeps one plugin's hooks:

```json managed-settings.json theme={null}
{
  "parentSettingsBehavior": "merge",
  "allowManagedHooksOnly": true,
  "extraKnownMarketplaces": {
    "acme-internal": {
      "source": { "source": "git", "url": "https://git.acme.example.com/claude-plugins.git" }
    }
  },
  "enabledPlugins": {
    "prompt-guard@acme-internal": true
  },
  "env": {
    "CLAUDE_CODE_SYNC_PLUGIN_INSTALL": "1"
  }
}
```

Replace `acme-internal` with the `name` in your marketplace's `marketplace.json`, and `prompt-guard` with the plugin's name in that file. Keep the plugin's files in the marketplace repository, under a [relative `source` path](/docs/third-party/claude-desktop/plugin-marketplaces#create-the-marketplace-repository). For other marketplace source types, and for the git credentials that a private repository needs, see [Require a marketplace and its plugins](https://code.claude.com/docs/en/plugins/org#require-a-marketplace-and-its-plugins).

* **Keep `parentSettingsBehavior` if these are the device's first Claude Code managed settings.** Without it, the settings can replace Claude Desktop's policy, including the sandbox.
* **Keep `extraKnownMarketplaces` even if the marketplace is already in `allowedPluginMarketplaces`.** Claude Code [ignores the copy that Claude Desktop delivers](https://code.claude.com/docs/en/plugins/loading#name-conflicts) of a plugin named in `enabledPlugins`, so without the entry the plugin doesn't load. Claude Code's own clone follows a branch or tag, not the commit that you pinned for Claude Desktop.
* **Keep `CLAUDE_CODE_SYNC_PLUGIN_INSTALL`.** Without it, a session can start without the plugin's hooks. With it, each new task and Chat conversation clones the marketplace before its first reply, so keep the repository small.
* **If [`userPluginMarketplacesEnabled`](/docs/third-party/claude-desktop/extensions#controlling-user-extensions) is `false`**, or the managed settings already have a `strictKnownMarketplaces` list, also add the same `source` object to [`strictKnownMarketplaces`](https://code.claude.com/docs/en/settings-reference#strictknownmarketplaces) in this file, or Claude Code refuses the marketplace. That list [replaces the one that Claude Desktop supplies](https://code.claude.com/docs/en/managed-settings#let-an-embedding-host-add-policy).

**2. Deploy the settings**

Follow [Add a key to Claude Code managed settings](/docs/third-party/claude-desktop/code-managed-settings) on each device or host.

If Code sessions get server-managed settings or a Claude apps gateway's `code` settings, add the keys to those settings too, and leave their `parentSettingsBehavior` as it is. By default, those sessions ignore the device's file, so the file doesn't stop users' hooks in them. Those settings also apply to Claude Code outside Claude Desktop, such as in the terminal.

**3. Confirm that your hook runs**

Sign in to a device as a user who has never loaded the plugin. Send a first message in a new task and in a new Code session, and check that your hook ran each time.

> [!WARNING]
>
> If Claude Code can't clone the marketplace, the session continues without the plugin and its hooks, and nothing in the conversation says so. A git server that never answers delays the first message by about two minutes, or less if you set [`CLAUDE_CODE_SYNC_PLUGIN_INSTALL_TIMEOUT_MS`](https://code.claude.com/docs/en/env-vars). Put a hook that has to run even when the clone fails, or that users must not be able to change, under the managed settings' `hooks` key.

## Hooks on Windows devices without Git for Windows

Without Git for Windows, Claude Code runs a hook in PowerShell when the hook sets neither `shell` nor `args`. Hooks in tasks run the same way, on the device itself and not in the virtual machine.

A `PreToolUse` or `PermissionRequest` hook written for Bash can then block every tool call that it matches, with an error such as `blocking because Git Bash wasn't found`. Adding only `"shell": "powershell"` or `"onFailure": "continue"` to the hook doesn't fix it: the tool calls can stay blocked, or they go ahead without the hook's check.

If your Windows devices have hooks, in a plugin or in Claude Code [managed settings](/docs/third-party/claude-desktop/code#interaction-with-claude-code%E2%80%99s-own-managed-settings), make one of these changes:

> [tab] Keep a Bash hook
>
> 1. Install Git for Windows in its default location (`C:\Program Files\Git`) on each device.
> 2. Remove `"shell": "powershell"` from the hook if it's set.
> 3. Quit and reopen Claude Desktop.
>
> A hook that fails or times out lets the tool call go ahead. To stop the tool call instead, add [`"onFailure": "block"`](https://code.claude.com/docs/en/hooks#block-the-action-when-a-hook-fails) to the hook.

> [tab] Run without a shell
>
> Write the hook in [exec form](https://code.claude.com/docs/en/hooks#exec-form-and-shell-form):
>
> 1. Set `command` to an executable's path with no extra quotes, as in `"command": "C:\\Program Files\\Guard\\guard.exe"`. A `.cmd`, `.bat`, or Bash script can't run this way.
> 2. Put the arguments in `args`, or set `"args": []` if there are none. Write the project folder as `${CLAUDE_PROJECT_DIR}`, braces included.
>
> A hook that fails or times out lets the tool call go ahead. To stop the tool call instead, add [`"onFailure": "block"`](https://code.claude.com/docs/en/hooks#block-the-action-when-a-hook-fails) to the hook.

> [tab] Keep a PowerShell hook
>
> 1. Set `"shell": "powershell"` and `"onFailure": "block"` on the hook.
>
> 2. Start the program with the call operator, as in `"command": "& \"C:\\path\\guard.exe\""`. Make the program the last thing that the command runs, and don't redirect its stderr.
>
> 3. In a `PreToolUse` hook, have the program exit with 0 to let the tool call go on and with 2 to block it. A `.ps1` script does so through its own `exit 0` or `exit 2`.
>
> > [!WARNING]
> >
> > A script whose last line runs a program ends with 0 even when that program exits with 2, so start the program from the command and not from inside a script. Don't end the command with `exit $LASTEXITCODE`. If the program can't start, `exit $LASTEXITCODE` exits with 0 and the tool call goes ahead, even with `"onFailure": "block"`.