# Import history from claude.ai
Source: https://claude.com/docs/third-party/claude-desktop/import

Bring conversations, projects, and local tasks and Code sessions into Claude Desktop on 3P from a claude.ai workspace or an earlier install

Import brings a copy of your claude.ai conversations and projects into Claude Desktop on third-party (3P), along with any tasks and Code sessions already on this machine from an earlier install. Everything goes into the local session store described in [User identity and local data](/docs/third-party/claude-desktop/data-storage), so you can pick up work you started on claude.ai and continue it with your organization's own inference provider.

Each import is a one-time copy. New activity on claude.ai after you import does not appear in Claude Desktop unless you import again, and importing from claude.ai again does not create duplicates. If you import again, the chats and projects that you deleted in Claude Desktop since the earlier import come back.

Sessions from an earlier third-party configuration on this computer can also be [imported automatically](#automatic-import-of-earlier-third-party-sessions).

> [!NOTE]
>
> To take your Claude Desktop data to a new device, see [Move to a new device](/docs/third-party/claude-desktop/move-to-new-device).

## Before you open the import wizard

* Your administrator has turned import on by setting [`claudeAiImport`](/docs/third-party/claude-desktop/configuration#claudeaiimport) with `enabled` set to `true` in the managed configuration. The import wizard is off by default. Until then, Settings has no **Import & export** page, or the page has no **Import…** button and reports that import is turned off.
* If your administrator lists the claude.ai organizations you may import from, with `allowedOrganizationUuids` under [`claudeAiImport`](/docs/third-party/claude-desktop/configuration#claudeaiimport), you can import only by signing in to claude.ai, and only from a listed organization. A sign-in to any other organization or to a personal account is refused, and the wizard's options to import from a file or from earlier sessions on this computer are turned off.
* Claude Desktop is installed and running in third-party mode. See [Installation and setup](/docs/third-party/claude-desktop/installation).
* To bring history over from a claude.ai Team or Enterprise workspace, an owner of that workspace has [enabled member data export](#enable-member-data-export-admins), which isn't possible in a HIPAA-ready organization. Personal claude.ai accounts can always export.

Neither `enabled` nor `allowedOrganizationUuids` affects the [automatic import of earlier third-party sessions](#automatic-import-of-earlier-third-party-sessions).

### Enable member data export (admins)

On Team and Enterprise workspaces, member data export is off by default.

> [!NOTE]
>
> In a [HIPAA-ready organization](https://support.claude.com/en/articles/13296973-hipaa-ready-enterprise-plans), member data export can't be turned on. Both ways to import claude.ai chats and projects in [step 1 of the import wizard](#step-1-claude-ai-chats-and-projects) need member data export, so neither works for members of that organization. If [`allowedOrganizationUuids`](/docs/third-party/claude-desktop/configuration#claudeaiimport) isn't set, they can still import tasks and Code sessions already on their computer in [step 2](#step-2-local-tasks-and-code-sessions).

To enable member data export, a workspace owner goes to [**Organization settings > Data and privacy**](https://claude.ai/admin-settings/data-privacy-controls) on claude.ai and turns on the **Allow members to export their own data** toggle. If you're a workspace owner and that page doesn't show the toggle, you can't turn on member data export yourself, so [contact Anthropic support](https://support.claude.com/en/articles/9015913-how-to-get-support).

![claude.ai organization settings, Data and privacy page, with the Allow members to export their own data toggle turned on and a confirmation toast reading Member data export enabled.](https://mintcdn.com/claude-ai/HpR2FaaZXZXkiUcV/images/third-party/import/import-admin-toggle.png?fit=max\&auto=format\&n=HpR2FaaZXZXkiUcV\&q=85\&s=f1f4696a2124cd36ee9a7366cb1c4772)

The member data export toggle in claude.ai organization settings. Only workspace owners see this control.

Members of the workspace can then export their own conversations. The toggle does not expose one member's data to another; each member can download only their own history.

If your claude.ai organization uses customer-managed encryption keys, its members can't import with **Sign in to claude.ai**. Some of these organizations can still export from claude.ai, and their members can then choose the downloaded file in the wizard. That works only if [`allowedOrganizationUuids`](/docs/third-party/claude-desktop/configuration#claudeaiimport) isn't set, because the setting turns the file option off.

## Open the import wizard

In Claude Desktop, go to **Settings > Import & export** and click **Import…** to open the **Import from Claude** wizard.

If Claude Desktop finds earlier Claude sessions on this computer that you haven't imported, a new chat or task shows a **Pick up where you left off** prompt. **Start import** on the prompt opens **Settings > Import & export**. Your administrator can hide the prompt by setting `bannerBehavior` to `off` under [`claudeAiImport`](/docs/third-party/claude-desktop/configuration#claudeaiimport).

The wizard has three steps: **Chats** (your claude.ai export), **Claude & Code** (local sessions on this machine), and **Review**. Skip any step you don't need. A fourth step, **Duplicates**, appears after the import only when an imported project has the same name as one you already have. See [If a project already exists](#if-a-project-already-exists).

## Step 1: claude.ai chats and projects

You can pull your claude.ai history straight into the wizard by signing in, or download it from claude.ai yourself and choose the file.

> [tab] Sign in to claude.ai (recommended)
>
> Click **Sign in to claude.ai…**. Your browser opens to claude.ai; sign in if prompted, choose your organization if you belong to more than one, and click **Authorize**.
>
> ![claude.ai organization selector titled Select organization, listing one organization.](https://mintcdn.com/claude-ai/HpR2FaaZXZXkiUcV/images/third-party/import/import-consent-org.png?fit=max\&auto=format\&n=HpR2FaaZXZXkiUcV\&q=85\&s=1657a03028a7ceb3d173e71ba27f591d)
>
> The organization selector, shown if your claude.ai account belongs to more than one workspace.
>
> ![claude.ai authorization card reading Claude Desktop Import would like to connect to your Claude chat account, with an Authorize button.](https://mintcdn.com/claude-ai/HpR2FaaZXZXkiUcV/images/third-party/import/import-consent-authorize.png?fit=max\&auto=format\&n=HpR2FaaZXZXkiUcV\&q=85\&s=55be3501d41c9e61b49154db66b71d5b)
>
> The authorization prompt. The only permission granted is a one-time export of your own data.
>
> Back in Claude Desktop, click **Fetch export**. The wizard requests an export from claude.ai, downloads it, and shows what it found.
>
> ![Import from Claude wizard step 1 showing a claude.ai export row with the account email and a summary of 7 chats and 1 project.](https://mintcdn.com/claude-ai/BX7ZzaXUd3XElYSd/images/third-party/import/import-signed-in.png?fit=max\&auto=format\&n=BX7ZzaXUd3XElYSd\&q=85\&s=63ca00602494cd1b0cf2b4219ce26851)
>
> The wizard after the export finishes downloading.

> [tab] Choose a downloaded file
>
> On claude.ai, go to **Settings > Privacy > Export data** and click **Export**. If you don't see **Export data**, ask a workspace owner to [enable member data export](#enable-member-data-export-admins).
>
> ![claude.ai settings Privacy page with the Export data subpage open, showing an Export button and a note that a download link will be sent by email.](https://mintcdn.com/claude-ai/HpR2FaaZXZXkiUcV/images/third-party/import/import-web-export.png?fit=max\&auto=format\&n=HpR2FaaZXZXkiUcV\&q=85\&s=1ed4aa5a08469420020d3ff83579c0de)
>
> The Export data page in claude.ai personal settings.
>
> claude.ai emails you a download link when the export is ready. The link expires after 24 hours.
>
> ![Email from Claude titled Your data is ready for download with a Download data button.](https://mintcdn.com/claude-ai/HpR2FaaZXZXkiUcV/images/third-party/import/import-email.png?fit=max\&auto=format\&n=HpR2FaaZXZXkiUcV\&q=85\&s=cf883e9c401401686568c77cb6ac45c1)
>
> The export-ready email.
>
> Download the `.zip` file, then in the import wizard click **Choose file…** and select it. If the export came as more than one `.zip` file, download them all and select them together.

Click **Continue**, or **Skip this step** if you only want to bring in local sessions.

## Step 2: local tasks and Code sessions

The wizard scans this machine for tasks and Code sessions from an earlier Claude Desktop install and lists what it finds. Choose how far back to include, and add any other folder that holds sessions (for example, a backup or a folder copied from another machine). On Windows, the folder has to be on a local disk. The wizard can't import one from a network share or a mapped network drive, so copy it to the computer first.

From a folder that you add, the wizard imports only sessions, their output files, and project names. If you copy only the [application-data directory](/docs/third-party/claude-desktop/data-storage#where-data-lives) from another device, the wizard doesn't import that device's Code sessions. To move Code sessions, attached files, memory, project files, and your other data from another device, [export your data on that device](/docs/third-party/claude-desktop/move-to-new-device#move-data-with-an-export) instead.

![Import from Claude wizard step 2, listing 5 local sessions and an option to add another location.](https://mintcdn.com/claude-ai/BX7ZzaXUd3XElYSd/images/third-party/import/import-local-sessions.png?fit=max\&auto=format\&n=BX7ZzaXUd3XElYSd\&q=85\&s=4a0e136bd989d59007b1e9857ef87c0b)

Local sessions found on this machine.

Sessions are copied, not moved. Your original history stays where it is.

If you add the same folder again, the wizard skips the sessions it marks as already imported and copies the rest. A session that changed after you imported it is copied again as a separate session, and a project can arrive a second time with a number after its name, such as **Northwind (1)**. On Claude Desktop versions before 3.1623.0, the wizard copies every session again.

## Step 3: review and import

The **Review** step summarizes what will be added. Click **Import** to copy everything into your local session store.

To undo an import, go to **Settings > Import & export** and click **Remove** next to it under **Import history**. **Remove** can't be undone. It deletes the sessions that the import brought and anything that you added to those sessions since. It can also delete the projects that the import made, and [the designs and slide decks that it brought](/docs/third-party/claude-desktop/move-to-new-device#remove-the-whole-earlier-import-instead). In Claude Desktop 20.24353.0 or later, **Remove** deletes a project's memory notes with the project, and keeps a project in which you started a chat, a task, or a Code session.

## What a claude.ai import includes

For an export file from another device, see [What a Claude Desktop export moves](/docs/third-party/claude-desktop/move-to-new-device#what-a-claude-desktop-export-moves).

* **Your data only.** An export contains your own conversations, projects, and memory. Other workspace members' content is not included.
* **Chats and projects come over.** Each imported project appears on the **Projects** page. If the project has custom instructions, Claude Desktop shows them on [the project's page](#open-the-page-of-a-project) for you to review and accept before they take effect. In Chat, Claude can't read a folder that the import put on a project until you [add the folder to the project again](#make-an-imported-project-folder-readable-in-chat).
* **Memory comes over if you choose it.** In Claude Desktop 20.10192.0 or later, if the export contains memory, the wizard's **Review** step has the **Bring Claude’s memory too** checkbox. The checkbox starts out selected if you signed in to claude.ai, and cleared if you chose a file. Select it only for an export that you made yourself, because Claude uses the imported memory right away in your chats, tasks, and scheduled tasks. The import doesn't replace the notes that you already have. If you remove the import later, the imported memory outside projects stays until you [delete the notes](/docs/third-party/claude-desktop/data-storage#memory-controls-for-users). In Claude Desktop 20.24353.0 or later, **Remove** deletes a project's notes with the project. With an earlier version, if you want a project's notes gone, delete them before you remove the import, because the app no longer shows them afterward. Where your administrator has turned memory off, the import doesn't bring any.
* **Artifacts come over as files.** For artifacts Claude created in a conversation, and files Claude wrote with its file-creation tool, the import saves the final version as one of the imported conversation's output files. Earlier versions aren't kept. Past a size limit, the rest of a conversation's artifact content isn't imported, and the conversation says so.
* **Project knowledge files and conversation attachments do not.** A member's own export never includes the contents of files uploaded to a project's knowledge or attached to a conversation. This is a security policy on claude.ai, and it applies to both the **Sign in to claude.ai** and **Choose a downloaded file** paths. Imported chats keep the messages that referenced an attachment, but not the file itself. The only export that includes file contents is an organization-level export, which only a workspace owner can request.

## Work with imported chats and projects

Imported chats appear in the sidebar, and imported projects appear on the **Projects** page.

### Projects that have a main chat and threads

In Claude Desktop 20.24353.0 or later, if your export contains a claude.ai project that has a main chat and threads, the project arrives as an ordinary project, with the main chat and each thread as a chat. An export can leave out such projects, for example the ones that are shared with other people. Earlier versions don't import such a project. The import doesn't bring the project's files or scheduled tasks. It brings the project's memory if you select **Bring Claude’s memory too**, except notes that it can't match to one project. An export from a Team or Enterprise plan has neither the project's instructions nor its memory. Check that each project arrived, and save what you need from claude.ai yourself.

### Continue an imported conversation

Open any imported conversation from the sidebar and keep chatting. The reply comes from your configured inference provider, not from claude.ai.

For some imported sessions, Claude Desktop asks you to confirm the first time you send a message:

* A session that you started under this app's earlier third-party configuration on this computer continues with no prompt, or shows a **Continue this conversation?** prompt. If a prompt appears, click **Continue**.
* Any other imported conversation or session shows a **Resume imported session?** prompt. Click **Trust and resume** to continue.

![A yellow Resume imported session card offering Go back and Trust and resume buttons.](https://mintcdn.com/claude-ai/BX7ZzaXUd3XElYSd/images/third-party/import/import-trust-resume.png?fit=max\&auto=format\&n=BX7ZzaXUd3XElYSd\&q=85\&s=97bee00a567ea3ca6f515396ef9f1ade)

The trust prompt shown the first time you resume a conversation imported from claude.ai.

### Open the page of a project

A project's page lists the project's tasks and chats, and has the **Instructions**, **Memory**, **Scheduled**, and **Folder** rows. In Claude Desktop 20.3155.0 or later, the page also has a **Files** row, where you can add files to the project. To open the page, go to the **Projects** page:

* **The project's card has a Folders and tasks link under it**: click the link. The card itself opens the project's chat
* **The card has no such link**: click the card

Before Claude Desktop 19.9903.0, the page has **Context** and **Memory** headings in place of the rows. The project's folders are listed under **Context**, and the **+** next to **Context** does what **Add** next to **Folder** does.

### Make an imported project folder readable in Chat

When an import brings over a project, it puts a folder on the project. In Chat, Claude can't read that folder until you add it to the project again. Add the folder once for each imported project.

1. Open [the imported project's page](#open-the-page-of-a-project).
2. Next to **Folder**, click **Add**. If the menu shows **Choose a folder**, select it. Under **Recent**, find the project's folder, which is dimmed and can't be selected, and note the path shown under its name.
3. Select **Choose a different folder**. In the folder dialog, go to the path you noted and select the project's folder.
4. Start a new conversation in the project. In the new conversation, Claude can read the files in the folder.

Importing the project again doesn't make its folder readable. If you remove the import under **Import history** in **Settings > Import & export**, or delete the project, and then import from claude.ai again, the new project uses the same folder. Add the folder to the new project again.

Your administrator can also limit which folders Claude reads. See [Project folders in Chat](/docs/third-party/claude-desktop/chat#project-folders-in-chat).

### If a project already exists

When an imported project has the same name as a project already in Claude Desktop, you have two choices for each duplicate. Make them in the wizard's **Duplicates** step, which comes after the import finishes.

* **Merge into existing** moves the imported chats and sessions into your existing project and removes the duplicate.
* **Keep separate** leaves both projects in place. The imported one keeps a numbered name, such as **Northwind (1)**, and Claude Desktop stops offering to merge it.

![Import from Claude wizard step 4, Duplicates, headed These projects already exist, listing five Northwind projects each with Merge into existing and Keep separate buttons and a Continue button.](https://mintcdn.com/claude-ai/BX7ZzaXUd3XElYSd/images/third-party/import/import-duplicates.png?fit=max\&auto=format\&n=BX7ZzaXUd3XElYSd\&q=85\&s=617c9e89bfcaad8e12d292e646bebdcb)

The Duplicates step, listing imported projects that match ones you already have.

The **Projects** page offers **Merge into existing** and **Keep separate** in a row under the duplicate project's card and at the top of the duplicate project's own page. Use them if the wizard didn't show you the **Duplicates** step, or if you closed the wizard before choosing.

A merge handles the rest of the duplicate as follows:

* **Folders**: folders that you attached to the duplicate move too, if they're outside the **Projects** folder of your [Claude files folder](/docs/third-party/claude-desktop/data-storage#data-shared-with-standard-claude-desktop).
* **Instructions**: the imported project's instructions are shown in your existing project for you to review and accept. In Claude Desktop 20.10192.0 or later, this also happens if your existing project has instructions of its own. Claude keeps following your project's own instructions, and follows the imported ones only after you accept them. To accept them, go to the notice on the project's page and click **Use as is**, or click **Review instructions** to edit and save them. Until then, a project that has a [project chat](/docs/third-party/claude-desktop/data-storage#project-chats) opens without its project chat. Before Claude Desktop 20.10192.0, if your existing project has instructions of its own, the merge deletes the imported ones.
* **Memory**: the merge copies the duplicate's [memory notes](/docs/third-party/claude-desktop/data-storage#project-memory) into your existing project, where new tasks and scheduled tasks use them right away. If both projects have a note with the same file name, your existing project keeps its own note. In Claude Desktop 20.12914.0 or later, the duplicate's note comes over too, under a new name such as `contact-2.md`. On Claude Desktop versions before 6.6395.0, or when the disk is nearly full, the merge doesn't copy the notes. Notes that the merge doesn't copy stay on the computer, but the app doesn't show them. Ask your administrator to restore them.
* **Files**: the files that the import brought for the duplicate stay in its folder, which is in `~/Claude/Projects` by default. The folder has the project's name. If a folder with that name already exists, the import adds a number such as `(1)`. In Claude Desktop 20.10192.0 or later, the merge adds that folder to your existing project if the folder holds files. Before that version, the merge doesn't add the folder. To add it yourself, open [your existing project's page](#open-the-page-of-a-project). Next to **Folder**, click **Add**, and select the duplicate's folder under **Recent**. If the menu shows **Choose a folder** in place of **Recent**, select **Choose a folder** first. If the menu doesn't list the duplicate's folder, select **Choose a different folder**. In Claude Desktop 20.3155.0 or later, the folder with the files that you added to the duplicate yourself, under **Files** on its page, does move to your existing project.
* **Later imports**: later imports from the same source go into the existing project as well, except from a folder you added, where Claude Desktop asks again. For a [Claude Desktop export](/docs/third-party/claude-desktop/move-to-new-device#move-data-with-an-export), Claude Desktop also asks again unless you click **Import as my own** each time. After a merge, later imports don't bring files for the duplicate.

## Automatic import of earlier third-party sessions

Claude Desktop can automatically copy into your history the chats, tasks, and Code sessions it stored on this computer under an earlier third-party configuration. In an organization managed from the [Enterprise Admin Console](/docs/third-party/claude-desktop/admin-console), this automatic copy is on or off [by default depending on the inference provider](/docs/third-party/claude-desktop/admin-console-migration#what-automatic-import-does), and your administrator can change that. In any other deployment it runs only if your administrator turns it on.

The copy runs once on each computer, in the background shortly after the app starts, and the sessions then appear in the sidebar. Your original sessions stay where they were, and sessions you already imported under the new configuration are skipped.

Use the [import wizard](#open-the-import-wizard) for your claude.ai conversations and projects, and for any local sessions the automatic copy left out.

### What to check after the automatic copy

Along with the sessions, Claude Desktop 5.11492.0 or later brings your projects, live artifacts, and the other items under [What is migrated](/docs/third-party/claude-desktop/admin-console-migration#what-is-migrated). [Earlier versions bring less](#if-the-automatic-copy-ran-on-an-earlier-version). Check these items:

* **Projects**: in Claude Desktop 20.12914.0 or later, new tasks use the instructions of a copied project right away, unless the project was already on this computer. An earlier version, and a project that an earlier version copied, wait until you accept the instructions. A project's links aren't copied. Add them again.
* **Memory and instructions**: the copy brings your memory, unless you paused it, and your global instructions. New tasks use them right away. Instructions you already set under the new configuration are kept.
* **Scheduled tasks**: each stays on or off as it was. If you had already made a scheduled task under the new configuration, your earlier tasks in the same tab (Claude or Code) can arrive turned off instead. Turn on the ones that you still need. A task arrives with **Default model**. Set the model again. A task that ran on **Auto** or in bypass permissions mode arrives on **Auto** if the app offers that mode. Any other task arrives without its permission mode. Until you set the mode again, a run waits for you each time it needs an approval.
* **Uploaded plugins**: the copy brings plugins you uploaded, unless your administrator has turned off plugin uploads ([`userPluginUploadsEnabled`](/docs/third-party/claude-desktop/configuration#userpluginuploadsenabled)). Each stays on or off as it was.
* **Your organization's optional plugins**: the ones you had turned on are turned on again, if they come from your organization's plugins directory or from a marketplace hosted at the address of its gateway or bootstrap server. With Claude Desktop 2.42304.0 or later, plugins from other marketplaces, such as a git repository, are turned on again too, if your administrator offers the marketplace from the same repository or URL as before.
* **Designs and slide decks**: with Claude Desktop 7.37095.0 or later, the copy brings the [designs and decks](/docs/third-party/claude-desktop/design-and-slides) you made. They appear under **Artifacts** if your administrator has turned on Design and Slides. On a computer where the copy already ran, the app brings them the first time it starts on 7.37095.0 or later, if the automatic copy is still on.

The copy doesn't bring connector sign-ins, files you attached to Code sessions, or **Always allow** choices. It also doesn't bring app preferences such as the model, per-tool permissions, and notifications. With Claude Desktop 20.12914.0 or later, tools and connectors that you turned off stay off, and tools that you set to ask keep that setting, unless the connector has another name in your organization's configuration. Set everything else up again as you need it, along with the items under [What is not migrated](/docs/third-party/claude-desktop/admin-console-migration#what-is-not-migrated).

### Remove the automatic copy

The copy is listed under **Import history** in **Settings > Import & export**, where the **Remove** button deletes the copied sessions and the projects copied with them. The app doesn't copy them again later. In Claude Desktop 20.24353.0 or later, **Remove** deletes a project's memory notes with the project, and keeps a project in which you started a chat, a task, or a Code session.

Copied scheduled tasks, live artifacts, designs, and slide decks stay. A scheduled task in the Claude tab that belonged to a removed project keeps running without that project's description and memory, and the task's page has an **Unlink** button.

### If the automatic copy ran on an earlier version

If the copy ran on a Claude Desktop version before 5.11492.0, it left out some items or brought them differently. An update doesn't change what already arrived. An update can [bring some of the missing items](/docs/third-party/claude-desktop/admin-console-migration#devices-that-migrated-on-an-earlier-release).

> [accordion] Items to check
>
> * **Items that never arrived**: the first time the app starts on 5.1231.0 or later, it brings the sidebar pins of your projects and custom groups of your sessions. If the automatic copy is still on, the app also brings earlier versions of your live artifacts and, if you had no earlier sessions, your projects, scheduled tasks, and instructions.
> * **Project descriptions**: if a description is missing, enter it again on the project's page
> * **Folders**: if a task's folder isn't connected, connect it again. If a project's folder is empty, [add the original folder again](#add-the-original-folder-to-a-copied-project).
> * **Projects and scheduled tasks that appear twice**: archive the projects, and delete the scheduled tasks, that you don't need
> * **Permission mode of scheduled tasks**: set the mode again. Until you do, every task waits for your approvals.
> * **Files you attached to sessions**: attach them again
> * **Data that you had imported from a Claude Desktop export or a folder**: if the automatic copy is still on, Claude Desktop 5.11492.0 or later brings the projects and scheduled tasks of an export that you imported with **Import as my own**. The tasks arrive turned off, so turn on the tasks you want. For sessions that are still missing, use [step 2 of the import wizard](#step-2-local-tasks-and-code-sessions).

> [accordion] Add the original folder to a copied project
>
> To check a copied project, open [the copied project's page](#open-the-page-of-a-project) and click the **Folder** row. In the **Folder** dialog, click the project's folder to expand it. If the folder shows **Empty folder**, the copy didn't keep the original folder. The original folder and its files stay where they were. Close the dialog, then add the original folder once for each copied project whose folder shows **Empty folder**.
>
> 1. Open [the copied project's page](#open-the-page-of-a-project).
> 2. Next to **Folder**, click **Add**, then select **Choose a different folder**. If the menu shows **Choose a folder** instead, select that first. In the folder dialog, select the project's original folder.
> 3. Click the **Folder** row. The **Folder** dialog lists both folders, which can have the same name. Click each folder to expand it. Click the **x** on the row of the one that shows **Empty folder**.
>
> New tasks in the project now work in the original folder. Sessions that were copied with the project still use the empty folder. Start a new task to work with your files.

## Move your data to another device

To take your work to a new device, follow [Move to a new device](/docs/third-party/claude-desktop/move-to-new-device):

* **On the old device**: check [what an export moves](/docs/third-party/claude-desktop/move-to-new-device#what-a-claude-desktop-export-moves), then [export your data](/docs/third-party/claude-desktop/move-to-new-device#export-your-data-from-the-old-device)
* **On the new device**: [import your data](/docs/third-party/claude-desktop/move-to-new-device#import-your-data-on-the-new-device), [turn on plugins, skills, and scheduled tasks](/docs/third-party/claude-desktop/move-to-new-device#turn-on-imported-plugins-skills-and-scheduled-tasks), and [set up local MCP servers](/docs/third-party/claude-desktop/move-to-new-device#set-up-imported-local-mcp-servers)
* **If the move goes wrong**: [find the message or problem](/docs/third-party/claude-desktop/move-to-new-device#problems-when-you-move-to-another-device), or [get files that an earlier export left out](/docs/third-party/claude-desktop/move-to-new-device#get-files-that-an-earlier-export-left-out)

## Troubleshoot an import or export

For an export file from another device, see [Problems when you move to another device](/docs/third-party/claude-desktop/move-to-new-device#problems-when-you-move-to-another-device).

Claude Desktop runs each claude.ai import through the Claude CLI binary, the [helper program](/docs/third-party/claude-desktop/installation-troubleshooting#endpoint-security-software) that also runs your conversations. Unless your organization deploys the [offline installer](/docs/third-party/claude-desktop/offline-installation), Claude Desktop downloads the version of the binary that it needs, separately from the app, when you start a new conversation or task. If this computer doesn't have that version when you click **Import**, Claude Desktop 4.23118.0 or later tries to download it first, and the wizard shows **Downloading the program that converts your chats…** while you wait.

### The import can’t start until a one-time download finishes

The wizard shows this message when this computer has no version of the Claude CLI binary that can import a claude.ai export, and the download isn't finished. If you sign in to fetch the export, the message can appear right after you click **Fetch export**, under **Couldn’t fetch your export**. A running download continues after the message appears. Running the import again retries a failed download. Wait a few minutes, then run the import again.

If the message comes back, ask your administrator to follow [Workspace or Claude CLI fails to download](/docs/third-party/claude-desktop/installation-troubleshooting#workspace-or-claude-cli-fails-to-download) and to leave any earlier version of the binary in place.

### Import failed with a code under the message

When an import fails and the wizard has no specific message for the cause, it shows a code, such as `IMPORTER_EXIT`, with **Import failed**, **Your claude.ai export didn’t import**, or **Couldn’t import this export**. If you can import only by signing in, the message asks you to sign in and fetch the export again. Your claude.ai export can still be valid.

1. If you import with **Choose file…**, use each `.zip` file as you downloaded it, not renamed or compressed again. On Windows, keep each file's full path under 260 characters, for example by moving it to your Downloads folder.
2. If you signed in to fetch the export and the wizard still shows **Import**, click it again without closing the wizard. Closing the wizard deletes the fetched export. There's a limit on how often you can fetch an export. In any other case, run the import again from **Settings > Import & export**.
3. If the import still fails, go to **Help > Troubleshooting > Generate Diagnostic Report** before you quit Claude Desktop, and click **Export to file**. Review [what the report contains](/docs/third-party/claude-desktop/installation-troubleshooting#generate-a-diagnostic-report), then send your administrator the report's `.zip` file and the code, if the wizard shows one. Your administrator can pass them to your Anthropic representative.

### That doesn’t look like a claude.ai export

Choose the `.zip` file of your [claude.ai export](#step-1-claude-ai-chats-and-projects) as you downloaded it. If the export came as more than one `.zip` file, choose all of them together.

On Claude Desktop versions before 4.23118.0, the message can also appear after you click **Import** on the **Review** step, and your claude.ai export can still be valid. [Have the app download the current Claude CLI binary](#importing-a-claude-ai-export-needs-a-newer-version-of-this-app), then import the export again. If you got the export by signing in, fetch it again first, because closing the wizard deletes it.

### Importing a claude.ai export needs a newer version of this app

Only Claude Desktop versions before 4.23118.0 show this message, and you don't need to update or reinstall the app. Close the wizard, send any message in a new conversation or task, and wait for Claude's reply. The reply can be slow while Claude Desktop downloads the current version of the Claude CLI binary. Then open the import wizard again.

If the message is still there, ask your administrator to follow [Workspace or Claude CLI fails to download](/docs/third-party/claude-desktop/installation-troubleshooting#workspace-or-claude-cli-fails-to-download) and to leave the earlier version of the binary in place, because your conversations run on it until the download succeeds.