# In-app configuration
Source: https://claude.com/docs/third-party/claude-desktop/in-app-configuration

Build, test, and export a Claude Desktop on 3P configuration from inside the app, with validation and per-provider guidance

The in-app configuration window is the recommended way to configure Claude Desktop for third-party inference. It validates values as you enter them, shows exactly which fields your inference provider requires, and computes the network egress allowlist for your settings. The **Test connection** button sends a test request to your endpoint, except with [some credential kinds of the **Vertex AI** provider](/docs/third-party/claude-desktop/vertex#check-the-connection-to-google-cloud) and with [in-app Google sign-in for Claude Models on Google Cloud (Anthropic managed)](/docs/third-party/claude-desktop/google-cloud-anthropic-managed#configure-the-app). In those cases, check the connection by sending a message.

## Open the configuration window

From the macOS menu bar (or on Windows and Linux, the application menu ☰ in the top-left of the sign-in screen), go to **Help → Troubleshooting → Enable Developer Mode**, then **Developer → Configure Third-Party Inference…**.

Once you start Claude Desktop on a configuration that you applied, you can reopen the window in one of these ways:

* **Account menu**: open your account menu at the bottom of the sidebar and click **Setup**. The menu lists **Setup** unless a managed profile or a bootstrap server supplies the configuration.
* **Developer menu**: go to **Developer → Configure Third-Party Inference…**. If the **Developer** menu is gone, go to **Help → Troubleshooting → Enable Developer Mode** again. Developer Mode then stays on.

If the configuration sets [`developerModeEnabled`](/docs/third-party/claude-desktop/configuration#developermodeenabled) to `false`, neither the **Enable Developer Mode** item nor the **Developer** menu appears.

To turn Developer mode off again, go to **Developer → Open Developer Config File**, change `"allowDevTools": true` to `false` in the file that opens (or delete the file), save it, then quit and reopen Claude Desktop. The **Developer** menu is gone on the next launch.

![Claude Desktop in-app configuration window with the sidebar of setting groups on the left and the Connection form on the right.](https://mintcdn.com/claude-ai/kVj7_7KF4fI3bEAn/images/third-party/in-app-configuration-window.png?fit=max\&auto=format\&n=kVj7_7KF4fI3bEAn\&q=85\&s=c3f15a85dea85082bc6dbc9459e6a974)

The in-app configuration window, showing the Connection section for a gateway provider.

The sidebar groups settings the same way the [configuration reference](/docs/third-party/claude-desktop/configuration) does. Fill in **Connection** first, then work down through the sections your deployment needs.

## Apply locally or export for a fleet

Use **Apply Changes** to write the configuration to this device only and relaunch into it. This is the [single-machine setup](/docs/third-party/claude-desktop/installation#single-machine-setup) path for evaluation and pilots.

Use the **Export** menu to generate deployment artifacts for a fleet:

| Export option | Use with |
| - | - |
| `.mobileconfig` profile | Jamf or any macOS MDM |
| `.reg` policy file | Intune, Group Policy, or any Windows MDM |
| ADMX template (`.zip`) | Intune or Group Policy; a schema-only template, you enter values in the management console |
| Profile Manifest (`.plist`) | A profile editor such as iMazing Profile Editor or ProfileCreator; a schema-only template, you enter values there to build the profile that your MDM installs |
| JSON config | The [Linux configuration file](/docs/third-party/claude-desktop/configuration-format#the-linux-configuration-file), the response body for a [bootstrap server](/docs/third-party/claude-desktop/bootstrap), a file to import into the [Enterprise Admin Console](/docs/third-party/claude-desktop/admin-console-migration#start-from-an-existing-configuration-file), or a file that a user loads with **Import configuration…** on a device without MDM |
| Firewall allowlist (`.txt`) | Your firewall or network team |

See [Deploy with MDM](/docs/third-party/claude-desktop/mdm) or [Deploy with a bootstrap server](/docs/third-party/claude-desktop/bootstrap) to distribute what you exported.

When a managed profile on the device sets any key other than [app-behavior keys](/docs/third-party/claude-desktop/mdm#update-keys-and-managed-precedence), the window opens in read-only mode and shows the deployed values. Its **Export** menu offers **JSON config (redacted)**, a file to [import into the Enterprise Admin Console](/docs/third-party/claude-desktop/admin-console-migration#start-from-an-existing-configuration-file). This option requires Claude Desktop 4.23118.0 or later. Author new configurations from a device without such a profile.

### Set up a device without MDM

Export **JSON config** and send the file to the user. In the [configuration window](#open-the-configuration-window) on their device, the user opens the configuration picker at the top right, chooses **Import configuration…**, selects the file, clicks **Apply Changes**, and then clicks **Relaunch now**. The exported file holds your API key in plain text, so handle it as you handle the key.

> [!WARNING]
>
> Don't set up another device or user account by copying files from the `configLibrary/` directory, for example in a setup script, a disk image, or a profile template. Where the app can use the device's secure storage, the API key in those files is encrypted for the OS user account that saved it. On another device or account, the app then shows the banner **Claude can’t read your saved key** and starts no sessions until the user enters the key and restarts the app. Before Claude Desktop 4.4212.0, the files held the key unencrypted. See [Unreadable saved API keys](/docs/third-party/claude-desktop/data-storage#unreadable-saved-api-keys).