# Installation and setup
Source: https://claude.com/docs/third-party/claude-desktop/installation

Check that your devices can run Claude Desktop on 3P, choose how to deliver the configuration, install the app, and verify the deployment.

Claude Desktop on third-party (3P) is the standard Claude Desktop application plus a managed configuration that activates third-party inference mode. To roll it out, [check your devices](#system-requirements), [choose how to deliver the configuration](#choose-a-configuration-delivery-model), [install the app](#install-the-app), and [verify the deployment](#verifying-the-deployment). To try it first, [set up a single machine](#single-machine-setup).

## System requirements

In a [task](/docs/third-party/claude-desktop/unified-claude#what-users-see-with-unified-claude), Claude works with files and tools on the user's device. To run tasks with all their tools, Claude Desktop on 3P needs a device that meets these requirements:

| Requirement | macOS | Windows | Linux (beta) |
| - | - | - | - |
| Operating system | macOS 14 (Sonoma) or later | Windows 10 build 19041 (version 2004) or later, including Windows 11 | Ubuntu 22.04 or later, or Debian 12 or later |
| CPU architecture | Apple silicon or Intel (x64) | x64 or Arm64 | x64 or Arm64 |
| Installer | `.dmg` or `.pkg` | `.msix` | `.deb` |
| Memory | 8 GB minimum, 16 GB recommended | 8 GB minimum, 16 GB recommended | 8 GB minimum, 16 GB recommended |
| Recommended free disk space | 20 GB or more | 20 GB or more | 25 GB or more |

Claude Desktop runs a virtual machine on the device for tasks, so leave room for it:

* **Memory**: the virtual machine uses up to 4 GB while it runs. On a device with 8 GB or less, the virtual machine can start, but tasks can run slowly.
* **Disk space**: leave the space free on the drive that holds the [application-data directory](/docs/third-party/claude-desktop/data-storage#where-data-lives). With less than about 16 GB free, the app can refuse to download the virtual machine. In Claude Desktop 19.9903.0 and later, [`workspaceVmDiskSizeGB`](/docs/third-party/claude-desktop/configuration#workspacevmdisksizegb) sets the size of each user's disk for the working files of tasks, from 10 GB (the default) to 100 GB. On a [Claude apps gateway](https://code.claude.com/docs/en/claude-apps-gateway), and before Claude Desktop 19.28495.0, use the key's earlier name, `coworkVmDiskSizeGB`. If you raise the size, add the increase to the recommended free disk space.
* **Page file (Windows)**: make sure that memory and the page file together have at least 4 GB free when the virtual machine starts. The [readiness check](#check-device-readiness) warns when less is free. To free more, close other apps or increase the size of the page file.

The virtual machine also requires working hardware virtualization and, on Windows, the Virtual Machine Platform optional feature. The [readiness check](#check-device-readiness) verifies both along with the macOS and Windows requirements above.

On Linux, the virtual machine also needs the packages and device access listed under [the Linux requirements](https://code.claude.com/docs/en/desktop-linux#cowork-requirements). The readiness check verifies these and the CPU architecture, but not the distribution or its version.

### Tasks without the virtual machine

In Claude Desktop 20.3155.0 or later, users can also run tasks on a device that can't run Claude's virtual machine. Tasks on such a device have these limits:

* **Shell commands**: Claude can't run shell commands in a task
* **File formats**: Claude can't create Word, Excel, PowerPoint, or PDF files in a task, and writes Markdown, HTML, or CSV files instead

In Claude Desktop 20.10192.0 or later, these limits also apply to tasks on a Windows device with the [legacy `.exe` install](#prepare-windows-devices), because that install leaves out the virtual machine. Before Claude Desktop 20.10192.0, a device with that install can't run tasks.

On some Windows devices, the app finds out that the virtual machine can't run only when the virtual machine fails to start, for example because virtualization is off in the firmware or because a [security policy blocks it](/docs/third-party/claude-desktop/installation-troubleshooting#windows-security-policy-blocks-the-workspace). On these devices, tasks start in every version, and the shell commands that Claude runs in them fail.

On other devices that can't run the virtual machine, no tasks run before Claude Desktop 20.3155.0. With [Unified Claude](/docs/third-party/claude-desktop/unified-claude) on, a message sent from the home screen then starts a Chat conversation. After the update, [scheduled tasks](/docs/third-party/claude-desktop/scheduled-tasks) that a user already has on such a device start to run at their next scheduled time. The app skips the runs that the tasks missed before the update, and turns off a one-time task whose time has passed.

### Prepare Windows devices

Check these on Windows devices before rollout:

* **Installer**: to let Claude run shell commands in tasks, install the `.msix` package. An install from the legacy `.exe` installer has no virtual machine, so its tasks have the limits under [Tasks without the virtual machine](#tasks-without-the-virtual-machine). [Move those devices to the `.msix` package](#deploy-to-windows-devices).
* **Apps from outside the Microsoft Store**: make sure Windows policy allows trusted app packages to install from outside the Microsoft Store. If your security baseline configures **Allow all trusted apps to install** (the `ApplicationManagement/AllowAllTrustedApps` policy), set it to enabled. Windows Developer Mode isn't required. If provisioning the `.msix` package fails with error `0x80073CFF`, check this policy.
* **Root certificates**: if Windows policy turns off automatic updates of root certificates, make sure that each device has **DigiCert Trusted Root G4** or **DigiCert Assured ID Root CA** in the computer's (Local Machine) **Trusted Root Certification Authorities** store. On a device that has neither, the installation fails with error `0x800B010A`.
* **Log on as a service**: if your organization assigns this user right through Group Policy or MDM, the policy can stop Claude's virtual machine from starting. See [Windows security policy blocks the workspace](/docs/third-party/claude-desktop/installation-troubleshooting#windows-security-policy-blocks-the-workspace).
* **Hooks**: a [hook](https://code.claude.com/docs/en/hooks) command written for Bash needs Git for Windows on the device. If your Windows devices have hooks in plugins or in Claude Code managed settings, see [Hooks on Windows devices without Git for Windows](/docs/third-party/claude-desktop/hooks#hooks-on-windows-devices-without-git-for-windows).
* **Virtual desktops**: on virtual desktop infrastructure, Windows itself runs in a virtual machine, so Claude's virtual machine starts only where the hosting platform exposes nested virtualization to the virtual machine that runs Windows. Run the [readiness check](#check-device-readiness) on one desktop in each pool. On desktops that reset when users sign out, also [keep each user's Windows profile](/docs/third-party/claude-desktop/data-storage#virtual-desktops).

## Check device readiness

Before installing Claude Desktop, you can confirm that a device can run Claude's virtual machine by running the readiness check: a small standalone program that requires no installation or sign-in.

| Platform | Download |
| - | - |
| macOS | [Readiness check for macOS](https://claude.ai/api/desktop/darwin/universal/cowork-readiness-check/latest/redirect) |
| Windows (Arm) | [Readiness check for Windows arm64](https://claude.ai/api/desktop/win32/arm64/cowork-readiness-check/latest/redirect) |
| Windows (x64) | [Readiness check for Windows x64](https://claude.ai/api/desktop/win32/x64/cowork-readiness-check/latest/redirect) |
| Linux (Arm) | [Readiness check for Linux arm64](https://claude.ai/api/desktop/linux/arm64/cowork-readiness-check/latest/redirect) |
| Linux (x64) | [Readiness check for Linux x64](https://claude.ai/api/desktop/linux/x64/cowork-readiness-check/latest/redirect) |

Open the downloaded program to run the check. A ready device reports **This computer is ready for Claude's workspace**.

On Linux, run the downloaded file in your terminal, from the folder that holds it and without `sudo`: `chmod +x cowork-readiness-check && ./cowork-readiness-check`. A ready device prints `Result: SUPPORTED`. Until the [QEMU and UEFI firmware packages](https://code.claude.com/docs/en/desktop-linux#cowork-requirements) are installed, the check prints `Result: NOT SUPPORTED`. `apt install claude-desktop` installs them by default.

For fleet deployments, run the check on one device of each hardware model in your fleet before the broad rollout to identify unsupported models early.

## Choose a configuration delivery model

Configuration reaches devices in one of three ways:

| | [Enterprise Admin Console](/docs/third-party/claude-desktop/admin-console) | [MDM profile](/docs/third-party/claude-desktop/mdm) | [Bootstrap server](/docs/third-party/claude-desktop/bootstrap) |
| - | - | - | - |
| What you deploy to devices | Only the app, which downloads each user's configuration when they sign in with their work account | The full configuration, exported as a `.mobileconfig` or `.reg` profile, or as the [Linux configuration file](/docs/third-party/claude-desktop/configuration-format#the-linux-configuration-file) | A minimal profile containing only the bootstrap keys (`bootstrapUrl`, optionally `bootstrapOidc` or request headers) |
| Where settings live | In the Enterprise Admin Console, which Anthropic hosts and your administrators edit in a browser | In the profile, identical for every device the profile targets | On an HTTPS endpoint you operate, which returns each user's configuration at sign-in |
| Per-user values | Permission policies per group of users | Separate profiles per device group | The server keys its response to the signed-in user |
| Changing settings | Save the change in the console. Running apps pick it up at their next check and, for most settings, ask the user to relaunch | Export and push an updated profile | Change your server's response; devices pick it up at the next fetch, with no profile push |

Choose the one that fits your organization:

* **Enterprise Admin Console**: you want to manage the configuration centrally without operating MDM profiles or a server, and your users can sign in to Claude Desktop with a Claude account tied to their work email. Anthropic stores your user list and the settings you save. Prompts still go only to your inference provider, and conversations stay on the device. For more of what Anthropic stores, see [Where your data goes](/docs/third-party/claude-desktop/admin-console-data). Contact your Anthropic representative to have an organization provisioned.
* **MDM profile**: one configuration, or a few group-scoped profiles, covers your fleet. A profile that points at your own cloud provider or gateway needs no sign-in to Anthropic.
* **Bootstrap server**: your organization doesn't use MDM, or per-user credentials or frequently changing settings would make per-group profiles unwieldy.

On a device that has more than one of these sources, see [Which configuration source applies on a device](/docs/third-party/claude-desktop/configuration-format#which-configuration-source-applies-on-a-device) and [Devices with a managed profile](/docs/third-party/claude-desktop/admin-console-migration#devices-with-a-managed-profile).

On the MDM and bootstrap paths, deploy the configuration before the app so users open Claude for the first time and land directly in the third-party deployment. With the Enterprise Admin Console, save a configuration in the console first, and users then install the app and sign in.

## Install the app

Download the installer for your platform:

| Platform | Installer | Download | Notes |
| - | - | - | - |
| macOS | `.dmg` | [claude.com/download](https://claude.com/download) | Drag **Claude.app** to Applications |
| macOS | `.pkg` | [Claude PKG](https://claude.ai/api/desktop/darwin/universal/pkg/latest/redirect) | Deploy with your MDM to [Macs with standard user accounts](/docs/third-party/claude-desktop/updates#update-claude-desktop-on-macs-with-standard-user-accounts) |
| Windows (x64) | `.msix` | [Claude MSIX (x64)](https://claude.ai/api/desktop/win32/x64/msix/latest/redirect) | Supports per-machine provisioning for enterprise deployment |
| Windows (Arm) | `.msix` | [Claude MSIX (arm64)](https://claude.ai/api/desktop/win32/arm64/msix/latest/redirect) | Supports per-machine provisioning for enterprise deployment |
| Linux (beta) | `.deb` | [Claude Desktop on Linux](https://code.claude.com/docs/en/desktop-linux#install) | Install with `apt` from Anthropic's repository |

> [!NOTE]
>
> If your devices can't reach `downloads.claude.ai`, see [Offline installation](/docs/third-party/claude-desktop/offline-installation). To update that package on Linux, see [Update the offline package on Linux](/docs/third-party/claude-desktop/offline-installation#update-the-offline-package-on-linux).

If your devices run binary-authorization or EDR software, see [Endpoint security software](/docs/third-party/claude-desktop/installation-troubleshooting#endpoint-security-software) for the programs to allow.

### Deploy to Windows devices

On Windows, installing the `.msix` package requires administrator rights. Provision the package for all users of each device:

* **Intune, with auto-update enabled**: deploy the package as a Win32 app with Anthropic's [install and detection scripts](https://downloads.claude.ai/releases/enterprise/intune/Claude-Intune-README.md), and set the app's **Install behavior** to **System**.
* **Intune, with auto-update disabled** ([`disableAutoUpdates`](/docs/third-party/claude-desktop/configuration#disableautoupdates)): deploy the package as a line-of-business app in device context, assigned to a device group.
* **Other software-distribution tools**: from the system account or an elevated PowerShell session, run `Add-AppxProvisionedPackage -Online -PackagePath <path to .msix> -SkipLicense`.

Users, including standard users, get the app after they next sign in to Windows.

On claude.com/download, the Windows download of Claude Desktop is Claude Setup (`Claude Setup.exe`), an interactive installer for a single device. On Windows devices that you manage, deploy the `.msix` package or the [offline installer](/docs/third-party/claude-desktop/offline-installation), and tell users not to run Claude Setup. Without an administrator's approval, Claude Setup can offer the legacy `.exe` install, which has no virtual machine and so [limits what Claude can do in tasks](#tasks-without-the-virtual-machine).

### Remove a legacy Windows install

Provisioning the `.msix` package leaves an existing legacy `.exe` install in place, and users who open it get only [tasks without the virtual machine](#tasks-without-the-virtual-machine). Remove it as each affected user, not from the system account or an elevated session:

1. Quit Claude Desktop.
2. In a Command Prompt, run `"%LOCALAPPDATA%\AnthropicClaude\Update.exe" --uninstall -s`.
3. After the command finishes, delete the `%LOCALAPPDATA%\AnthropicClaude` folder and the Start menu shortcut `%APPDATA%\Microsoft\Windows\Start Menu\Programs\Claude.lnk`.

## Single-machine setup

Configure a single machine directly in the app for an evaluation or a pilot, or if your organization doesn't use MDM.

1. Install Claude Desktop from [claude.com/download](https://claude.com/download). Don't install it on a device where your organization has already deployed Claude Desktop. On Windows, approve the administrator prompt, or have an administrator approve it. Without that approval, Claude [can't run shell commands in tasks](#tasks-without-the-virtual-machine).
2. Launch the app. **Do not sign in or create an Anthropic account.** From the macOS menu bar (or on Windows and Linux, the application menu ☰ in the top-left of the login screen), go to **Help → Troubleshooting → Enable Developer Mode**, then **Developer → Configure Third-Party Inference…** to open the [in-app configuration window](/docs/third-party/claude-desktop/in-app-configuration).
3. Enter the provider, endpoint, and credential values. Get them from your administrator, or follow the guide for an [LLM gateway](/docs/third-party/claude-desktop/gateway), [Amazon Bedrock](/docs/third-party/claude-desktop/bedrock), [Amazon Bedrock Mantle](/docs/third-party/claude-desktop/mantle), [Claude Platform on AWS](/docs/third-party/claude-desktop/claude-platform-on-aws), [Google Cloud's Agent Platform](/docs/third-party/claude-desktop/vertex), [Claude Models on Google Cloud (Anthropic managed)](/docs/third-party/claude-desktop/google-cloud-anthropic-managed), [Microsoft Foundry](/docs/third-party/claude-desktop/foundry), or the [Claude API](/docs/third-party/claude-desktop/claude-api).
4. Click **Apply Changes**, then click **Save & Restart**. The app relaunches and the sign-in screen now offers the option to start in Claude Desktop on 3P using the configuration you entered.

The configuration is written to the application's local config file and applies only to that device and user account. It can be edited from the same window at any time. To return to standard Claude Desktop, choose the Anthropic sign-in option on the sign-in screen instead.

If your organization runs a [bootstrap server](/docs/third-party/claude-desktop/bootstrap) but doesn't use MDM, your administrator can instead supply a small configuration file containing only the bootstrap keys. Load it with **Import configuration** in the same window; the bootstrap server supplies everything else after you sign in.

When the configuration works on a single machine, roll it out to the fleet with the [delivery model you chose](#choose-a-configuration-delivery-model); on the MDM path, you can export the tested configuration as the profile you deploy.

## Verifying the deployment

On any configured device, open Claude Desktop, go to **Help → Troubleshooting → Generate Diagnostic Report**, and click **Export to file**. In the saved `.zip` file, check these files:

* **`managed-config.txt`**: shows where the configuration was read from and each key's configured or default value, with secret values redacted and anything that the app could not parse listed under `Parse errors`.
* **`provider-status.txt`**: shows whether the provider settings are complete and valid.
* **`deployment-mode.txt`**: shows whether the app is running in third-party mode. If it isn't, see [Troubleshooting](#troubleshooting).

Also confirm that the [in-app configuration window](/docs/third-party/claude-desktop/in-app-configuration) (**Developer → Configure Third-Party Inference…**) opens read-only on a managed device. If your profile deliberately sets only [app-behavior keys](/docs/third-party/claude-desktop/mdm#update-keys-and-managed-precedence), an editable window is expected.

Check for misspelled keys too:

* **macOS**: the app reads managed keys from the profile by name and silently ignores a misspelled key rather than reporting an error. A window that is still editable means no recognized key reached the app, even if your MDM shows the profile as delivered.
* **Windows**: even a misspelled value under `HKLM\SOFTWARE\Policies\Claude` counts as machine policy and locks the window, so compare each key's value in `managed-config.txt` with the value you set.
* **Linux**: a misspelled key appears under `Parse errors` in `managed-config.txt` as an unrecognized key. For what the app then does, see [Keys that an earlier version does not recognize](/docs/third-party/claude-desktop/mdm#keys-that-an-earlier-version-does-not-recognize).

## Troubleshooting

If installation or setup fails, find the symptom, or [generate a diagnostic report](/docs/third-party/claude-desktop/installation-troubleshooting#generate-a-diagnostic-report) for your Anthropic representative:

* [The app shows the claude.ai sign-in screen](/docs/third-party/claude-desktop/installation-troubleshooting#the-app-shows-the-claude-ai-sign-in-screen)
* [The app shows a configuration error](/docs/third-party/claude-desktop/installation-troubleshooting#the-app-shows-a-configuration-error)
* [Workspace or Claude CLI fails to download](/docs/third-party/claude-desktop/installation-troubleshooting#workspace-or-claude-cli-fails-to-download)
* [Windows security policy blocks the workspace](/docs/third-party/claude-desktop/installation-troubleshooting#windows-security-policy-blocks-the-workspace)
* [Claude keeps crashing after a new version is installed](/docs/third-party/claude-desktop/installation-troubleshooting#claude-keeps-crashing-after-a-new-version-is-installed)
* [Endpoint security software blocks chats, tasks, and Code sessions](/docs/third-party/claude-desktop/installation-troubleshooting#endpoint-security-software)

## Next steps

Follow the guide for your task:

* [Manage updates](/docs/third-party/claude-desktop/updates), including on [Macs with standard user accounts](/docs/third-party/claude-desktop/updates#update-claude-desktop-on-macs-with-standard-user-accounts)
* [Restart open apps after you install a new version](/docs/third-party/claude-desktop/updates#restart-open-apps-after-you-install-a-new-version)
* On Windows, [back up user data](/docs/third-party/claude-desktop/offline-installation#back-up-user-data-before-a-package-change) before you [replace the standard package with the offline package](/docs/third-party/claude-desktop/offline-installation#replace-the-standard-package-with-the-offline-package-on-windows)
* Use [SSH remote sessions with the offline installer](/docs/third-party/claude-desktop/offline-installation#ssh-remote-sessions-with-the-offline-installer)