# Troubleshoot installation and setup
Source: https://claude.com/docs/third-party/claude-desktop/installation-troubleshooting

Fix configuration, download, and Windows policy problems in Claude Desktop on 3P, allow it in endpoint security software, or generate a diagnostic report.

If Claude Desktop on third-party (3P) doesn't work after you [install it](/docs/third-party/claude-desktop/installation), start with the screen or message that the app shows. If the app opens normally but chats, tasks, and Code sessions fail to start, check for a [failed download](#workspace-or-claude-cli-fails-to-download) and check your [endpoint security software](#endpoint-security-software).

## Generate a diagnostic report

If installation or setup fails, generate a diagnostic report before requesting support: on the affected machine, go to **Help → Troubleshooting → Generate Diagnostic Report**, click **Export to file**, choose where to save the `.zip` file, and send that file to your Anthropic representative. If Claude's window is empty, the same menu item opens the save dialog directly.

The report contains the configuration state, application logs, and environment details needed to investigate. Conversations aren't included, but log lines can quote text from a file, a message, or a tool's output, and can name items such as files, folders, chats, and tasks. The app masks details that match known patterns, such as email addresses and common access token formats. Review the files in the `.zip` file before you send it.

## The app shows the claude.ai sign-in screen

If a device with a profile or a local configuration shows the standard claude.ai sign-in screen instead of the home screen, the configuration was not read. Check for these common causes:

* `inferenceProvider` is missing or its name is misspelled, or its value in the local configuration file or in Windows policy under `HKCU` isn't one the app recognizes
* The configuration was applied while the app was running (fully quit and relaunch)
* The configuration was written to the local config file but you're checking the managed location (or vice versa)
* On macOS, the device has both a user profile and a [machine profile](/docs/third-party/claude-desktop/mdm#4-deploy-the-configuration) for the app. Copy the keys that you still need into the machine profile, then remove the user profile
* On Windows, the configuration is in `HKCU\SOFTWARE\Policies\Claude` but the app ignores it because [machine policy is also present](/docs/third-party/claude-desktop/mdm#4-deploy-the-configuration) under `HKLM\SOFTWARE\Policies\Claude`. A `REG_EXPAND_SZ` value there counts as machine policy even though the app can't read the value, so `reg query` shows the value while the app reports the managed configuration as invalid or absent

> [!NOTE]
>
> With the Enterprise Admin Console, see [Troubleshoot setup](/docs/third-party/claude-desktop/admin-console#troubleshoot-setup).

## The app shows a configuration error

If the app shows a configuration error, it read the configuration but can't use it. For example, a required key for the chosen provider is missing or invalid, or a macOS configuration profile, Windows policy under `HKLM`, or the root-owned policy file on Linux sets [`inferenceProvider`](/docs/third-party/claude-desktop/configuration#inferenceprovider) to a value the app doesn't recognize.

Check **Help → Troubleshooting** or the application log:

* **macOS**: `~/Library/Logs/Claude-3p/main.log`
* **Windows**: `%LOCALAPPDATA%\Claude-3p\Logs\main.log`
* **Linux**: `~/.config/Claude-3p/logs/main.log`

## Workspace or Claude CLI fails to download

Claude Desktop downloads the VM workspace bundle and the Claude CLI binary (the agent helper described under [Endpoint security software](#endpoint-security-software)) from `downloads.claude.ai` whenever a device does not have the versions the app needs. A failed download has these signs:

* **Workspace**: when the download fails or the downloaded file does not pass verification, the app shows **Couldn't download Claude's workspace** or **Failed to start Claude's workspace**, with the download error under it, for example a message that begins "Claude's workspace download was not the expected file", "Claude's workspace download could not be unpacked on this computer", "Checksum mismatch", "Download failed", or "Request error".
* **Claude CLI binary, no earlier version on the device**: sessions in the Claude tab fail to start with **Couldn't download Claude Code** or **Couldn't install Claude Code**, or with "Host Claude Code binary not available. Check that the download completed."
* **Claude CLI binary, earlier version on the device**: sessions in the Claude tab still run on that version. The first sign of the failure can be a message in the [claude.ai import wizard](/docs/third-party/claude-desktop/import#troubleshoot-an-import-or-export). Don't remove that version. Conversations and tasks need it until the download succeeds. In Claude Desktop 19.28495.1 or later, they run on an earlier version only if it is Claude Code 2.1.308 or later, which a successful download in Claude Desktop 3.1623.4 or later puts on the device. With only an older version on the device, they fail to start as they do with none.

On a Linux device with the offline package, these messages can mean that a file in the package is damaged. See [Repair the offline package on Linux](/docs/third-party/claude-desktop/offline-installation#repair-the-offline-package-on-linux).

### Retry the download

If an earlier attempt was only interrupted, another attempt is enough. To start another attempt, have the user do one of these for the download that failed:

* **Workspace**: start or open a task, or click **Retry** on the **Couldn't download Claude's workspace** message. If the Claude tab is on, the app also tries this download after a restart, unless [`disableAutoUpdates`](/docs/third-party/claude-desktop/configuration#disableautoupdates) is `true`.
* **Claude CLI binary**: start a new conversation or task. The app also tries this download after a restart, unless [`isClaudeCodeForDesktopEnabled`](/docs/third-party/claude-desktop/configuration#isclaudecodefordesktopenabled) is `false`, which turns Code off. Claude Desktop 4.23118.0 or later also tries this download when the user clicks **Import** in the import wizard.

### Fix a download that keeps failing

When the same message returns on every attempt, the usual cause is a proxy, secure web gateway, or web filter between the device and `downloads.claude.ai`. Such equipment can block the app's requests, cut off the transfer partway (the workspace bundle is more than 1 GB), or return its own page in place of the file. Less often, security software on the device locks or quarantines the downloaded files.

To see whether the app reaches `downloads.claude.ai`, generate the [diagnostic report](#generate-a-diagnostic-report) on the device and open `reachability.txt` in the `.zip` file. The line for `downloads.claude.ai` starts with `✗` when the app's request failed and with `✓` when the app got any answer. A `✓` doesn't show that files arrive complete, because the answer can come from a proxy.

Make the change that fits your network:

* Allow Claude Desktop itself, not only browsers, to reach `downloads.claude.ai`, as listed under [Always required hosts](/docs/third-party/claude-desktop/firewall#always-required-hosts). The download follows the app's proxy settings, described under [Network proxy](/docs/third-party/claude-desktop/network-proxy).
* If a proxy or secure web gateway inspects this traffic, make sure files from `downloads.claude.ai` reach the device complete and unchanged.
* On a network that cannot allow these downloads, deploy the [offline installer](/docs/third-party/claude-desktop/offline-installation), which includes both components. On a Windows device that already has the standard package, follow [Replace the standard package with the offline package on Windows](/docs/third-party/claude-desktop/offline-installation#replace-the-standard-package-with-the-offline-package-on-windows). On a Linux device that already has the standard package, follow [Switch between the standard and offline packages on Linux](/docs/third-party/claude-desktop/offline-installation#switch-between-the-standard-and-offline-packages-on-linux).

Once the device can download from `downloads.claude.ai`, have the user restart Claude Desktop and then [retry each download that failed](#retry-the-download). If the messages persist, generate a [diagnostic report](#generate-a-diagnostic-report) and send it to your Anthropic representative. It includes the errors the app logged for these downloads.

## Windows security policy blocks the workspace

On Windows, the app shows **A Windows security policy is blocking Claude's workspace** when a user-rights policy stops Claude's virtual machine from starting. On that device, tasks start, but the shell commands that Claude runs in them fail. [Advanced file analysis](/docs/third-party/claude-desktop/chat#advanced-file-analysis) in Chat, which uses the same virtual machine, fails too. The banner's **Copy details** button copies a description of the error that includes the code `0x80070569`. Standard (non-3P) installs show this banner too.

The virtual machine runs under an account in the built-in `NT VIRTUAL MACHINE\Virtual Machines` group (SID `S-1-5-83-0`), and that group needs the **Log on as a service** user right. A Group Policy that defines **Log on as a service** replaces the list of accounts on each device instead of adding to it. When the policy's list leaves this group out, or a policy lists the group under **Deny log on as a service**, the virtual machine can't start.

### Check the service logon right

Run these checks on an affected device, or before rollout on a device that your policy applies to:

* **Readiness check**: run the [readiness check](/docs/third-party/claude-desktop/installation#check-device-readiness) as an administrator on a device that has Virtual Machine Platform enabled. When the group lacks the right or is denied it, the **VM service logon right** line reads "SeServiceLogonRight not granted to S-1-5-83-0" or "SeDenyServiceLogonRight is set for S-1-5-83-0".
* **Policy that sets the right**: in an elevated Command Prompt, run `gpresult /scope computer /h gpresult.html`, then open `gpresult.html` from the current folder. On an Arm64 device, run `%windir%\SysWOW64\gpresult.exe /scope computer /h "%USERPROFILE%\gpresult.html"` instead, then open `gpresult.html` from the `%USERPROFILE%` folder. Microsoft's [gpresult reference](https://learn.microsoft.com/en-us/windows-server/administration/windows-commands/gpresult) says that on Arm64 versions of Windows, only the copy of `gpresult` in `SysWOW64` works with `/h`. Use the report to find which Group Policy Object sets **Log on as a service** for the device.

### Grant the service logon right

Group Policy overwrites a change made in a device's local security policy, so change the policy that sets the right:

* **Group Policy**: add `NT VIRTUAL MACHINE\Virtual Machines` to **Log on as a service** in every Group Policy Object that defines that right for these devices, and remove it from **Deny log on as a service** if a policy lists it there.

  Following Microsoft's [Starting or live migrating Hyper-V VMs fails](https://learn.microsoft.com/en-us/troubleshoot/windows-server/virtualization/starting-or-live-migrating-hyper-v-vms-fails), make the edit in the Group Policy Management console on a Windows computer that has Hyper-V enabled. The devices that run Claude Desktop don't need Hyper-V. In **Add User or Group**, type the group's name in full instead of searching for it. A computer that doesn't have Windows virtualization features enabled can't resolve that name.
* **Intune or another MDM**: add the group to the `UserRights/LogOnAsService` setting in Microsoft's [UserRights Policy CSP](https://learn.microsoft.com/en-us/windows/client-management/mdm/policy-csp-userrights). In that setting, write the group as `*S-1-5-83-0`, its SID with a leading asterisk. Microsoft lists the setting for Windows 11, version 22H2 with KB5053657 and later, and for Windows 11, version 24H2 and later.

Then apply and check the change:

1. To apply a Group Policy change on a device, run `gpupdate /force` in a Command Prompt or restart the device.
2. When the changed policy has reached the device, run the [readiness check](/docs/third-party/claude-desktop/installation#check-device-readiness) again and confirm that the **VM service logon right** line reads "SeServiceLogonRight granted".
3. Have the user restart Claude Desktop and start a task.

If the banner still appears, generate a [diagnostic report](#generate-a-diagnostic-report) and send it to your Anthropic representative.

## Claude keeps crashing after a new version is installed

On macOS, Claude Desktop can show **Claude keeps crashing** after a new version is installed while the app is open. Have the user click **Restart Claude**, not **Reload**, and the app reopens on the new version. If the screen comes back after the restart, and only then, try the reinstall or the **Disable Hardware Acceleration** step that the screen suggests. To avoid the screen, see [Restart open apps after you install a new version](/docs/third-party/claude-desktop/updates#restart-open-apps-after-you-install-a-new-version).

## Endpoint security software

Claude Desktop runs chats, tasks, and Code sessions through an agent helper, a signed binary that it keeps under its user-data directory (or, with the Windows [offline installer](/docs/third-party/claude-desktop/offline-installation), inside the installed app package) and launches when a user works in the Claude or Code tab.

If your organization runs binary-authorization or EDR software (such as [Santa](https://santa.dev), CrowdStrike Falcon, or Microsoft Defender ASR) with path-based deny rules, the agent helper may be blocked from launching. The symptom is that Claude Desktop opens normally and reads the managed configuration, but chats, tasks, and Code sessions fail to start.

**Allowlist the helper by signing identity rather than path** so the rule survives version updates. The helper's path includes a `<build-id>` folder, a 12-character name that differs from one build of the helper to the next.

### Allow the agent helper on macOS

On macOS, the agent helper is at this path:

```
~/Library/Application Support/Claude-3p/claude-code/<version>/<build-id>/claude.app/Contents/MacOS/claude
```

The helper is Developer ID signed and notarized:

* Team ID: `Q6L2SF6YDW` (Anthropic PBC)
* Signing ID: `com.anthropic.claude-code`

For Santa, a `TEAMID` allow rule for `Q6L2SF6YDW` covers the helper across version updates. Standard (non-3P) installs use `~/Library/Application Support/Claude/` with the same subpath.

A Code session on the Mac can start the helper from a copy at a second path. This path stays the same when the helper updates, so macOS doesn't ask the user to approve screen capture again after each update:

```
~/Library/Application Support/Claude-3p/claude-code-fixed/<a or b>/claude.app/Contents/MacOS/claude
```

The copy has the same Team ID and Signing ID as the helper, so a rule by signing identity covers the copy too. If you allow the helper by path, allow the whole `claude-code-fixed` folder. If your security software blocks the copy, one Code session can fail to start, and Claude Desktop then starts the helper from the first path until the user restarts the app. If the copy is still blocked when Claude Desktop next checks it, Claude Desktop uses no copy for 90 days, even if you allow the folder in that time.

### Allow the agent helper on Windows

With the standard Windows installer, the agent helper is at this path:

```
%LOCALAPPDATA%\Claude-3p\claude-code\<version>\<build-id>\claude.exe
```

The helper is Authenticode-signed with publisher `Anthropic, PBC`.

For Defender ASR, a Microsoft Defender for Endpoint [certificate indicator](https://learn.microsoft.com/en-us/defender-endpoint/indicator-certificates) matches one certificate, not the publisher name. If you use certificate indicators, you need one for each of the following certificates and another whenever Anthropic renews its signing certificate:

* **Issued October 2026**: `60C2D9C51F09822FFF4F194DE9EEDB67451292D1`
* **Issued October 2025**: `0D7581D2C51C59DF686C3000C70BF543F9F6C6CB`

Export the certificates from the signatures on the Claude Desktop installer and the helper your devices run. Check each certificate's SHA-1 thumbprint against the list before you add it.

For AppLocker, allowlist by publisher rather than path. Publisher rules match the publisher name, and the listed certificates share the name `Anthropic, PBC`.

### Allow other helper programs on Windows

[SSH remote sessions](/docs/third-party/claude-desktop/ssh-windows#allow-the-programs-in-application-control) use three more helper programs, `claude-ssh-askpass.exe`, `claude-ssh-broker.exe`, and `claude-ssh-proxy.exe`, in the installed app's `resources` folder. If your endpoint security software blocks one of them after a Claude Desktop update, have it trust the publisher `Anthropic, PBC`. If it matches certificates instead, export the certificate from the programs' signatures and check its SHA-1 thumbprint against the [listed certificates](#allow-the-agent-helper-on-windows). Don't match by path or file hash, because both change with each update.

In Claude Desktop 7.37095.0 or later, on Windows 10 version 21H2 or later and on Windows Server 2022, except with the Microsoft Store package, the app runs `claude-make-data-folder.exe` to create the [application-data directory](/docs/third-party/claude-desktop/data-storage#where-data-lives) for a user who has no data yet. `claude-make-data-folder.exe` is in the installed app's `resources` folder, and its publisher is `Anthropic, PBC`. If your endpoint security software blocks it, the app still opens and keeps that user's data inside the app package, under `%LOCALAPPDATA%\Packages\Claude_pzs8sxrjxfjjc\`. Allowing the program later doesn't move that data.