# Legal and compliance
Source: https://claude.com/docs/third-party/claude-desktop/legal

Legal agreements, compliance, and security information for Claude Desktop on 3P

## Legal agreements

### License

Your use of the Claude Desktop application, including in Claude Desktop on third-party (3P) mode, is subject to Anthropic's [Commercial Terms of Service](https://www.anthropic.com/legal/commercial-terms).

### Commercial agreements

Claude Desktop on 3P routes model inference through the provider you configure (Google Cloud's Agent Platform, Amazon Bedrock, Microsoft Foundry, Claude Platform on AWS, Claude Models on Google Cloud (Anthropic managed), a compatible gateway, or the Anthropic API directly). Inference usage is billed by, and subject to your agreement with, that provider. When you configure the Anthropic API as your provider, inference billing and data terms fall under your Anthropic agreement. When you configure Claude Platform on AWS, AWS bills the usage, and Anthropic's Commercial Terms of Service govern the conversations. When you configure Claude Models on Google Cloud (Anthropic managed), Google Cloud bills the usage, and Anthropic's Commercial Terms of Service govern the conversations. Your existing commercial agreement with Anthropic continues to apply to your use of the Claude Desktop application, unless we've mutually agreed otherwise.

### Enterprise Admin Console for Desktop 3P

If your organization manages Claude Desktop on 3P from the [Enterprise Admin Console for Desktop 3P](/docs/third-party/claude-desktop/admin-console) (**Organization settings** on claude.ai), rather than authoring the configuration in MDM or hosting your own bootstrap server, Anthropic hosts that console. Your use of the Enterprise Admin Console for Desktop 3P is subject to Anthropic's [Commercial Terms of Service](https://www.anthropic.com/legal/commercial-terms). When you access Claude through a third-party provider (Google Cloud's Agent Platform, Amazon Bedrock, Microsoft Foundry, or a compatible gateway), the Commercial Terms apply only to your use of the Enterprise Admin Console, unless we've mutually agreed otherwise. When you use Claude Platform on AWS or Claude Models on Google Cloud (Anthropic managed), the Commercial Terms also govern your users' conversations.

## Compliance

When using Google Cloud's Agent Platform or Amazon Bedrock, the app sends conversation content only to your configured inference endpoint and stores it on the local device. Data handling at the endpoint is governed by [Google Cloud](https://cloud.google.com/vertex-ai/generative-ai/docs/data-governance) and [Amazon Bedrock](https://docs.aws.amazon.com/bedrock/latest/userguide/data-protection.html) respectively, and the compliance posture of your deployment is determined by your inference provider and the device environment you control.

When using Microsoft Foundry, the app also sends conversation content only to your configured inference endpoint and stores it on the local device.

Microsoft Foundry offers Claude models in two hosting options, Hosted on Azure and Hosted on Anthropic, and you choose one when you configure the model deployment in Microsoft Foundry. Under both options, Anthropic operates the Claude models and handles conversation data as an independent processor for Microsoft. Your use of Claude through Microsoft Foundry is subject to Anthropic's data use terms.

* Deployments hosted on Azure run inference in an Anthropic-operated service on Azure infrastructure, not in your Azure tenant. For deployments hosted on Azure, Anthropic processes prompts and completions on Azure infrastructure and stores retained content there. Retained content includes content flagged by Anthropic's safety systems for Anthropic to review. Operational data that contains no prompts or completions is stored on Anthropic's systems outside Azure. Examples include safety classifier scores, identifiers, and usage and billing data.
* Deployments hosted on Anthropic send prompts and completions to Anthropic's own infrastructure for inference.

See [hosting options for Claude in Microsoft Foundry](https://platform.claude.com/docs/en/build-with-claude/claude-in-microsoft-foundry#hosting-options) for details.

When using Claude Platform on AWS or Claude Models on Google Cloud (Anthropic managed), conversations are sent to Anthropic and governed by Anthropic's [Commercial Terms of Service](https://www.anthropic.com/legal/commercial-terms).

When using the [Claude API](/docs/third-party/claude-desktop/claude-api), Anthropic processes conversation data under your Anthropic agreement.

See the [Overview](/docs/third-party/claude-desktop/overview) for the architecture and [Data handling by provider](/docs/third-party/claude-desktop/overview#data-handling-by-provider) for each provider's data path.

For Anthropic's certifications and compliance reports, see the [Anthropic Trust Center](https://trust.anthropic.com).

For HIPAA, see [HIPAA](/docs/third-party/claude-desktop/overview#hipaa) on the Overview page.

## Usage policy

Use of Claude models, including via Claude Desktop on 3P, is subject to the [Anthropic Usage Policy](https://www.anthropic.com/legal/aup).

## Privacy and telemetry

The Claude Desktop application sends operational telemetry (crash reports and product analytics) to Anthropic by default. This telemetry contains no prompt or response content. You can fully disable it through managed configuration, or from the console for an organization managed from the [Enterprise Admin Console](/docs/third-party/claude-desktop/admin-console). See [Telemetry and connections to Anthropic](/docs/third-party/claude-desktop/telemetry) for what each category contains and how to disable it.

An organization managed from the Enterprise Admin Console can also turn on usage analytics. Users' apps then report session, token, and estimated-cost counts to Anthropic, and the organization's administrators can see each user's sessions, tokens, and estimated cost. The reports contain no prompt, response, or file content. While usage analytics is on, Anthropic also records settings downloads by Claude Code outside Claude Desktop. A record includes the user's Claude account ID, the time, and the Claude Code version. [Usage analytics](/docs/third-party/claude-desktop/admin-console-analytics#usage-analytics) lists who can see the counts, exactly what each report contains, and what each download record contains.

Anthropic's [Privacy Policy](https://www.anthropic.com/legal/privacy) describes how Anthropic handles data it receives.

## Security and trust

Security architecture, threat-model, and data-flow documentation for Claude Desktop and Claude Desktop on 3P is available on the [Anthropic Trust Center](https://trust.anthropic.com).

### Security vulnerability reporting

Anthropic manages its security program through HackerOne. [Use this form to report vulnerabilities](https://hackerone.com/4f1f16ba-10d3-4d09-9ecc-c721aad90f24/embedded_submissions/new).

***

© Anthropic PBC. All rights reserved. Use is subject to applicable Anthropic Terms of Service.