# Desktop and filesystem access
Source: https://claude.com/docs/third-party/claude-desktop/local-access

How Claude Desktop on 3P reads and writes files on the user's machine, and how to constrain it

Like [standard Claude Desktop](/docs/cowork/overview), Claude Desktop on third-party (3P) works directly with files on the user's computer. Users attach one or more **workspace folders** to a session; the agent can then read, create, and modify files inside those folders, and run code against them inside the sandbox VM.

## Workspace folder allowlist

Set [`allowedWorkspaceFolders`](/docs/third-party/claude-desktop/configuration#allowedworkspacefolders) in the managed configuration to restrict which paths users may attach as workspace folders.

| Value | Behavior |
| - | - |
| Unset | Users can attach folders that they have OS-level access to, as in standard Claude Desktop. The Claude tab refuses protected folders, such as `~/.ssh` and the app's own data folder. |
| `["~/Documents/Claude", "/Volumes/Shared/Projects"]` | Users may attach only folders **inside** one of the listed roots. |
| `[]` | No folders may be attached, and Code sessions don't start. The agent can still create files in its own sandbox scratch space and work with the files that Claude Desktop keeps for the user, such as skills, live artifacts, and memory notes. The agent cannot read or write the rest of the user's filesystem, except through programs that run as the user, such as local MCP servers, [plugin hooks](/docs/third-party/claude-desktop/hooks), and [mods](/docs/third-party/claude-desktop/code-mods). |

A leading `~` expands to the user's home directory, so a single profile can express per-user roots like `~/Documents/Claude` across the fleet. A path may also reference one of a fixed set of environment-variable tokens, such as `%OneDrive%` or `%USERNAME%`, listed in the [configuration reference](/docs/third-party/claude-desktop/configuration#allowedworkspacefolders). An entry that references any other `%VAR%`, or a variable that is unset on the device, adds no folder.

Each entry is either a plain path string or an object with these fields:

| Field | Description |
| - | - |
| `path` | The folder path (required). Subfolders are included. |
| `mode` | `rw` (the default) or `ro`. The agent can view and search a read-only folder but cannot modify it in a task in the Claude tab. In Code sessions other than SSH remote sessions, read-only applies to Claude's file tools only, and isn't enforced for shell commands. For SSH remote sessions, see [Read-only folders on the remote host](/docs/third-party/claude-desktop/ssh-policy#read-only-folders-on-the-remote-host). |
| `isDefaultSelected` | When `true`, the folder appears already selected on the new-task page and skips the trust prompt. Users can remove it. |

For example, `[{"path": "~/Documents/Claude"}, {"path": "/Volumes/Shared/Reference", "mode": "ro"}]` lets users work in their own folder and consult the shared reference folder without changing it.

In Claude Desktop 20.24353.0 or later, if the list leaves out `~/Claude/Projects`, the app keeps [the files that users add to a project](/docs/third-party/claude-desktop/chat#project-folders-in-chat) in `Claude/Projects` inside a listed folder that is in the user's home folder. For example, if you list `~/Documents` or `~/Documents/Claude`, the files are in `~/Documents/Claude/Projects`. If a user shares that listed folder with other people, those people can read the project's files. The app skips some folders, such as code repositories and Dropbox folders. If the list has no folder that the app can use, users can't add files.

> [!WARNING]
>
> List the folders that users work in, such as `~/Documents/Claude`, rather than the home folder or a folder that contains it, such as `/Users`. The home folder holds credentials and shell startup files, and Claude can read every listed folder, whatever `mode` the entry sets. Setting `mode` to `ro` on a home folder keeps Claude from changing it in tasks in the Claude tab, but not in Code sessions.

> [!NOTE]
>
> The allowlist controls what users can **attach**. In a task in the Claude tab, Claude can also read the listed folders without the user attaching them. In [**Auto**](/docs/third-party/claude-desktop/configuration#automodeenabled) mode, Claude can also change files there, unless the entry's `mode` is `ro`. The allowlist doesn't limit [local MCP servers](/docs/third-party/claude-desktop/extensions#user-extensions), which run as the user.
>
> * **Within an attached read/write folder**: the agent can read and write the files that the user's OS account can reach. In the Claude tab, Claude Desktop blocks a set of protected locations, such as `~/.ssh`. That set doesn't include every file that holds credentials.
> * **Outside the allowed roots**: folders can't be attached in the Claude tab. In Code sessions, Claude's file tools can't open files outside the allowed roots, apart from [plugin files](/docs/third-party/claude-desktop/code-sandbox#plugin-files-under-allowedworkspacefolders) and, in a local session, Claude Code's own plan files.
>
> A Code session's shell commands are confined only by the sandbox described under [Code](/docs/third-party/claude-desktop/code#applied-as-managed-policy). Where it applies, they can't change most files outside the roots. They can still read files outside the roots, except in the locations that [`blockReadsOutsideWorkingDirectories`](/docs/third-party/claude-desktop/configuration#blockreadsoutsideworkingdirectories) hides if you set it. Where it does not apply (Windows devices, hosts without the sandbox dependencies), the allowlist does not confine them. There, `blockReadsOutsideWorkingDirectories` hides no files from shell commands, and [only some commands need approval](/docs/third-party/claude-desktop/code-sandbox#reads-outside-the-working-directories).

## Network drives on Windows

Users can attach a mapped network drive (for example, `Z:\`) as a workspace folder through the folder picker. Raw UNC paths (`\\server\share`) are not supported; map the share to a drive letter first.

What the agent can do on the network drive depends on whether the drive was mapped and reachable when the sandbox started:

* **Mapped and reachable at sandbox start:** the sandbox mounts the attached folder alongside local folders. File tools and shell commands both work.
* **Mapped later, or unreachable at sandbox start:** file tools still work, but shell commands cannot reach the drive. Copy the relevant files to a local folder before running a script or build against them.

The sandbox can stay running between sessions. A drive the user maps while the sandbox is already up falls into the second case until the sandbox next restarts. An attached folder below a DFS link is always in the second case.

> [!WARNING]
>
> For tasks, tell users not to attach a network folder that Windows keeps available offline through Offline Files, such as a redirected Documents folder. In that kind of folder, a shell command that the agent runs to rename or save a file can instead delete the file from both the user's computer and the file server. The command can delete the file even if the user never approved deleting files.
>
> Have users work in a folder on the computer's `C:` drive and copy the results to the network folder themselves. To keep users from attaching any network folder, list only local folders in [`allowedWorkspaceFolders`](#workspace-folder-allowlist).
>
> If a file goes missing during a task, look in the same folder for a new file with an unfamiliar name. If no such file shows, turn on **Hidden items** under **View** in File Explorer. The file can hold the missing file's latest contents, and the user can copy it to the original name.

The agent cannot attach a network-drive path on its own. Only the user can attach one, in the folder picker or by clicking **Allow** if Claude Desktop asks whether the agent may access that folder. The rule that only the user can attach a network drive is a security boundary.

On macOS, network mounts under `/Volumes/` are treated as local folders.

## Removable drives on Windows

Users can attach a folder on a removable drive, such as a USB stick or an SD card, and file tools work there. The sandbox does not mount removable drives, so shell commands cannot reach them. Copy the relevant files to a local folder before running a script or build against them.

## WSL

You do not need Windows Subsystem for Linux (WSL) to run Claude Desktop, and there is no installation path inside WSL. Run the Windows app. Its sandbox for tasks uses the operating system's built-in virtualization, which the [readiness check](/docs/third-party/claude-desktop/installation#check-device-readiness) verifies.

To attach files that live inside WSL as a workspace folder, map the distribution's UNC path (`\\wsl$\<distro>` or `\\wsl.localhost\<distro>`) to a drive letter and attach the [mapped drive](#network-drives-on-windows), or copy the files to a local Windows folder.