# Add managed MCP servers
Source: https://claude.com/docs/third-party/claude-desktop/managed-mcp-servers

Deploy remote or local MCP servers to Claude Desktop on 3P, and authenticate with OAuth, a headers helper, or a TLS client certificate.

A managed MCP server is a remote (HTTP or SSE) or local (stdio) connector that you deploy to users' devices. It appears in each user's connector list automatically, and users can't remove it.

> [!NOTE]
>
> For the Microsoft 365, web search, and GitHub servers that ship inside the app, see [Built-in connectors](/docs/third-party/claude-desktop/built-in-connectors).

## Add a server

**1. Create the entry**

Add the server where you manage your configuration:

* **Enterprise Admin Console**: in **Organization settings**, go to the **Connectors** page under **Desktop 3P**. Under **Managed MCP servers**, click **Add > Blank**.
* **[In-app configuration window](/docs/third-party/claude-desktop/in-app-configuration)**: go to **Connectors** and click **Add server**
* **MDM or a bootstrap server**: add an entry to the [`managedMcpServers`](/docs/third-party/claude-desktop/configuration#managedmcpservers) key, as in this example

```json theme={null}
[
  {
    "name": "internal-search",
    "transport": "http",
    "url": "https://mcp.example.corp",
    "oauth": true,
    "toolPolicy": { "search": "allow", "delete_document": "blocked" }
  },
  {
    "name": "ticketing",
    "transport": "http",
    "url": "https://tickets.example.corp/mcp",
    "headersHelper": "/opt/corp/bin/corp-sso-token",
    "headersHelperTtlSec": 900
  }
]
```

The `headersHelper` path in this example is for macOS and Linux. [Short-lived credentials with a headers helper](#short-lived-credentials-with-a-headers-helper) says where to install a helper or a local server's program, and how to write the path for Windows devices.

**2. Set up authentication**

If the server requires authentication, use [OAuth sign-in](/docs/third-party/claude-desktop/mcp-sign-in), a [headers helper](#short-lived-credentials-with-a-headers-helper), or a [TLS client certificate](#tls-client-certificates).

**3. Set tool permissions**

Optionally, set each tool to `allow`, `ask`, or `blocked` in the entry's [`toolPolicy`](/docs/third-party/claude-desktop/configuration#tool-permissions-for-managed-mcp-servers).

In Claude Desktop 19.28495.1 or later, **Test this connection** in the in-app configuration window groups a remote server's tools as **Read-only tools**, **Write/delete tools**, and **Other tools**, as the server marks them. Choosing **allow**, **ask**, or **blocked** beside a group writes a `toolPolicy` row for each tool that the server lists at that time.

With the Enterprise Admin Console and Claude Desktop 20.10192.0 or later, an administrator can copy the server's tools into the console:

1. Save the server's entry in the console, restart Claude Desktop, and sign in to the server if it needs a sign-in.
2. In Claude Desktop, open the server's page under **Plugins** and click **Copy tools**.
3. In the console, on the **Connectors** page under **Desktop 3P**, open the server's entry and paste the tools into the box under **Tool permissions**.
4. Choose a rule for each tool or group of tools, and click **Save changes**.

The console shows the tools that the server had when you copied them, so copy them again after the server's tools change.

**4. Test and deploy**

In the in-app configuration window, click **Test this connection** to see the server's tools or the error that it returns. After you save or deploy the configuration, check in Claude Desktop that the server connects. A remote server that has never connected, for example because it needs a sign-in, can be on the **Plugins** page, under **From your organization**. If it isn't there, look under **Plugins > Your plugins > Show all**.

![In-app configuration window showing a managed MCP server named sentry, with fields for name, tool policy, headers, headers helper script, Streamable HTTP transport, and URL.](https://mintcdn.com/claude-ai/JnLDSb03Rtghdgpj/images/third-party/config-window-managed-mcp.png?fit=max\&auto=format\&n=JnLDSb03Rtghdgpj\&q=85\&s=294cce4e42a951fc5479c36676c3b3b5)

A managed MCP server in the Connectors section of the in-app configuration window.

## Supported MCP servers

You can deploy any MCP server that users' devices can reach over HTTPS, whether it's public or internal. That includes the connectors in the [Claude connector directory](https://claude.com/connectors) that aren't labeled "Made by Anthropic".

Connectors with that label are hosted on Anthropic infrastructure. Apart from [Microsoft 365](/docs/third-party/claude-desktop/connectors-m365-remote), they're available only in standard Claude Desktop.

## Change, rename, or remove a server

In Claude Desktop 20.24353.0 or later, you can add, change, or remove a remote server without a restart. A running app applies the change at its [next check of the configuration](/docs/third-party/claude-desktop/bootstrap#when-configuration-changes-take-effect). The app still asks the user to restart in these cases:

* You add your first server, or remove your last server.
* The server is built in or local (`stdio`), runs a helper script, has the `policy-only` transport, or replaces web search or Web Fetch.
* You set a tool to `ask` or `blocked` or remove that rule, or you add or remove a server that has such a rule.
* You remove a server, or change its `url` or `name`, while `orgPluginSettings` is set or any server has an `ask` or `blocked` rule.
* You change `toolTimeoutSec`, or you also change another setting that needs a restart.

Even before that restart, Claude can't use a managed server's tool that you set to `blocked`. Claude also can't use a server that you removed, unless the server replaces web search or Web Fetch, or you removed your last server and changed another setting at the same time.

To rename a server for users of Claude Desktop 20.24353.0 or later, set `displayName` (**Display name**) in its entry, and leave `name` as it is. Users then keep their sign-ins and their choices for the server's tools. Rules that name the server still use `name`, and earlier versions show `name`.

If you need to change `name` itself, first wait until every user has opened Claude Desktop 20.24353.0 or later once. If you also change the server's `url`, make the second change only after every user has opened Claude Desktop with the first change. Otherwise, the tools that a user turned off or blocked for that server can be available to Claude again.

## Short-lived credentials with a headers helper

To send a token in a request header, use a helper script rather than the entry's `headers`, which are for values that aren't secret. Set these keys on the server's entry:

| Key | Default | What it does |
| - | - | - |
| `headersHelper` | None | Executable that prints the request headers as a flat JSON object to stdout. |
| `headersHelperArgs` | None | List of arguments passed to the helper, one argument per item, in order. Arguments are visible in the app log and to other processes on the device, so don't put secrets in them. An app version that doesn't read this key runs the helper with no arguments. |
| `headersHelperTtlSec` | 300 | Seconds the returned headers stay valid. |
| `headersHelperRefreshBufferSec` | 60 | Seconds before expiry that the helper re-runs. Set it above the helper's typical runtime. |

Install the helper on every device in a folder that only administrators can change, because Claude Desktop runs the helper under each user's operating-system account. Do the same for any script that `headersHelperArgs` names. On Windows, use a folder under `C:\Program Files`, and write the full path with its drive letter, not a variable such as `%ProgramFiles%`.

When one configuration serves Windows devices and macOS or Linux devices, put the Windows path in `headersHelper` and the other paths under `platformOverrides`, where `darwin` means macOS. In JSON, double each backslash in a Windows path:

```json theme={null}
{
  "name": "ticketing",
  "transport": "http",
  "url": "https://tickets.example.corp/mcp",
  "headersHelper": "C:\\Program Files\\Corp\\corp-sso-token.exe",
  "platformOverrides": {
    "darwin": { "headersHelper": "/opt/corp/bin/corp-sso-token" },
    "linux": { "headersHelper": "/opt/corp/bin/corp-sso-token" }
  }
}
```

The [`managedMcpServers` schema](/docs/third-party/claude-desktop/configuration#managedmcpservers) lists the settings that `platformOverrides` accepts. Follow these rules when you use `platformOverrides`:

* **Whole values**: each value under `platformOverrides` replaces the entry's whole value on that operating system, so write a list such as `args` in full
* **Earlier versions**: a Claude Desktop version from before `platformOverrides` uses the entry's own values on every device, so update macOS and Linux devices before you move their paths. The [configuration changelog](/docs/third-party/claude-desktop/configuration-changelog) records when `platformOverrides` became available.
* **Local (`stdio`) entries**: put the Windows values of `command`, `envHelper`, and `args` in the entry and the other systems' values under `platformOverrides`. Install each file that `command`, `envHelper`, and `args` name, and any script that `envHelperArgs` names, in a folder that only administrators can change.

The headers helper follows the [`inferenceCredentialHelper`](/docs/third-party/claude-desktop/credential-helper) execution model, with these differences: a 30-second time limit, no `CLAUDE_HELPER_CONTEXT`, and no prompting for input. The helper applies only to servers provisioned through managed configuration and never replaces the `Authorization` header on `oauth` entries.

Claude Desktop also re-runs the helper when the server answers HTTP 401 or 403, and retries the request once if the headers changed. If the helper fails on an open connection, Claude Desktop keeps the current headers. If the helper fails while the server is connecting, Claude Desktop shows the server as needing authentication.

## Local servers that ask the user questions

In Claude Desktop 20.12914.0 or later, a local (`stdio`) server in `managedMcpServers` can ask the user a question with a form while Claude calls one of its tools. The first such call after the app starts still fails, and Claude is told to make it again. After that, each task, chat, and Code session that uses the server starts a process of its own, so the server's program runs more than once on the device. If a second process quits as it starts, Claude Desktop goes on with the first one, and forms still fail. If a second process would do harm, for example because it uses up a license, set each tool that shows such a form to `blocked` in the entry's `toolPolicy`.

## TLS client certificates

When a remote server in `managedMcpServers` requires a TLS client certificate (mutual TLS), Claude Desktop presents the first matching certificate from the operating system's certificate store.

Have the server reject the TLS handshake or answer HTTP 403 when no certificate is presented. If the server accepts the connection without a certificate, tool calls reach the server without one. **Test this connection** can pass either way, so also check that the server connects under **Plugins > Your plugins > Show all**.

* **Refused connections in the server's log**: Claude Desktop first connects without a certificate each time. It connects again with the certificate if the server rejects the TLS handshake, resets the connection, or answers with HTTP 400, 403, 495, or 496. After any other answer, such as HTTP 401, Claude Desktop doesn't present the certificate.
* **Endpoints that get no certificate**: Claude Desktop presents no certificate to a server that only a plugin declares, or to an authorization server on another host. For either endpoint, put a gateway or reverse proxy that asks for no client certificate in front of it. Authenticate the connection to a plugin's server with headers or OAuth.

## Exchange files with managed servers

In Claude Desktop 19.28495.1 or later, Claude can exchange files with your `http` servers that support it.

* **Uploads**: set [`mcpFileUploadsEnabled`](/docs/third-party/claude-desktop/configuration#mcpfileuploadsenabled) to `true` to let Claude send files from the session's folders, and in a task also files that the user attached
* **Downloads**: set [`mcpFileDownloadsEnabled`](/docs/third-party/claude-desktop/configuration#mcpfiledownloadsenabled) to `true` to let Claude save the files that these servers offer for download

Set these keys in your managed configuration, outside any server's entry. Each key covers all the `http` entries in `managedMcpServers`. Both keys are off by default, and neither works in a [HIPAA-ready](https://support.claude.com/en/articles/13296973-hipaa-ready-enterprise-plans) organization on the [Enterprise Admin Console](/docs/third-party/claude-desktop/admin-console), or in Code sessions on an SSH host. In Code sessions in WSL, both keys require Claude Desktop 20.24353.0 or later.

> [!NOTE]
>
> Some tools return a file inside their result, such as a Google Drive download or a Gmail attachment. Claude saves such a file even where `mcpFileDownloadsEnabled` is off, and asks no separate question about the file. To control these files, set the tool to `ask` or `blocked` in [`toolPolicy`](/docs/third-party/claude-desktop/configuration#tool-permissions-for-managed-mcp-servers).

If a server keeps its files at an `https` address on another host, add that host by its full name to your [egress allowlist](/docs/third-party/claude-desktop/web-tools#set-the-egress-allowlist). Claude's shell commands and Web Fetch can then reach that host too.

### Send files to Gmail, Google Drive, and Microsoft 365

In Claude Desktop 20.10192.0 or later, `mcpFileUploadsEnabled` also lets Claude send files to these servers. If the key is already `true` in your configuration, Claude can do so as soon as a device updates.

| Server in `managedMcpServers` | What Claude can do | Size limit |
| - | - | - |
| Google's Gmail server | Attach files to emails and drafts | 10 MB for each file, and 23 MB for each email |
| Google's Drive server | Upload files | About 7 MB for each file |
| The [remote Microsoft 365 connector](/docs/third-party/claude-desktop/connectors-m365-remote) that Anthropic hosts, or a server that your organization hosts with Anthropic's `sharepoint_upload_file` or `sharepoint_update_file` tool | Save files to OneDrive and SharePoint | 10 MB for each file |

Claude can also send files to Google's servers behind your own gateway, if the gateway passes on the names and descriptions of Google's tools. A user can also upload a file to Google Drive with the **Google Drive** button on the file's card, unless the `toolPolicy` of the server blocks `create_file`.

### Let users add files with @

In Claude Desktop 20.12914.0 or later, set [`mcpFileMentionsEnabled`](/docs/third-party/claude-desktop/configuration#mcpfilementionsenabled) to `true` to let users type @ in a chat or a task and pick a file from their own Google Drive or Box. Each service needs its entry in `managedMcpServers`: Box's own server, or Google's Drive server, also behind your gateway. The key is off by default. In the [Enterprise Admin Console](/docs/third-party/claude-desktop/admin-console), it's **Let members add files with @**, and it has no effect in a [HIPAA-ready](https://support.claude.com/en/articles/13296973-hipaa-ready-enterprise-plans) organization.

What a user types after @ goes to Google Drive or Box before the user sends the message. No file is listed while [`mcpPersistentAlwaysAllowEnabled`](/docs/third-party/claude-desktop/configuration#mcppersistentalwaysallowenabled) is `false`, or where `toolPolicy` sets the server's search tool to `ask` or `blocked`.

### Approvals and size limits for files

In Claude Desktop 19.56994.0 or later, these rules apply to the files that Claude exchanges with a managed server:

* **Approval**: Claude asks the user once before Claude sends the first file to a server, and once before Claude saves the first file that the server offers for download, even in **Auto mode** and bypass permissions mode. After the user approves, the tool's policy and the permission mode decide whether Claude asks before a call.
* **Files outside the session's folders**: in a Code session on the device, Claude can also send a file from outside the session's folders. Claude asks the user about each such file, except in bypass permissions mode. With [`blockReadsOutsideWorkingDirectories`](/docs/third-party/claude-desktop/configuration#blockreadsoutsideworkingdirectories) set to `true`, Claude can't send these files.
* **Duration of an approval**: an approval lasts until the user disconnects the server, or you remove the server's entry or change its `url`. With [`mcpPersistentAlwaysAllowEnabled`](/docs/third-party/claude-desktop/configuration#mcppersistentalwaysallowenabled) set to `false`, an approval lasts only for the session.
* **File size**: each file that Claude sends can be up to 499 MB, or less for [Gmail, Google Drive, and Microsoft 365](#send-files-to-gmail-google-drive-and-microsoft-365). Each file that Claude saves can be up to 500 MB. In Claude Desktop 20.12914.0 or later, Claude can save up to 1,000 files from one call in a Code session, each up to 5 GB and together up to 50 GB.
* **Photos**: in Claude Desktop 20.10192.0 or later, Claude Desktop removes the location and camera details from a JPEG, PNG, WebP, HEIC, or AVIF photo before it sends the photo. Details that Claude Desktop can't read stay in the photo. Photos that Claude uploads to Google Drive keep the location and camera details if the user signed in to Google's own Drive server, and not to a gateway in front of that server. People who can open such a photo in Drive can then see where it was taken.
* **Refused hosts**: if Claude Desktop refuses a file's host, `main.log` in the [logs directory](/docs/third-party/claude-desktop/data-storage#where-data-lives) names that host

Before Claude Desktop 19.56994.0, Claude asks no separate question about files, and the files of one call can total up to 100 MB to send and 25 MB to save.

### Let a scheduled task exchange files

In Claude Desktop 19.56994.0 or later, a scheduled task that runs on its own exchanges no files with a server until its user approves, apart from files [inside a tool's result](#exchange-files-with-managed-servers). Sending and saving each need their own approval. This includes existing tasks, so tell their users before you update.

Find your value of [`mcpScheduledTaskApprovalLifetimeDays`](/docs/third-party/claude-desktop/configuration#mcpscheduledtaskapprovallifetimedays) to see what the user does:

* **Not set**: the user asks Claude, in a task or a local Code session, to exchange a file with that server, and approves. With `mcpPersistentAlwaysAllowEnabled` set to `false`, that approval ends with the session, so runs that nobody attends exchange no files.
* **`1` or more**: the user starts a run of the scheduled task and approves in that run. The approval covers only that scheduled task and lasts for that many days, even where `mcpPersistentAlwaysAllowEnabled` is `false`. Approvals from other sessions don't count.
* **`0`**: no approval counts, so runs that nobody attends exchange no files.

In Claude Desktop 20.10192.0 or later, a user who is at the computer during a run can also allow files in that run, whatever the value of the key. When the user allows a tool's call in the run, and the call sends or returns a file, Claude then asks about the file, unless the approval prompt already showed the file. Without an answer within five minutes, Claude doesn't exchange the file.

A value of `1` or more also lets users save approvals in scheduled tasks [for other connector tools and for deleting files in a folder](/docs/third-party/claude-desktop/configuration#tool-approvals-on-scheduled-tasks).

## Checks of who can read a file or an email

In Claude Desktop 20.24353.0 or later, if `managedMcpServers` has a Google Drive or Gmail server, Claude can check whether people outside your organization can read a Google Drive file or folder, or would get an email, before Claude writes to the file or folder or sends the email. For this check, Claude Desktop reads the item's sharing list in Google Drive, and can list up to ten of the user's own files, without asking the user. Claude Desktop uses only Google Drive tools that Claude can also use without asking. To turn off the check, add `mcp__mcp-registry__audience_information` to [`disabledBuiltinTools`](/docs/third-party/claude-desktop/configuration#disabledbuiltintools). The tool picker of the in-app configuration window and of the Enterprise Admin Console doesn't list that name, so [import your full configuration as JSON](/docs/third-party/claude-desktop/admin-console-migration#start-from-an-existing-configuration-file) with the name added. In the console, the import replaces your configuration, so start from [the current configuration](/docs/third-party/claude-desktop/admin-console-api#read-the-configuration).

## Background jobs in Code sessions

In Claude Desktop 19.28495.1 or later, in a Code session, a tool of a remote server that Claude Desktop connects can run as a background job: Claude ends its turn, and starts a new turn by itself when the job ends.

To turn these jobs off, set `CLAUDE_CODE_DISABLE_MCP_TASKS` to `1` under `env` in Claude Code [managed settings](/docs/third-party/claude-desktop/code#interaction-with-claude-code%E2%80%99s-own-managed-settings). New managed settings can replace Claude Desktop's policy, including the sandbox, so follow [Add a key to Claude Code managed settings](/docs/third-party/claude-desktop/code-managed-settings).

## MCP Apps

Some connectors return [MCP Apps](/docs/connectors/building/mcp-apps/getting-started), interactive widgets that Claude Desktop renders in place of a plain-text tool result. Each widget loads in a sandboxed iframe on `*.claudemcpcontent.com`.

To show widgets, leave [`disableNonessentialServices`](/docs/third-party/claude-desktop/configuration#disablenonessentialservices) unset or `false`, and allow the widget hosts listed in [Firewall rules](/docs/third-party/claude-desktop/firewall) at your perimeter firewall. Setting the key to `true` blocks `*.claudemcpcontent.com`, so the conversation shows an error in place of the widget.

In Claude Desktop 20.10192.0 or later, the widget of a remote managed server can show public websites inside it, such as a map or a video player. This doesn't work in a [HIPAA-ready](https://support.claude.com/en/articles/13296973-hipaa-ready-enterprise-plans) organization on the [Enterprise Admin Console](/docs/third-party/claude-desktop/admin-console). Claude Desktop shows a website there only if the widget names the website's host in full, and [`allowedEgressHosts`](/docs/third-party/claude-desktop/web-tools#set-the-egress-allowlist) covers that host with an entry that isn't an object. While the key is unset, widgets show no websites. Claude's shell commands and Web Fetch can also reach a host that you add for a widget.

In Claude Desktop 20.12914.0 or later, the question that a user sees when a widget sends Claude a message in a chat or a task also offers **Always allow**, as in Code sessions. Claude then acts on that widget's messages without a click from the user, in every chat, task, and Code session that is open. An **Always allow** that the user gave in a Code session before the update then counts in chats and tasks too. To take the choice away, set [`mcpPersistentAlwaysAllowEnabled`](/docs/third-party/claude-desktop/configuration#mcppersistentalwaysallowenabled) or [`mcpWriteToolsAlwaysAllowEnabled`](/docs/third-party/claude-desktop/configuration#mcpwritetoolsalwaysallowenabled) to `false`.

### MCP Apps in Code sessions

In a Code session on the device or in WSL, an MCP server that Claude Code connects itself can also return an MCP App. Claude Desktop shows that widget in a frame that the app serves itself, not on `*.claudemcpcontent.com`. Requires Claude Desktop 19.9903.0 or later.

* **Tool calls**: in Claude Desktop 20.3155.0 or later, the widget can call the tools of its own server, also without a click from the user. Claude Code applies its permission rules, the session's permission mode, and your hooks to each call, so a call that a rule or the mode allows runs without a prompt. To block a tool, or to have Claude Code ask before each call, add a deny or ask [permission rule](https://code.claude.com/docs/en/permissions) for the tool to Claude Code's [managed settings](/docs/third-party/claude-desktop/code#interaction-with-claude-code%E2%80%99s-own-managed-settings). If the device, or the WSL distribution, has no managed settings yet, first read [Add a key to Claude Code managed settings](/docs/third-party/claude-desktop/ssh-access#add-a-key-to-claude-code-managed-settings). Otherwise, the new settings can replace the policy that Claude Desktop supplies to Claude Code, or end WSL sessions. Before Claude Desktop 20.3155.0, the widget can't call tools.
* **Network access**: the widget can load only from public websites that it names and that [`allowedEgressHosts`](/docs/third-party/claude-desktop/web-tools#how-the-egress-allowlist-applies-in-code-sessions) allows, so a widget that needs any other host can stay blank.
* **With `allowedEgressHosts` unset**: the widget loads from no website where [the unset key turns on the sandbox](/docs/third-party/claude-desktop/web-tools#unset-allowlist-in-code-sessions). On a device with only the local configuration file, the widget loads from every public website that it names.
* **With `disableNonessentialServices` set to `true`**: the conversation shows the plain tool result
* **Availability**: Code sessions on an SSH host don't show these widgets. In an organization managed from the [Enterprise Admin Console](/docs/third-party/claude-desktop/admin-console), Claude Desktop doesn't show them if the organization is [HIPAA-ready](https://support.claude.com/en/articles/13296973-hipaa-ready-enterprise-plans).

### MCP Apps from user-added local servers

The widget of a local MCP server that the user added in Claude Desktop, under **Settings > Developer** or as an extension, can call tools. In a Code session on the device or in WSL, that widget can call its own server's tools with no approval prompt, even a tool that the user turned off or set to **Blocked** for Claude.

Claude Desktop refuses the widget's call to a tool that your organization's settings block, for example a tool that you list in [`disabledBuiltinTools`](/docs/third-party/claude-desktop/configuration#disabledbuiltintools) as `mcp__<server>__<tool>`. When the widget calls a tool that your settings set to `ask`, Claude Desktop 20.3155.0 or later asks the user about each call, and refuses the call if the user doesn't allow it within 45 seconds. Earlier versions refuse such a call without asking. Before Claude Desktop 19.28495.1, Claude Desktop also refuses the call to a tool that the user turned off or set to **Blocked**.

## Troubleshoot a managed server

> [!NOTE]
>
> For OAuth errors, see [Troubleshoot sign-in](/docs/third-party/claude-desktop/mcp-sign-in#troubleshoot-sign-in).

* **The server is missing, and the app reports a configuration error**: check that the entry has a `transport`, which every entry other than a built-in server needs. Claude Desktop doesn't read `type`, the field name that a plugin's `.mcp.json` file uses.
* **The connection test reports that redirects are not followed**: put the server's final address in `url`, including any trailing slash. Claude Desktop 20.10192.0 or later follows an HTTP 307 or 308 redirect from a managed server if all that it changes is a slash at the end of the address, and follows no other redirect from an `http` server. Earlier versions follow no redirect from a managed server. No version follows a redirect from the server's authorization server on metadata and token requests.
* **A user's local server shows "Replaced by organization’s server"**: the user's server has the same or a similar name as your server, so Claude Desktop doesn't start the user's server. To use both, the user renames their server in the file that **Edit config** opens.