# Deploy Claude Desktop on 3P with Amazon Bedrock Mantle
Source: https://claude.com/docs/third-party/claude-desktop/mantle

Configure Claude Desktop on 3P to use Claude models through Amazon Bedrock Mantle's Anthropic-native API surface

Amazon Bedrock Mantle is Amazon Bedrock's Anthropic-native API surface. Unlike the standard [Amazon Bedrock provider](/docs/third-party/claude-desktop/bedrock), Mantle speaks the Anthropic Messages API directly and authenticates with a bearer token rather than the AWS SigV4 credential chain, so no AWS CLI, named profile, or IAM Identity Center setup is needed on the device.

## Choose an authentication approach

Mantle supports a bearer token only. There is no in-app AWS sign-in or named-profile support for this provider; if you need per-user IAM Identity Center authentication, use the standard [Amazon Bedrock provider](/docs/third-party/claude-desktop/bedrock) instead.

| Scenario | Use | Notes |
| - | - | - |
| Any Mantle deployment | [Bearer token](#bearer-token) (`inferenceBedrockBearerToken`) | A long-lived token distributed in the managed profile. |
| Token must not be stored statically | [Credential helper](/docs/third-party/claude-desktop/configuration#inferencecredentialhelper) (`inferenceCredentialHelper`) | An executable that prints the bearer token to stdout at runtime. |

## Set up AWS

1. Enable Claude models in your AWS account, as the first step of [Set up AWS](/docs/third-party/claude-desktop/bedrock#set-up-aws) on the Amazon Bedrock page describes. Skip the IAM Identity Center steps on that page.
2. In the Amazon Bedrock console for that account, go to [**API keys**](https://console.aws.amazon.com/bedrock/home#/api-keys) and generate a key. This Amazon Bedrock API key is your Mantle bearer token. To choose between a long-term and a short-term key, see [API keys](https://docs.aws.amazon.com/bedrock/latest/userguide/api-keys.html) in the AWS documentation.

## Prepare devices

### Bearer token

No per-device preparation is required. Place the Mantle bearer token in the managed configuration as `inferenceBedrockBearerToken`.

The app reaches `bedrock-mantle.<region>.api.aws` (or the host in `inferenceBedrockBaseUrl` if you set one). This host is included automatically in the **Egress** section of the in-app configuration window. The `.api.aws` zone has no FIPS endpoint variant.

## Configure the app

1. On an evaluation device, open the [in-app configuration window](/docs/third-party/claude-desktop/in-app-configuration#open-the-configuration-window) (**Developer > Configure Third-Party Inference…**).
2. In the **Connection** section, set **Inference provider** to **Bedrock Mantle**.
3. In the credentials card, fill in the [connection fields](#connection-fields).
4. Under **Models**, add at least one **Model list** entry. Mantle has no model-list endpoint, so model discovery is not available and `inferenceModels` is required.
5. Click **Export** to produce a `.mobileconfig` (macOS) or `.reg` (Windows) file, and [deploy the file with MDM](/docs/third-party/claude-desktop/mdm).

### Connection fields

Enter the values for the authentication approach that you chose:

| Field | Value |
| - | - |
| Credential kind | **Static API key**, or **Helper script** for a [credential helper](/docs/third-party/claude-desktop/configuration#inferencecredentialhelper) |
| AWS region | for example, `us-east-1` |
| AWS bearer token | when **Credential kind** is **Static API key**, enter your Mantle bearer token |
| Bedrock base URL | *optional* |

If you set **Bedrock base URL**, provide the full SDK base URL including the `/anthropic` path (for example `https://bedrock-mantle.us-east-1.api.aws/anthropic`); it replaces the default `bedrock-mantle.<region>.api.aws/anthropic` endpoint.

### Configuration keys

Mantle reuses the `inferenceBedrock*` key names. Only `inferenceBedrockRegion`, `inferenceBedrockBearerToken`, and `inferenceBedrockBaseUrl` apply; the other keys below (`inferenceBedrockProfile`, `inferenceBedrockSso*`, `inferenceBedrockAwsDir`, `inferenceBedrockAwsCliPath`, `inferenceBedrockServiceTier`) are ignored for this provider.

[Entry labels](/docs/third-party/claude-desktop/configuration#entry-labels) says what each label means.

#### `inferenceBedrockRegion`

stringSince 1.2581.0

**AWS region.** AWS region for the Bedrock runtime endpoint.

***

#### `inferenceBedrockBaseUrl`

string

Consent required (A value that a bootstrap server delivers applies only after the user approves it, unless machine-scoped device management set that server's address. The trustBootstrapDelivery key overrides that default. A value set in an MDM profile, the local configuration file or the Enterprise Admin Console needs no approval.)

Origin-pinned (A URL that a bootstrap server delivers must share the origin of bootstrapUrl, or Claude Desktop drops it. The limit is lifted when bootstrapOidc is set, and it does not apply to a value set in an MDM profile, the local configuration file or the Enterprise Admin Console.)

Since 1.2581.0

**Bedrock base URL.** For VPC endpoints or gateway proxies. Enter https\:// and the host, plus any path it needs. Amazon’s Bedrock Mantle hosts need /anthropic.

***

#### `inferenceBedrockServiceTier`

enumSince 1.5186.0

**Bedrock service tier.** Sent as the X-Amzn-Bedrock-Service-Tier header. Leave unset for on-demand.

One of: `flex`, `priority`

***

#### `inferenceBedrockBearerToken`

stringSince 1.2581.0

**AWS bearer token.** Static bearer token for inference. For providers that support profile or helper-script credentials, prefer those.

***

#### `inferenceBedrockSsoStartUrl`

string

Consent required (A value that a bootstrap server delivers applies only after the user approves it, unless machine-scoped device management set that server's address. The trustBootstrapDelivery key overrides that default. A value set in an MDM profile, the local configuration file or the Enterprise Admin Console needs no approval.)

Since 1.6259.0

**AWS SSO start URL.** Enables in-app AWS sign-in (no AWS CLI needed). Set with the three SSO fields below.

***

#### `inferenceBedrockSsoRegion`

string

Consent required (A value that a bootstrap server delivers applies only after the user approves it, unless machine-scoped device management set that server's address. The trustBootstrapDelivery key overrides that default. A value set in an MDM profile, the local configuration file or the Enterprise Admin Console needs no approval.)

Since 1.6259.0

**AWS SSO region.** IAM Identity Center home region.

***

#### `inferenceBedrockSsoAccountId`

string

Consent required (A value that a bootstrap server delivers applies only after the user approves it, unless machine-scoped device management set that server's address. The trustBootstrapDelivery key overrides that default. A value set in an MDM profile, the local configuration file or the Enterprise Admin Console needs no approval.)

Since 1.6259.0

**AWS SSO account ID.** 12-digit AWS account ID assigned to users in IAM Identity Center.

***

#### `inferenceBedrockSsoRoleName`

string

Consent required (A value that a bootstrap server delivers applies only after the user approves it, unless machine-scoped device management set that server's address. The trustBootstrapDelivery key overrides that default. A value set in an MDM profile, the local configuration file or the Enterprise Admin Console needs no approval.)

Since 1.6259.0

**AWS SSO role name.** IAM Identity Center permission set that lets users run Claude in the account above.

> [accordion] More detail
>
> The permission set needs:
>
> * **Bedrock:** `bedrock:InvokeModel*`
> * **Claude Platform on AWS:** `aws-external-anthropic:CreateInference`, `sts:GetWebIdentityToken` and `sts:TagGetWebIdentityToken`
>
> Code sessions over SSH to a Linux or macOS host sign in with an AWS profile of the host's that uses this account and role. Each user sets one up there with `aws configure sso --use-device-code`, which needs no browser on the host.

***

#### `inferenceBedrockProfile`

string

Consent required (A value that a bootstrap server delivers applies only after the user approves it, unless machine-scoped device management set that server's address. The trustBootstrapDelivery key overrides that default. A value set in an MDM profile, the local configuration file or the Enterprise Admin Console needs no approval.)

Since 1.2581.0

**AWS profile name.** AWS named profile to use for inference credentials.

> [accordion] More detail
>
> Code sessions over SSH to a Linux or macOS host sign in with that host's profile of this name.
>
> * **Set up:** each user needs the profile on each host.
> * **Permissions:** give it inference access only. Claude's `aws` commands there use it too.
> * **Launcher:** with `claudeCodeProcessWrapperEnabled` on, a host's launcher leads.
> * **Unset, or files outside the home:** see `inferenceBedrockAwsDir`.

***

#### `inferenceBedrockAwsDir`

string

Consent required (A value that a bootstrap server delivers applies only after the user approves it, unless machine-scoped device management set that server's address. The trustBootstrapDelivery key overrides that default. A value set in an MDM profile, the local configuration file or the Enterprise Admin Console needs no approval.)

Since 1.2581.0

**AWS config directory.** Folder with AWS config/credentials. Defaults to \~/.aws when no bearer token is set.

> [accordion] More detail
>
> Code sessions over SSH read the AWS files from the same folder under the user's home folder on the host. If it is not inside the home folder on this computer, they need a launcher. With `inferenceBedrockProfile` unset, the `default` profile is used, but never from `~/.aws`: there a launcher is needed too. Use regular files, not links, in a folder of their own. Keep a `credential_process` program where the user cannot write.

***

#### `inferenceBedrockAwsCliPath`

string

Consent required (A value that a bootstrap server delivers applies only after the user approves it, unless machine-scoped device management set that server's address. The trustBootstrapDelivery key overrides that default. A value set in an MDM profile, the local configuration file or the Enterprise Admin Console needs no approval.)

Since 1.13576.0

**AWS CLI path.** Absolute path to the aws executable. Leave unset to find it on PATH.

***

As with the standard Amazon Bedrock provider, server-side Web Search is not supported.

### Keep Auto mode working after the built-in safety check ends

In [**Auto mode**](/docs/third-party/claude-desktop/configuration#automodeenabled), a safety check reviews Claude's actions and blocks the ones it judges risky. Sessions ask your model provider for the review. Each request that asks for the review describes the session to the provider, with details such as folder paths and a user name.

Claude Code, which runs Claude Desktop's sessions, has a built-in safety check that reviews actions when your provider doesn't. The built-in safety check ends on February 16, 2027, at 10 AM Pacific Time (18:00 UTC), for all organizations. In announcements about this change, "client-side checks" means the built-in safety check, and "server-side checks" means the provider's review.

After the built-in safety check ends, sessions that get the provider's review work as before. An action that needs a review and doesn't get one [waits for a user's approval or doesn't run](/docs/third-party/claude-desktop/gateway-auto-mode#what-users-see-after-the-built-in-safety-check-ends). To keep Auto mode working, do the following before the check ends:

1. **Confirm that your provider reviews actions.** For each model that your users can select, follow [Test Auto mode checks on one device](/docs/third-party/claude-desktop/gateway-auto-mode#test-auto-mode-checks-on-one-device), starting at the step **Start a Code session in Auto mode**. Skip any instruction about the **Server-side Auto mode checks** setting, which has no effect with this provider. The test passes when the diagnostic report shows a `verdict` line and doesn't show a `no_verdict` line.

   Where the [results table](/docs/third-party/claude-desktop/gateway-auto-mode#auto-mode-check-results-in-the-diagnostic-report) tells you to check a gateway, check the proxy that you set with a base URL key, if you use one.

2. **Update Claude Desktop to 19.9903.1 or later on every device.** After the check ends, turns in Auto mode can fail on earlier versions. If you install Claude Code on SSH hosts yourself, [update those hosts first](/docs/third-party/claude-desktop/ssh-remote-sessions#install-new-versions-before-devices-update).

If, by the time the built-in safety check ends, your provider doesn't review actions for a model that your users need, turn off **Allow Auto mode** ([`autoModeEnabled`](/docs/third-party/claude-desktop/configuration#automodeenabled)). This removes Auto mode from the Claude tab and the Code tab once each user [quits and reopens Claude Desktop](/docs/third-party/claude-desktop/configuration-format#when-a-configuration-change-on-a-device-takes-effect).

After the built-in safety check ends, sessions ask your provider for the review even if the `CLAUDE_CODE_AUTO_MODE_SERVER` variable is `0`. If you rely on that variable to stop Code sessions from sending session details to your provider, turn off **Allow Auto mode** before the check ends.

### Review of shell commands in Manual mode

In Claude Desktop 19.39161.1 or later, a session in the Claude tab in **Manual** mode asks your inference provider to review Claude's shell commands and the sub-agents that Claude starts, even where [`autoModeEnabled`](/docs/third-party/claude-desktop/configuration#automodeenabled) is `false`. That includes a scheduled task's runs, and a chat where [advanced file analysis](/docs/third-party/claude-desktop/chat#advanced-file-analysis) is on. No Claude Desktop setting turns this review off.

* **What the provider receives**: each request of such a session describes the session, with details such as folder paths and a user name.
* **If the review flags a command**: the command doesn't run, and Claude doesn't ask the user.
* **If a command gets no verdict**: your [`builtinToolPolicy`](/docs/third-party/claude-desktop/configuration#builtintoolpolicy) decides. By default, the command runs, but Claude can refuse it if the request's content prevented the review, for example because the request was too long. With `Bash` set to `"ask"`, Claude asks the user first.
* **If you send requests through your own proxy**: have the proxy pass each request through unchanged. If the proxy refuses requests that ask for the review, turns in the Claude tab can fail.

On an earlier model, Claude's main conversation doesn't ask for the review and sends no session details for it, so your `builtinToolPolicy` decides on every command. The earlier models are the Claude 3 models (including 3.5 and 3.7), Claude Opus 4 and 4.1, and Claude Sonnet 4 and 4.5.

## What users experience

On first launch, the app shows a welcome screen, and the user clicks its button to continue. Users are never prompted to sign in; re-authentication happens only when you rotate the bearer token in the managed profile.

## Troubleshoot

To check each key's value and whether the provider settings are valid, see [Verifying the deployment](/docs/third-party/claude-desktop/installation#verifying-the-deployment). To find out why the app doesn't enter 3P mode, see [Troubleshoot installation and setup](/docs/third-party/claude-desktop/installation-troubleshooting#the-app-shows-the-claude-ai-sign-in-screen). Application log locations are listed in [User identity and local data](/docs/third-party/claude-desktop/data-storage#where-data-lives).