# Set up sign-in for managed MCP servers
Source: https://claude.com/docs/third-party/claude-desktop/mcp-sign-in

Decide whether a managed MCP server needs an OAuth client that you register and whether it also needs that client's secret, fill in the OAuth fields, and read the sign-in error messages.

For a remote [managed MCP server](/docs/third-party/claude-desktop/managed-mcp-servers) that uses OAuth, Claude Desktop signs each user in through the browser: the user clicks **Add** or **Connect**, signs in to the server's identity provider (the OAuth service its vendor runs, for example Google or Box), and Claude Desktop stores the resulting token encrypted on the device. What you configure depends on that identity provider. Some register Claude Desktop as a client automatically, some require an OAuth client that you register, and some also require that client's secret.

This page is for administrators who add servers on the **Connectors** page of the [Enterprise Admin Console](/docs/third-party/claude-desktop/admin-console). The [in-app configuration window](/docs/third-party/claude-desktop/in-app-configuration) has the same fields, and in an MDM or bootstrap configuration they are the `oauth` keys of a [`managedMcpServers`](/docs/third-party/claude-desktop/configuration#managedmcpservers) entry. For those keys and the redirect URI, see [OAuth sign-in](#oauth-sign-in).

## Choose the OAuth setting

In the Enterprise Admin Console ([claude.ai](https://claude.ai) → **Organization settings**), open the **Connectors** page under **Desktop 3P**. Each remote entry under **Managed MCP servers** has an **OAuth** menu. Choose the setting that matches what the server's identity provider requires.

| If the identity provider | **OAuth** setting | What you register at the identity provider | Fields to fill in |
| - | - | - | - |
| Supports dynamic client registration | **Auto-register (dynamic client registration)** | Nothing. Claude Desktop registers itself as a client on each device when the user first signs in | None |
| Requires an OAuth client that you register (no dynamic client registration) | **Bring your own client** | A public OAuth client (native or desktop application type) with redirect URI `http://127.0.0.1:53280/callback` and no secret | **Client ID** |
| Requires a registered client and rejects token requests that don't carry the client secret | **Bring your own client** | An OAuth client with redirect URI `http://127.0.0.1:53280/callback`, plus its client secret | **Client ID**, **Authorization server**, and the secret in **Client secret** or **Client secret helper script** |

Leave the **OAuth** menu set to **None** for a server that needs no sign-in or that authenticates with request headers. The menu also lists **Anthropic-hosted client identity (requires Claude.ai sign-in)**, which this page doesn't cover.

Choose **Bring your own client** when the identity provider's documentation has you create an OAuth app, client, or integration and copy its client ID. You also need the secret when that client comes with one and the identity provider offers no public or PKCE-only client type. Otherwise start with **Auto-register (dynamic client registration)**. Single-tenant Microsoft Entra apps and identity providers that publish no discovery document need the extra fields listed under [OAuth fields](#oauth-fields).

Test each server yourself before you announce it: sign in to Claude Desktop as a member of the organization, and [sign in to the server](#how-oauth-sign-in-works). The Enterprise Admin Console has no connection test for MCP servers. If the setting doesn't match the server, the sign-in fails as described under [Troubleshoot sign-in](#troubleshoot-sign-in).

## Where the client secret goes

Add a client secret only when the identity provider refuses sign-in without one. The console stores a value in **Client secret** only for a Google OAuth client of the **Desktop app** type. For the console to store the value, the value must begin with `GOCSPX-`, **Authorization server** must be exactly `["https://accounts.google.com"]`, and **Tenant ID** must be empty. Google doesn't treat a Desktop-app client secret as confidential, so the console accepts it. A Google **Web application** client's secret has the same `GOCSPX-` prefix but is confidential, so always create a **Desktop app** client.

For every other identity provider the secret stays on the device. On every device, install a script that prints the secret, and enter the script's full path in the **Client secret helper script** field:

* **Where to install the script**: in a folder that only administrators can change
* **What the script prints**: exactly one JSON object, `{"clientSecret": "…"}`, on stdout. The script must exit with code `0` within 30 seconds.
* **When the script runs**: Claude Desktop runs the script each time the server connects or refreshes its sign-in in the background

The console stores only the path, so distribute the script through your device management, as described under [Keep secrets out of the console](/docs/third-party/claude-desktop/admin-console#keep-secrets-out-of-the-console). [Connect to Box](/docs/third-party/claude-desktop/connectors-box) has a minimal script for macOS and for Windows, and shows how to set up a fleet that has both. A configuration delivered by MDM or a bootstrap server can instead carry any identity provider's secret inline in `oauth.clientSecret`.

**Authorization server** is required whenever **Client secret** or **Client secret helper script** is set. Claude Desktop sends the secret only to the token endpoint of the issuer you name there, so a misconfigured or compromised MCP server can't redirect the token exchange, and the secret, to another server.

## OAuth fields

These fields appear when **OAuth** is set to **Bring your own client**. The [`managedMcpServers` reference](/docs/third-party/claude-desktop/configuration#managedmcpservers) lists every `oauth` key.

| Field | When to set | What to enter |
| - | - | - |
| **Client ID** | You registered a client at the identity provider | The client ID from that registration |
| **Client secret** | The identity provider requires the secret and the client is a Google Desktop-app client | The secret, beginning `GOCSPX-` |
| **Client secret helper script** | The identity provider requires the secret (any identity provider) | The full path of the script on the device. Set this or **Client secret**, not both; in a configuration file that sets both, the script wins |
| **Authorization server** | Required with a secret, a secret helper script, or **Auto-connect with your identity provider**. Also required, as a single entry, with **Omit resource parameter** or **Auto-connect**, unless you set **Tenant ID**, or both **Authorization URL** and **Token URL**. Optional otherwise, to pin sign-in to a known issuer | A JSON array holding the authorization server's `issuer` value exactly as its metadata states it, for example `["https://accounts.google.com"]` (no trailing slash) or `["https://api.box.com"]` |
| **Authorization URL** and **Token URL** | The identity provider publishes no discovery document | Both HTTPS endpoints, always as a pair. Hidden when **Tenant ID** or **Authorization server** is set |
| **Tenant ID** | The client is a single-tenant Microsoft Entra app. For a GCC High or DoD tenant, leave **Tenant ID** empty and enter the tenant's issuer, `["https://login.microsoftonline.us/<tenant-id>/v2.0"]`, in **Authorization server** | Your Directory (tenant) ID. Requires **Scope** |
| **Scope** | Required with **Tenant ID**, **Omit resource parameter**, or either **Auto-connect** switch. Optional otherwise | Space-separated scopes for the authorize request. Leave empty to request the scopes the server advertises |
| **Omit resource parameter** | Sign-in fails because the identity provider rejects the OAuth `resource` parameter, for example with Microsoft Entra error `AADSTS9010010` | Set **Omit resource parameter** to **On**, and fill in the fields it requires as described under [Omit the resource parameter](#omit-the-resource-parameter) |
| **Sign-in flow** | Shown after you enter **Tenant ID**. Set it when your devices have the [OS identity broker](/docs/third-party/claude-desktop/entra-broker) | **OS identity broker (WAM / Company Portal)**. The default is **System browser** |
| **Auto-connect** and **Auto-connect with your identity provider** | Users should get a connection to the server without a click | Turn on one of the switches, and fill in the fields it requires as described under [Connect users without a click](#connect-users-without-a-click) |
| **Callback host** and **Callback port** | The redirect URI you registered uses `localhost` or a port other than `53280` | The host and port from that registration. Microsoft Entra ID accepts any loopback port, so leave both empty for Entra |
| **Additional redirect referrer hosts** | The identity provider completes sign-in from a host other than the one in its authorization URL, and `main.log` names a rejected referrer host | That hostname. Separate several with spaces |

### Omit the resource parameter

Set **Omit resource parameter** to **On** only if the identity provider rejects the OAuth [`resource` parameter](#how-oauth-sign-in-works) that Claude Desktop sends at sign-in, for example with Microsoft Entra error `AADSTS9010010`. Claude Desktop then sends no `resource` parameter for that server. Set **OAuth** to **Bring your own client** to see the setting. In an MDM or bootstrap configuration, set `oauth.omitResource` to `true`.

In Claude Desktop 20.24353.0 or later, you can leave the setting unset for Microsoft's servers at `api.fabric.microsoft.com`, at `mcp.management.azure.com`, and at `mcp.dev.azure.com` with your organization's path. Claude Desktop omits the parameter for these servers by itself if the entry meets the requirements in this section. With the setting **Off** (`false`), Claude Desktop sends the parameter, and Microsoft Entra ID refuses the sign-in.

With Microsoft Entra ID, you can also fix `AADSTS9010010` by adding to the API's Application ID URIs the URL that Claude Desktop sends, unless that URL ends in a slash. Microsoft Entra ID doesn't accept a URI that ends in a slash. Claude Desktop sends the `resource` field of the server's [protected-resource metadata](#how-oauth-sign-in-works), and adds a trailing slash if the field is only an origin. Compare the two fixes:

* **Register the URL**: follow [Microsoft Entra ID rejects the resource value](/docs/connectors/building/troubleshooting#microsoft-entra-id-rejects-the-resource-value). You need permission to edit the API's app registration. For a URL on a domain that your tenant hasn't verified, such as a vendor's hostname, the steps move every app that uses the API to v2.0 tokens, unless you use an alternative listed there. Microsoft Entra ID still refuses a token if a requested API scope belongs to a different app registration.
* **Omit the parameter**: nothing changes in Microsoft Entra ID. The token is for the API that the **Scope** field names.

With the setting **On**, the entry also needs all of the following:

* **Client ID**
* **Scope** with at least one scope besides `openid`, `profile`, `email`, `address`, `phone`, and `offline_access`
* **Tenant ID**, a single **Authorization server** entry, or **Authorization URL** and **Token URL** with **Authorization server** empty

If the entry fails any of these requirements, Claude Desktop doesn't load the entry. The server then doesn't appear in Claude Desktop, and `main.log` records `managedMcpServers entry "<name>" dropped` with the reason.

> [!WARNING]
>
> When Claude Desktop omits the parameter, it names the API that the token is for only through **Scope**, and doesn't check that the scope belongs to this server. Enter a scope of this server's API. If you enter a scope of another API, an identity provider such as Microsoft Entra ID can issue a token for that API, and Claude Desktop sends that token to this server.

For Microsoft Entra ID, write the scope in full. That is the Application ID URI shown under **Expose an API** on the app registration that represents the server's API, a slash, and the scope name, for example `api://<api-app-id>/<scope-name> offline_access`. Microsoft Entra ID treats a scope with no such prefix as a [Microsoft Graph scope](https://learn.microsoft.com/en-us/entra/identity-platform/scopes-oidc), so the server could receive a token for Microsoft Graph.

If you set **Omit resource parameter** to **On**, check that a device applies the setting:

1. In Claude Desktop, on a device where the server isn't connected yet, go to **Plugins** and click **Add** next to the server under **From your organization**.
2. When sign-in opens in the system browser, check that the `opening authorize URL` line of `main.log`, in the [logs directory](/docs/third-party/claude-desktop/data-storage#where-data-lives), records `resourceParameter: 'not sent: oauth.omitResource is true for this server'`.

If the line records another value or has no `resourceParameter`, the device isn't applying the setting. Restart Claude Desktop so that it picks up the [configuration update](/docs/third-party/claude-desktop/admin-console#configuration-updates), and check its version against the release that the [configuration changelog](/docs/third-party/claude-desktop/configuration-changelog) lists for `omitResource`.

## Connect users without a click

In Claude Desktop 20.10192.0 or later, Claude Desktop can sign a user in to a managed server that you set to **Bring your own client**, without a click from the user. Two switches in the server's OAuth settings do this. Both are off until you turn them on:

| Switch | Key | How the user is signed in |
| - | - | - |
| **Auto-connect** | `oauth.autoConnect` | [With the user's Windows account](#connect-users-with-their-windows-account) |
| **Auto-connect with your identity provider** | `oauth.enterpriseManaged` | [By the identity provider at which the user signs in to Claude Desktop](#connect-users-through-your-identity-provider) |

These points apply to both switches:

* **If the sign-in doesn't work**: the user signs in to the server with a click, as for any other server. `main.log` records `auto-connect: not connected` or `auto-connect: left for Connect`, with the reason under `why`.
* **Which account**: Claude Desktop keeps the sign-in only if the account has the user name or email address of the person who is signed in to Claude Desktop. **Auto-connect** [skips this check](#connect-users-with-their-windows-account) where Claude Desktop doesn't know who the user is, for example because your organization uses an API key, a credential helper, or AWS sign-in for the model provider.
* **After a disconnect**: Claude Desktop doesn't sign the user in to a server that the user disconnected or switched off.
* **Earlier versions**: Claude Desktop versions before 20.10192.0 ignore both keys, and users sign in with a click.

### Connect users with their Windows account

Turn on the **Auto-connect** switch if your identity provider can sign a user in with no prompt on a Windows device. On macOS and Linux, users still sign in with a click.

The entry also needs all of the following. Otherwise, Claude Desktop doesn't load the entry:

* **Client ID**
* **Tenant ID**, a single **Authorization server** entry, or **Authorization URL** and **Token URL**
* **Scope**. Unless the sign-in flow is the OS identity broker, the scope must include `openid`. If your identity provider sends the user name or email address only with `profile` or `email`, include that scope too.

What else to set up depends on your identity provider:

* **Microsoft Entra ID**: set **Sign-in flow** to the [OS identity broker](/docs/third-party/claude-desktop/entra-broker), with your tenant's ID in **Tenant ID**. Claude Desktop signs in with the work account that the user added to Windows.
* **AD FS**: enter the address that ends in `/adfs` in **Authorization server**, or fill in **Authorization URL** and **Token URL**. Then have AD FS accept the Windows sign-in:
  * **On each device**: put the address of your federation service, such as `https://adfs.example.com`, in the Local intranet zone with the Group Policy setting **Site to Zone Assignment List**
  * **On the AD FS server**: in PowerShell, run `Set-AdfsProperties -WIASupportedUserAgents ((Get-AdfsProperties).WIASupportedUserAgents + "Windows NT 10.0")`. This command also lets other browsers on Windows 10 and Windows 11 sign in with the Windows account.
* **Another identity provider that accepts the Windows sign-in**: put its address in the Local intranet zone too. If the identity provider sends the sign-in on to another host, add that host to **Additional redirect referrer hosts**.

Claude Desktop tries the sign-in when the app starts, and again when an access token expires with no refresh token. After a try that fails, Claude Desktop waits before it tries again, for up to four hours. Your identity provider's log can show a declined try as a failed sign-in.

If users sign in neither with a Claude account nor to a [bootstrap server](/docs/third-party/claude-desktop/bootstrap), and your organization uses an API key, a credential helper, AWS sign-in, an AWS profile, gcloud sign-in, or a Google credentials file for the model provider, Claude Desktop doesn't know who the user is. It then accepts the Windows account without comparing names. If several people have used Claude Desktop under that Windows account, Claude Desktop doesn't try the sign-in.

### Connect users through your identity provider

Turn on the **Auto-connect with your identity provider** switch if your identity provider and the server's authorization server both support MCP's Enterprise-Managed Authorization, which Okta calls Cross App Access. Claude Desktop asks your identity provider for a signed statement of who the user is, and exchanges the statement for an access token at the server's authorization server.

1. At the connector's service, register an OAuth client. In the server's entry, fill in **Client ID**, a single **Authorization server** entry, and **Scope** with at least one scope of the service's API. Leave **Tenant ID** empty. Claude Desktop doesn't load an entry that misses one of these.
2. Have users sign in to Claude Desktop in one of these ways, with `openid`, `profile`, `email`, and `offline_access` in `scopes`:
   * **With [`inferenceIdpOidc`](/docs/third-party/claude-desktop/configuration#inferenceidpoidc)**: set `bearerTokenType` to `access_token`. Your gateway then gets the user's access token in place of the ID token, so prepare the gateway first.
   * **With [`bootstrapOidc`](/docs/third-party/claude-desktop/configuration#bootstrapoidc)**: use a `clientId` of its own, not the one in `inferenceIdpOidc`
3. Once every device has the settings from step 2, at your identity provider, let the client from step 2 request access to the connector's service without a client secret. In Okta, register that client as an AI agent with **Client ID only**.

Each access token needs a new statement from your identity provider. In Claude Desktop 20.24353.0 or later, Claude Desktop moves a user who already signed in to the server with a click to the account that your identity provider names, which can be a different account. Claude Desktop tries the move after the user starts the app, signs in to the app, or opens the list of connectors, unless the server is in use. If the move doesn't work, the user stays connected with their own account, and Claude Desktop offers **Reconnect**. If you turn the switch off again, the user goes back to their own account when the access token expires or the app restarts.

In earlier versions, such a user keeps their own sign-in while it lasts. To change to the identity provider's sign-in, the user clicks **Disconnect** and then **Connect** on the server's page. Claude Desktop then asks your identity provider first, and opens the browser only if that sign-in doesn't work.

## Settings for common servers

Add each server in this table with **Add → Blank**, the **Streamable HTTP** transport, and the values shown.

| Server | URL | **OAuth** setting | What you register |
| - | - | - | - |
| Linear | `https://mcp.linear.app/mcp` | **Auto-register (dynamic client registration)** | Nothing |
| Notion | `https://mcp.notion.com/mcp` | **Auto-register (dynamic client registration)** | Nothing |
| Sentry | `https://mcp.sentry.dev/mcp` | **Auto-register (dynamic client registration)** | Nothing |

## OAuth sign-in

Claude Desktop receives each managed server's sign-in on this redirect URI by default. Register it on your OAuth client, or allow it on your authorization server if clients register themselves:

```text theme={null}
http://127.0.0.1:53280/callback
```

If your identity provider accepts any loopback port, `http://127.0.0.1/callback` also matches. [Gateway single sign-on](/docs/third-party/claude-desktop/gateway-sso#set-up-single-sign-on) and [bootstrap sign-in](/docs/third-party/claude-desktop/bootstrap#provider-notes) register their own loopback redirect URI.

In Claude Desktop 20.24353.0 or later, if port `53280` is in use or Windows reserves it, Claude Desktop registers its own client with another port. So if clients register themselves, have your authorization server allow any port of `127.0.0.1`.

In an MDM or bootstrap configuration, set these keys on the server's entry:

* **To register automatically**: set `"oauth": true`. Claude Desktop registers its own public client through dynamic client registration and lists one redirect URI for the client, normally `http://127.0.0.1:53280/callback`. An `http` or `sse` entry with no `oauth`, no `headersHelper`, and no `Authorization` header is treated as `"oauth": true` when its server asks for authentication.
* **To use your own client**: set `oauth.clientId`. If its redirect URI uses `localhost` or another port, also set `oauth.callbackHost` or `oauth.callbackPort`.
* **To name the authorization server**: with `oauth.clientId`, set one of `oauth.tenantId` plus `oauth.scope` (Microsoft Entra ID), a single `oauth.authorizationServer` entry, or `oauth.authorizationUrl` plus `oauth.tokenUrl`. With several `oauth.authorizationServer` entries, the discovered server must match one of them.
* **To use the [OS identity broker](/docs/third-party/claude-desktop/entra-broker) for Microsoft Entra ID**: set `oauth.authFlow` to `broker`, with `tenantId`, `clientId`, and `scope`. Keep the redirect URI registered, because a device without the broker falls back to the browser. This setting works with commercial and Microsoft 365 GCC tenants only. For a GCC High or DoD tenant, see [GCC High and DoD tenants](/docs/third-party/claude-desktop/entra-broker#gcc-high-and-dod-tenants).

### How OAuth sign-in works

A server with a stored token connects at launch. Otherwise, the user goes to **Plugins**, clicks **Add** next to the server under **From your organization**, and has 30 minutes to sign in through the browser. Before Claude Desktop 20.3155.0, the user clicks **Connect** under **Plugins > Your plugins > Show all** and has 120 seconds. No browser window opens before that click. You can also [connect users without a click](#connect-users-without-a-click). A sign-in that you start from a test in the [in-app configuration window](/docs/third-party/claude-desktop/in-app-configuration) has to finish within 120 seconds in every version. Sign-in uses PKCE (`S256`), a `state` value, and a loopback listener that closes when sign-in completes or fails.

If you run the MCP server or a gateway in front of it, ensure that:

* **Unauthenticated requests get HTTP `401`.** A redirect to a sign-in page doesn't start sign-in.
* **The protected-resource metadata matches the server.** Claude Desktop reads it from the `resource_metadata` URL in the `WWW-Authenticate` header, or from `/.well-known/oauth-protected-resource`. Its `resource`, which Claude Desktop sends as the OAuth `resource` parameter, must be the server URL or a parent path on the same origin.
* **The protected-resource metadata lists your authorization server first.** If the MCP server publishes none, Claude Desktop looks for the authorization server's metadata on the MCP server's own origin.
* **The authorization server's `issuer` matches its URL.** Otherwise, sign-in stops. Claude Desktop reads the `issuer` from `/.well-known/oauth-authorization-server` or `/.well-known/openid-configuration`. The authorization endpoint must use `https`.
* **Sign-in on another origin needs none of the entry's headers.** Claude Desktop 18.35363.0 or later sends `headers` and `headersHelper` output only to the scheme, host, and port of the entry's `url`, even if you name another server in `oauth`. If another origin answers `401` or `403`, `main.log` names the headers that were left out. Move sign-in to the MCP server's origin, or have the other origin accept sign-in requests without those headers.

### Token storage and refresh

Tokens are stored on the device, encrypted with the operating system's secure storage (see [Credentials](/docs/third-party/claude-desktop/data-storage#credentials)), and refreshed in the background before they expire. On a Linux device without an unlocked keyring, Claude Desktop 20.10192.0 or later keeps the tokens in memory, so users sign in again each time they start the app. Claude Desktop 20.12914.0 or later does the same on a Mac whose keychain can't be opened, and on Windows while secure storage isn't available. When the authorization request carries a scope and the authorization server's metadata lists `offline_access`, Claude Desktop adds `offline_access` so that a refresh token is issued. To change the scopes, set `oauth.scope` and `oauth.appendOfflineAccess`.

Users sign in again after you change the entry's `url` or `oauth.scope`. They also see **Reconnect** when the authorization server rejects the refresh token or the client, for example with `invalid_grant` or `invalid_client`, or when an access token from a browser sign-in expires with no refresh token.

> [!NOTE]
>
> If your authorization server rotates refresh tokens, have it keep accepting the previous refresh token for a grace period of at least 30 seconds. Without a grace period, a refresh request that gets no reply in time can end the user's sign-in.

## Troubleshoot sign-in

These messages appear in Claude Desktop, or in `main.log` in the [logs directory](/docs/third-party/claude-desktop/data-storage#where-data-lives) on the user's device.

| What the user sees or `main.log` records | Cause | Fix |
| - | - | - |
| Either "Couldn't connect to \{server}. Try again later. If it keeps failing, ask your IT admin whether a firewall or proxy is blocking MCP traffic." (Claude Desktop 5.1231.0 or later) or "Connection to server failed. You can try again.", with no sign-in window, and `main.log` shows an HTML block page from your network, starting at the `[error]` line that contains the server's name and the word `failed` | A firewall or secure web gateway blocked the request to the MCP server before sign-in started. Such equipment can classify the connection as Model Context Protocol (MCP) traffic and block it even when the server's host is allowed | Send the block page to your network team and ask them to allow MCP traffic to the server's host. Then have the user sign in to the server again |
| `main.log` shows `Unexpected content type: text/html` on the `[error]` line that contains the server's name and the word `failed` | The request got a web page with a success status in place of the MCP server's response, and `main.log` didn't record the page. The page can be a block page from your network or a website that the entry's **URL** points to | Check that the entry's **URL** is the MCP server's endpoint. If it is, ask your network team whether a firewall or secure web gateway blocks MCP traffic to the server's host. If one does, ask them to allow that traffic |
| "Couldn't connect to \{server} because it doesn't support automatic client registration", or `main.log` records that the authorization server does not support dynamic client registration | **OAuth** is **Auto-register** but the identity provider requires a client that you register | Register a public client with redirect URI `http://127.0.0.1:53280/callback`, set **OAuth** to **Bring your own client**, and fill in **Client ID** |
| The browser step succeeds, then the connection fails and `main.log` records the token endpoint's error, for example `client_secret is missing` | The entry has a **Client ID** but the identity provider also requires the secret | Add the secret and **Authorization server** as described under [Where the client secret goes](#where-the-client-secret-goes) |
| Sign-in fails with a port-in-use error | Another process holds the callback port, `53280` by default | Free the port, then sign in to the server again |
| `main.log` records a callback timeout | The user didn't finish signing in [in time](#how-oauth-sign-in-works), or the authorization server rejected the redirect URI | Check the registered [redirect URI](#oauth-sign-in), then sign in again |
| `main.log` names a rejected referrer host during sign-in | The identity provider completes sign-in from a host other than the one in its authorization URL | Add that hostname to **Additional redirect referrer hosts** (`oauth.additionalRedirectReferrerHosts`) |
| The browser or `main.log` shows Microsoft Entra error `AADSTS9010010` | As the OAuth `resource` parameter, Claude Desktop sends the URL that the MCP server publishes about itself. Microsoft Entra ID rejects a `resource` that isn't an Application ID URI of the API whose scopes are requested | Register that URL as an Application ID URI in Microsoft Entra ID, or set **Omit resource parameter** to **On**, as described under [Omit the resource parameter](#omit-the-resource-parameter) |
| The server shows as connected but its tool calls fail, and `main.log` records `mid-session refresh did not rotate` with an OAuth error code such as `invalid_request` as its `reason` | The identity provider refused a token refresh with an error that Claude Desktop treats as temporary, so Claude Desktop keeps retrying and doesn't ask the user to sign in again | Look up the refused request in the identity provider's sign-in log and correct what it reports |

## Related connector guides

[Connect to Google Cloud](/docs/third-party/claude-desktop/connectors-google-cloud) and [Connect to Box](/docs/third-party/claude-desktop/connectors-box) walk through two servers that need a client you register and its secret. [Connect to GitHub](/docs/third-party/claude-desktop/connectors-github) and [Connect to Microsoft 365](/docs/third-party/claude-desktop/connectors-m365) cover those connectors end to end, including the [built-in servers](/docs/third-party/claude-desktop/built-in-connectors) that run inside the app. [Connect to Salesforce](/docs/third-party/claude-desktop/connectors-salesforce) covers Salesforce's plugin marketplace and its hosted MCP server.