# Deploy with MDM
Source: https://claude.com/docs/third-party/claude-desktop/mdm

Author a full configuration in the app, export it as a profile, and deploy it fleet-wide with Jamf, Intune, Group Policy, or any MDM

On the MDM delivery model, the profile you deploy carries your organization's full configuration, and every device the profile targets gets the same settings.

Before you start, install Claude Desktop on an admin workstation; see [Installation and setup](/docs/third-party/claude-desktop/installation). If you deliver configuration from a [bootstrap server](/docs/third-party/claude-desktop/bootstrap) instead, follow that page; your profile then carries only the bootstrap keys, but you export and deploy that profile in the same way as described here.

## 1. Build a configuration in the app

Launch Claude Desktop. **Do not sign in or create an Anthropic account**; stay on the login screen. From the macOS menu bar (or on Windows and Linux, the application menu ☰ in the top-left of the login screen), go to **Help → Troubleshooting → Enable Developer Mode**, then **Developer → Configure Third-Party Inference…** to open the [in-app configuration window](/docs/third-party/claude-desktop/in-app-configuration).

The window is organized into sections in the left sidebar. Work through them in order; each maps to a group of [configuration keys](/docs/third-party/claude-desktop/configuration), and the window validates values as you enter them. For example sets of values, see [Recommended security profiles](/docs/third-party/claude-desktop/security-profiles).

[Unified Claude](/docs/third-party/claude-desktop/unified-claude#enabling-unified-claude) is on by default in current versions of Claude Desktop, even if your profile sets `chatTabEnabled`, `chatAdvancedFileAnalysisEnabled`, or `coworkTabEnabled` to `false`.

## 2. Export the profile

To test the configuration on your own machine, click **Apply Changes**, which writes it to your Claude settings and relaunches the app. Once it works, click **Export** and choose one of the formats under [Apply locally or export for a fleet](/docs/third-party/claude-desktop/in-app-configuration#apply-locally-or-export-for-a-fleet). **Export** leaves your local settings untouched.

### Export a configuration template

A configuration template lists the settings that your device management tool can set for Claude Desktop, and holds no values. Export one when you enter values in your management console or profile editor and don't build a configuration in the app.

From the macOS menu bar (or on Windows and Linux, the application menu ☰ in the top-left of the sign-in screen), go to **Help → Troubleshooting → Enable Developer Mode**, then **Developer → Export Configuration Template…**. Every checkbox is selected when the window opens. Clear what you don't need, then export and pick where to save the file:

* **Settings to include**: **Standard Claude Desktop** is for devices that use Anthropic's models through claude.ai, and **Third-party inference** is for devices that use your organization's inference provider. Keep both for a fleet with both kinds of device, so that one template covers them all. A setting's help text says when the setting applies in one mode only, or when setting it opens Claude Desktop in third-party mode.
* **Format**: **Group Policy template (ADMX)** saves `Claude-ADMX.zip`, which holds `Claude.admx` and `en-US/Claude.adml`. **Profile Manifest (.plist)** saves `com.anthropic.claudefordesktop.plist`. With both selected, you get `Claude-Configuration-Templates.zip`, which holds all three files.

A template shows each setting under a display name. In the ADMX template, the setting's help text gives its key.

The configuration window's **Export** menu offers the same ADMX template and Profile Manifest with third-party settings only.

Profiles and Group Policy Objects built on an earlier Claude template keep working. To use a setting that only a new ADMX template lists, replace the earlier template:

* **Group Policy central store**: overwrite `Claude.admx` and `en-US\Claude.adml`
* **Intune**: note the values and assignments in the profiles that use the earlier import, delete those profiles, delete that import, import the new files, then create the profiles again, as in Microsoft's [Replace existing ADMX files](https://learn.microsoft.com/mem/intune/configuration/administrative-templates-import-custom). Until the new profiles reach a device, Intune doesn't enforce your Claude settings there.

### Creating profiles for multiple user groups

Many organizations deploy distinct configurations to different populations: for example, a permissive profile for an engineering pilot group and a restricted profile for the broader rollout, or per-region profiles that point at different inference endpoints.

The configuration window can hold several named configurations. Use the picker in the top-right of the window to create, duplicate, and switch between them. **Apply Changes** and **Export** act on the selected configuration. To use a configuration on another device, click **Export**. Don't copy the app's own saved configuration files to another device or user account (see [Unreadable saved API keys](/docs/third-party/claude-desktop/data-storage#unreadable-saved-api-keys)).

In your MDM, scope each exported profile to the corresponding device or user group.

> [!NOTE]
>
> On macOS, give each Mac one machine profile with every key in it. To vary configuration between groups, scope machine profiles to device groups, or serve per-user configuration from a [bootstrap server](/docs/third-party/claude-desktop/bootstrap).
>
> On Windows, the app ignores user policy (`HKCU`) when machine policy (`HKLM`) is present. To vary configuration per user group, deliver every profile through user policy and keep `HKLM\SOFTWARE\Policies\Claude` empty, or serve per-user configuration from a [bootstrap server](/docs/third-party/claude-desktop/bootstrap). In an exported `.reg` file that you deliver through user policy, make sure the registry path starts with `HKEY_CURRENT_USER`, not `HKEY_LOCAL_MACHINE`.

## 3. Allow required network egress

The hosts that the app needs depend on the configuration you built. Before rolling out to devices, export the allowlist from the **Egress** section of the configuration window, and open those hosts on your perimeter firewall. For the features that you turn on, also open the [hosts that the list can leave out](/docs/third-party/claude-desktop/firewall#hosts-that-the-egress-list-can-leave-out). Whatever your configuration, the app requires `downloads.claude.ai`, except on devices that you install with the [offline installer variant](/docs/third-party/claude-desktop/offline-installation). See [Firewall rules](/docs/third-party/claude-desktop/firewall) for each host and the setting that controls it, and for the distinction between the perimeter firewall and the in-app sandbox allowlist.

## 4. Deploy the configuration

Push the exported configuration through your MDM. On macOS and Windows, put all of a device's managed keys in one location, preferably the machine location. To vary configuration per user group, see [Creating profiles for multiple user groups](#creating-profiles-for-multiple-user-groups). The app reads from these locations:

> [tab] macOS
>
> | Source | Path | Precedence |
> | - | - | - |
> | Machine profile | `/Library/Managed Preferences/com.anthropic.claudefordesktop.plist` | Highest |
> | User profile | `/Library/Managed Preferences/<user>/com.anthropic.claudefordesktop.plist` | |
> | Local (user) | `~/Library/Application Support/Claude-3p/configLibrary/` | Lowest |
>
> A `.mobileconfig` profile delivered by MDM lands in the Managed Preferences locations automatically. A profile that your MDM installs for the whole computer is a machine profile, and a profile that it installs for one user account is a user profile. Some MDMs call these computer level and user level.
>
> * **Deploy one machine profile to each Mac**: put the complete configuration in it. If a Mac also has a user profile for the app, copy the keys that you still need into the machine profile, then remove the user profile. Before you upload an exported `.mobileconfig` file, check that its `PayloadScope` is `System`, and change it if it isn't.
> * **Give Claude Desktop its own payload**: if you write the profile yourself, put `com.anthropic.claudefordesktop` in a separate payload from other preference domains, including Claude Code's. When one `com.apple.ManagedClient.preferences` payload lists several domains, macOS can apply one and drop the others without an error.
> * **Leave profile installation to your MDM**: set Apple's [`allowUIConfigurationProfileInstallation`](https://developer.apple.com/documentation/devicemanagement/restrictions) restriction to `false`. The restriction applies on macOS 13 and later, and also stops users from installing certificates themselves.

> [tab] Windows
>
> | Source | Path | Precedence |
> | - | - | - |
> | Machine policy | `HKLM\SOFTWARE\Policies\Claude` | Highest |
> | User policy | `HKCU\SOFTWARE\Policies\Claude` | |
> | Local (user) | `%LOCALAPPDATA%\Claude-3p\configLibrary\` | Lowest |
>
> A Group Policy Object or Intune configuration profile writes to the registry policy paths. The hives are not merged: when machine policy is present (any `REG_SZ`, `REG_EXPAND_SZ`, or `REG_DWORD` value directly under `HKLM\SOFTWARE\Policies\Claude`, including an empty string, and the key's unnamed default value when set), the app ignores `HKCU\SOFTWARE\Policies\Claude` entirely.
>
> > [!WARNING]
> >
> > Values must sit directly under `HKLM\SOFTWARE\Policies\Claude` or `HKCU\SOFTWARE\Policies\Claude`. The app never reads values nested in a subkey, as some ADMX-based and Policy CSP tooling writes them. Write values in the [registry value types that the app reads](/docs/third-party/claude-desktop/configuration-format#value-types-in-a-profile-or-registry-policy). The app's log and `managed-config.txt` in the [diagnostic report](/docs/third-party/claude-desktop/installation#verifying-the-deployment) warn of each configuration key written as `REG_QWORD`, `REG_MULTI_SZ`, or `REG_BINARY`. Avoid `REG_EXPAND_SZ`: a single value of that type under `HKLM` disables user policy without supplying any configuration.

> [tab] Linux
>
> The managed location is `/etc/claude-desktop/managed-settings.json`. Set its ownership and permissions as described under [The Linux configuration file](/docs/third-party/claude-desktop/configuration-format#the-linux-configuration-file).

When a managed source sets any key other than [app-behavior keys](#update-keys-and-managed-precedence), the managed configuration takes effect, the in-app configuration window becomes read-only, and locally authored values in `configLibrary/` are ignored.

If you also deploy Claude Code's own managed settings to the same devices, see [Interaction with Claude Code's own managed settings](/docs/third-party/claude-desktop/code#interaction-with-claude-code%E2%80%99s-own-managed-settings) for how the two combine. To stop users from switching to standard Claude Desktop, see [Restrict a device to one deployment mode](#restrict-a-device-to-one-deployment-mode).

## 5. Distribute the app

Deploy the Claude Desktop installer to enrolled devices using your standard software-distribution mechanism. On launch, the app reads the managed configuration, detects the configured inference provider and credentials, and the sign-in screen offers users the option to start in Claude Desktop on 3P. For Macs whose users have standard accounts, deploy the `.pkg` of Claude Desktop 7.37095.0 or later, so that [updates install with no administrator prompt](/docs/third-party/claude-desktop/updates#update-claude-desktop-on-macs-with-standard-user-accounts).

## 6. Deploy organization plugins (optional)

If you're distributing [organization plugins](/docs/third-party/claude-desktop/organization-plugins), push the plugin bundles to the org-plugins directory on each device alongside the configuration profile. The app picks up the plugins at its next launch.

## Managed profile behavior

The keys in a profile also decide whether users can switch to standard Claude Desktop, and whether a device keeps settings from other sources.

### Restrict a device to one deployment mode

Claude Desktop on 3P runs on the inference provider or bootstrap server in your configuration. In standard Claude Desktop, users sign in to claude.ai. To stop users from switching a device between the two, set [`deploymentMode`](/docs/third-party/claude-desktop/configuration#deploymentmode) in the managed source:

* **`3p`**: the app uses the connection that the managed source sets, such as an inference provider or bootstrap keys. The sign-in screen doesn't offer **Or sign in with Claude.ai**. With nothing to connect to in the same managed source, the app opens standard Claude Desktop, so set a connection there to keep users from signing in to claude.ai.
* **`1p`**: the app always runs as standard Claude Desktop and ignores inference provider and bootstrap keys.
* **`any`**: the same as leaving the key unset. Where users can switch, the two modes [share some data on the device](/docs/third-party/claude-desktop/data-storage#data-shared-with-standard-claude-desktop).

With `3p` or `1p`, a user can't [move the device to an Enterprise Admin Console organization](/docs/third-party/claude-desktop/admin-console-sign-in#keep-a-device-on-its-managed-profile), and the app doesn't offer or accept the [Claude API account sign-in](/docs/third-party/claude-desktop/claude-api#which-devices-offer-the-claude-api-account-sign-in). To allow the move only to your organization, set [`forceLoginOrgUUID`](/docs/third-party/claude-desktop/admin-console-sign-in#keep-a-device-on-its-managed-profile) instead. The app ignores `deploymentMode` in a bootstrap response. It treats a misspelled value as `3p`.

`deploymentMode` requires Claude Desktop 4.16336.0 or later. Earlier versions read [`disableDeploymentModeChooser`](/docs/third-party/claude-desktop/configuration#disabledeploymentmodechooser), and later ones still read it, so an existing profile works as before. On a device without a bootstrap server, `disableDeploymentModeChooser` set to `true` in a managed source does what `3p` does, unless `deploymentMode` is `1p`. On a device with a bootstrap server, the response replaces the profile's `disableDeploymentModeChooser`, so set `deploymentMode` to `3p` in the profile to restrict that device.

While a fleet updates to 4.16336.0, plan for these cases:

* **A profile that gains `3p`, or gains `1p` and sets nothing to connect to**: also set `disableDeploymentModeChooser` to `true` until every device has updated. On a device with a bootstrap server, set it in the response too. If a profile that you export from the [in-app configuration window](/docs/third-party/claude-desktop/in-app-configuration) doesn't set `disableDeploymentModeChooser` to `true`, add the key to the exported file.
* **[The Linux file](/docs/third-party/claude-desktop/configuration-format#the-linux-configuration-file)**: an earlier version treats `deploymentMode` as a key that it doesn't recognize (see [Keys that an earlier version does not recognize](#keys-that-an-earlier-version-does-not-recognize)), so add it to a device's file after that device updates.

### Update keys and managed precedence

When a managed source, such as an MDM profile or registry policy, sets only **app-behavior keys**, the device keeps the rest of its configuration. You can use such a profile to set an update policy, a restart window, or a network proxy from MDM without managing the whole configuration. The configuration window stays editable, and values from the local configuration, a bootstrap server, or the Enterprise Admin Console still apply, except for the keys that Claude Desktop takes from the profile alone. The profile still [changes some behaviors on the device](#what-a-profile-or-policy-changes-on-a-device).

Claude Desktop takes each key that the profile sets from the profile alone, and ignores values for that key from any other source. Some keys also make Claude Desktop take related keys from the profile alone, because another source's value for a related key could undo the profile's key. For example, with `egressProxyUrl` in the profile, Claude Desktop also ignores `egressProxyPacUrl` in the local configuration, which would otherwise take precedence over the profile's proxy.

The first column lists the app-behavior keys that the [configuration reference](/docs/third-party/claude-desktop/configuration) describes, and [`sshHostProgramsPreinstalled`](/docs/third-party/claude-desktop/ssh-hosts#preinstall-the-remote-server-and-claude-code-on-ssh-hosts). When the profile sets one of them, Claude Desktop also takes the keys in the second column from the profile alone:

| Key that the profile sets | Other keys that Claude Desktop takes from the profile alone |
| - | - |
| [`disableAutoUpdates`](/docs/third-party/claude-desktop/configuration#disableautoupdates) | `releaseChannel`, `updateViaUpdatesHost`, `egressProxyUrl`, `egressProxyPacUrl`, and `relaunchEnforcementHours` |
| [`releaseChannel`](/docs/third-party/claude-desktop/configuration#releasechannel) | `disableAutoUpdates`, `updateViaUpdatesHost`, `egressProxyUrl`, `egressProxyPacUrl`, and `relaunchEnforcementHours` |
| [`autoUpdaterEnforcementHours`](/docs/third-party/claude-desktop/configuration#autoupdaterenforcementhours) | `disableAutoUpdates`, `releaseChannel`, `updateViaUpdatesHost`, `egressProxyUrl`, `egressProxyPacUrl`, and `relaunchEnforcementHours` |
| [`autoUpdaterIdleRestartHours`](/docs/third-party/claude-desktop/configuration#autoupdateridlerestarthours) | `disableAutoUpdates`, `releaseChannel`, `updateViaUpdatesHost`, `egressProxyUrl`, `egressProxyPacUrl`, and `relaunchEnforcementHours` |
| [`installedUpdateEnforcementHours`](/docs/third-party/claude-desktop/configuration#installedupdateenforcementhours) | `installedUpdateEnforcementEnabled` |
| [`relaunchEnforcementHours`](/docs/third-party/claude-desktop/configuration#relaunchenforcementhours) | `configRecheckIntervalMinutes` |
| [`configRecheckIntervalMinutes`](/docs/third-party/claude-desktop/configuration#configrecheckintervalminutes) | `relaunchEnforcementHours` |
| [`egressProxyUrl`](/docs/third-party/claude-desktop/configuration#egressproxyurl) | `egressProxyPacUrl` and `relaunchEnforcementHours` |
| [`egressProxyPacUrl`](/docs/third-party/claude-desktop/configuration#egressproxypacurl) | `egressProxyUrl` and `relaunchEnforcementHours` |
| [`installedUpdateEnforcementEnabled`](/docs/third-party/claude-desktop/configuration#installedupdateenforcementenabled), [`updateViaUpdatesHost`](/docs/third-party/claude-desktop/configuration#updateviaupdateshost), [`disableWslSessions`](/docs/third-party/claude-desktop/configuration#disablewslsessions), [`claudeCodeProcessWrapperEnabled`](/docs/third-party/claude-desktop/configuration#claudecodeprocesswrapperenabled), [`builtinBrowserClientCertificateHosts`](/docs/third-party/claude-desktop/configuration#builtinbrowserclientcertificatehosts), [`remoteFileDownloads`](/docs/third-party/claude-desktop/configuration#remotefiledownloads), [`organizationAnnouncement`](/docs/third-party/claude-desktop/configuration#organizationannouncement), [`deploymentLogo`](/docs/third-party/claude-desktop/configuration#deploymentlogo), [`disableConfigDeprecationWarnings`](/docs/third-party/claude-desktop/configuration#disableconfigdeprecationwarnings), [`sshHostProgramsPreinstalled`](/docs/third-party/claude-desktop/ssh-hosts#preinstall-the-remote-server-and-claude-code-on-ssh-hosts) | No other key |

A key that Claude Desktop takes from the profile alone, and that the profile doesn't set, takes its default, so set it in the profile when you want another value. A key that you add to the profile this way also makes Claude Desktop take its own row's keys from the profile alone. A key that the profile sets with an empty value, or with a value that Claude Desktop can't read, still makes Claude Desktop ignore other sources' values for that key and for its related keys.

With a profile that sets only app-behavior keys, what the device connects to is still set in the local configuration, which a user can edit. If a user names a server there to run sessions, Claude Desktop refuses that server and can't start a session. Most app-behavior keys then stop applying, including the update, restart, and re-check timing keys and the network proxy keys. The keys `disableAutoUpdates`, `updateViaUpdatesHost`, and `releaseChannel` still apply. To prevent this, set the connection in the profile, or set [`deploymentMode`](#restrict-a-device-to-one-deployment-mode) to `1p` on a device that only signs in to claude.ai.

Before Claude Desktop 18.19841.0, most app-behavior keys formed one group, and a profile that set any of them made Claude Desktop ignore other sources' values for the whole group. Plan for that difference:

* **On those versions**: put every app-behavior key that you use in the profile (see [Keys that an earlier version does not recognize](#keys-that-an-earlier-version-does-not-recognize)).
* **Before you update a device whose profile sets only app-behavior keys**: check what the [local configuration](/docs/third-party/claude-desktop/configuration-format#where-claude-desktop-reads-configuration-on-a-device), your bootstrap server, and the Enterprise Admin Console set for the app-behavior keys that the profile leaves out. A value there that earlier versions ignored can apply from the first launch after the update. To stop every other source from changing a key, set that key in the profile.

For example, these values in a user's local configuration then apply:

* **`disableAutoUpdates`**, on a device whose profile sets neither that key nor a key whose row lists it: the user can turn off updates.
* **`egressProxyUrl`**, on a device whose profile sets neither that key nor a key whose row lists it: a proxy that no longer works stops Claude Desktop from reaching your inference provider. To fix this, remove `egressProxyUrl` from the local configuration, or set the proxy in the profile.

### What a profile or policy changes on a device

A profile or policy for Claude Desktop, even one that leaves the local configuration in place, changes these behaviors on the device, among others:

* **Sessions in Windows Subsystem for Linux (WSL)**: Claude Desktop refuses them unless machine policy (`HKLM`) sets [`disableWslSessions`](/docs/third-party/claude-desktop/configuration#disablewslsessions) to `false`. Claude Desktop ignores a per-user `false`.
* **Shell commands in Code sessions**: Claude Code's sandbox turns on where it can run, and shell commands reach no host (see [Unset allowlist in Code sessions](/docs/third-party/claude-desktop/web-tools#unset-allowlist-in-code-sessions)). This happens when the profile leaves the local configuration in place and the user left **Allowed egress hosts** at **Not set**. Have the user add the hosts that shell commands need under **Capabilities > Allowed egress hosts** in the [in-app configuration window](/docs/third-party/claude-desktop/in-app-configuration). A profile that holds the whole configuration sets the hosts itself, in `allowedEgressHosts`.
* **File downloads from an SSH host or WSL**: an unset [`remoteFileDownloads`](/docs/third-party/claude-desktop/configuration#remotefiledownloads) means `limited` on the device. In Claude Desktop 6.6395.0 or later, an unset key means `all` on a device where Claude Desktop finds no profile, policy, or other [sign of an administrator](/docs/third-party/claude-desktop/ssh-access#downloads-when-remotefiledownloads-is-unset).
* **`allowedEgressHosts` in the profile**: keep [`allowedEgressHosts`](/docs/third-party/claude-desktop/configuration#allowedegresshosts) out of a profile or policy that doesn't set a connection. With that key and without a connection, the profile replaces the user's configuration, and Claude Desktop starts with nothing to connect to.

### Keys that an earlier version does not recognize

Update a device before you add a key that its version of Claude Desktop doesn't recognize. What that version does with the key differs by platform:

* **Windows**: a machine policy (`HKLM`) that holds only keys that the version doesn't recognize turns off the settings from the [in-app configuration window](/docs/third-party/claude-desktop/in-app-configuration), the [Enterprise Admin Console](/docs/third-party/claude-desktop/admin-console), or a [bootstrap server](/docs/third-party/claude-desktop/bootstrap). That includes the connection. If the policy also holds a key that the version recognizes, Claude Desktop ignores the unrecognized key.
* **Linux**: an unrecognized key in `/etc/claude-desktop/managed-settings.json` turns off the same settings when the file holds no other key, or only [app-behavior keys](#update-keys-and-managed-precedence). Where the file also sets a connection, the file still applies. In that case, a device that uses the Enterprise Admin Console goes back to the file's settings at its next launch, and features that need Claude Desktop to read every key of the file, such as automatic deletion of idle sessions, can stay off.
* **macOS**: Claude Desktop doesn't see the key and keeps its settings. The profile still changes behaviors on the device (see [What a profile or policy changes on a device](#what-a-profile-or-policy-changes-on-a-device)).

## Next steps

After deployment, confirm devices picked up the configuration with the checks in [Verifying the deployment](/docs/third-party/claude-desktop/installation#verifying-the-deployment).