# Models and effort levels
Source: https://claude.com/docs/third-party/claude-desktop/models

Which models Claude Desktop on 3P offers, the default model and its starting effort level, per-model effort caps, display names, and 1M-context variants

Claude Desktop on third-party (3P) builds the model picker in the Claude and Code tabs from your configuration. Your configuration decides which models the picker offers, which model and effort level each new conversation starts with, and which effort levels users can choose. You control all three with the keys under **Models** in the [in-app configuration window](/docs/third-party/claude-desktop/in-app-configuration). The [configuration reference](/docs/third-party/claude-desktop/configuration#models) lists every field.

## Model list and default model

[`inferenceModels`](/docs/third-party/claude-desktop/configuration#inferencemodels) lists the models the picker offers. Write each entry with the exact model ID your provider expects, such as `us.anthropic.claude-sonnet-5` on Amazon Bedrock or `claude-sonnet-5` on Google Cloud's Agent Platform. The first entry is the default model. New chats, tasks, and Code sessions start on the default model until a user picks another model. To control whether a user's choice carries over to later conversations and sessions, see [Start every conversation on the default model](#start-every-conversation-on-the-default-model).

In Claude Desktop 20.10192.0 or later, you can add entries without typing the IDs if your provider and credential kind support model discovery. In the [in-app configuration window](/docs/third-party/claude-desktop/in-app-configuration), click **Test model discovery**, and then add the models that the test found from the **Choose a model** menu under the model list. In Claude Desktop 20.12914.0 or later, the menu lists Claude models by name before you run the test, except on Amazon Bedrock Mantle, in AWS GovCloud Regions, and in a single region of Google Cloud's Agent Platform. If your gateway uses names of its own, add the models that the test found instead. Microsoft Foundry has no such test, so if your deployments have names of their own, enter those names. On Amazon Bedrock outside the US, a model marked **(global)** has a `global.` ID, so AWS can process its requests in any Region. To keep requests in your geography, enter an ID with that geography's prefix, such as `eu.`.

If you leave `inferenceModels` unset and your provider and credential kind support [model discovery](/docs/third-party/claude-desktop/configuration#modeldiscoveryenabled), Claude Desktop fills the picker from the provider's model list at launch. Unless you [set the default model](#set-the-default-model-without-a-model-list), the default model then differs by provider:

* **The [Claude API](/docs/third-party/claude-desktop/claude-api), Claude Platform on AWS, and Claude Models on Google Cloud (Anthropic managed)**: the default model is Claude Code's default model, and the picker lists that model first. Anthropic's [model catalog](/docs/third-party/claude-desktop/configuration#modelcatalogenabled) names that model, and where the app [doesn't fetch the catalog](/docs/third-party/claude-desktop/telemetry#model-catalog), the copy that ships with the app does. Before Claude Desktop 19.28495.1, a device that the Enterprise Admin Console managed used the first discovered model.
* **Other providers**: the first discovered model is the default model

Each entry is either a model ID string or an object. In an object, `name` holds the model ID and every other field is optional. These optional fields change how the picker shows the model:

* `labelOverride` sets the display name for an ID the picker can't turn into a readable name, such as a gateway routing alias or an Amazon Bedrock application inference profile ARN. Claude Desktop still sends `name` to your provider.
* `supports1m: true` adds a second entry, whose name ends in **1M**, with **1M context window** beneath it. Set it only when your deployment accepts 1M-token requests for that model. Otherwise, requests from the 1M entry fail at the provider.
* `prefer1m: true`, with `supports1m: true`, shows the model as one entry. New conversations with it use the 1M context window. To do this for every entry that sets `supports1m`, set [`modelPrefer1mContext`](/docs/third-party/claude-desktop/configuration#modelprefer1mcontext) to `true`. When discovery fills the picker from a gateway, that key applies to every model the gateway [marks as supporting 1M](/docs/third-party/claude-desktop/gateway#optional-fields-in-the-model-list).
* `behavesAs` names the Claude model behind an ID that Claude Desktop can't identify, such as a gateway routing alias. The picker then shows that model's **Effort** control. See [Map an unrecognized model ID to a Claude model](#map-an-unrecognized-model-id-to-a-claude-model).
* `supportsFastMode: true` lets users turn on fast mode for the model in Code sessions. See [Offer fast mode in Code](#offer-fast-mode-in-code).

On any provider, a chat, task, or Code session on an entry without `supports1m` assumes a context window that depends on the model ID:

* **An ID recognized as a model with a native 1M context window**, such as `us.anthropic.claude-opus-5`: you don't need `supports1m` or `prefer1m`. Setting them doesn't change the assumed window. For the size at which a Code session on the model compacts, see [Compaction in Code sessions on 1M models](/docs/third-party/claude-desktop/gateway-context-window#compaction-in-code-sessions-on-1m-models). For Claude Desktop versions earlier than 2.19675.0, see [The context window that a session assumes](/docs/third-party/claude-desktop/gateway-context-window#the-context-window-that-a-session-assumes) on an LLM gateway. To check whether a model has a native 1M context window, see [Extended context](https://code.claude.com/docs/en/model-config#extended-context) in the Claude Code documentation, which lists the models that run with the 1M window by default.
* **An ID for a model without a native 1M context window, or an unrecognized ID whose entry doesn't set `behavesAs`**, such as `us.anthropic.claude-opus-4-6-v1` or a gateway routing alias: the assumed window is 200K tokens. If your deployment accepts 1M-token requests for the model, [set a larger context window for it](#set-a-larger-context-window-for-a-model).
* **An unrecognized ID whose entry sets [`behavesAs`](#map-an-unrecognized-model-id-to-a-claude-model)**, when sessions reach the model through an LLM gateway: the assumed window is the window of the model that `behavesAs` names.

### Set the default model without a model list

In Claude Desktop 20.24353.0 or later, you can choose the default model and leave `inferenceModels` unset, so that the picker still offers every model that model discovery finds. Update your devices first, because an [earlier version doesn't recognize the key](/docs/third-party/claude-desktop/mdm#keys-that-an-earlier-version-does-not-recognize). Then set [`defaultModel`](/docs/third-party/claude-desktop/configuration#defaultmodel) to the model's ID:

```json theme={null}
{
  "defaultModel": "claude-sonnet-5"
}
```

A Claude model ID such as `claude-sonnet-5` also matches your provider's ID for that model with a date or a prefix, including `global.`. To start sessions in one geography, enter your provider's full ID, such as `eu.anthropic.claude-sonnet-5`.

Choose a model that every user may use. If your gateway lists the model but refuses it to a user, that user's new sessions fail until the user picks another model.

Claude Desktop ignores `defaultModel` in these cases:

* You set `inferenceModels`, whose first entry is then the default model
* Your provider doesn't offer the model, or you [turned the model off](#turn-off-single-models)
* The value is a family name such as `sonnet` or a display name such as `Opus 5.5`, and no model has exactly that ID

A change to `defaultModel` can [replace users' earlier choices of model once](#when-you-change-the-default-model). The key doesn't apply to the Claude add-in for Microsoft 365 or to Claude Code in a terminal.

### Turn off single models

In Claude Desktop 20.10192.0 or later, you can turn off single Claude models and leave all others available, including the ones that your provider adds later. Update your devices first, because an [earlier version doesn't recognize the key](/docs/third-party/claude-desktop/mdm#keys-that-an-earlier-version-does-not-recognize). Then list the models in [`deniedModels`](/docs/third-party/claude-desktop/configuration#deniedmodels). This example turns off every Opus model:

```json theme={null}
{
  "deniedModels": ["opus"]
}
```

The picker leaves these models out, even if `inferenceModels` lists them, and Claude Desktop starts no chat, task, or Code session on them. If the first model of your list is off, the next model that isn't off is the default model.

Each entry turns off the following:

* **`opus`, `sonnet`, `haiku`, or `fable`**: every model of that family, including later ones
* **An ID with a full version, such as `claude-opus-5-5`**: that version, with any date or provider prefix in its ID
* **An ID with only the main version, such as `claude-opus-5`**: every 5.x version of that model family
* **Any other text, such as a gateway routing alias**: only the model with exactly that ID. The name that the picker shows, such as `Opus 5.5`, therefore turns off no Claude model.

An entry that turns off a Claude model also turns off each ID in `inferenceModels` whose [`behavesAs`](#map-an-unrecognized-model-id-to-a-claude-model) names that model. If the value of `deniedModels` isn't a list, every Claude model is off until you correct the value.

`deniedModels` doesn't cover the following:

* The Claude add-in for Microsoft 365
* Claude Code in a terminal
* Subagents on an SSH host where a [launcher](/docs/third-party/claude-desktop/code-launcher) starts Claude Code

### Set a larger context window for a model

A session compacts a long conversation to stay within the context window that it assumes for the model, even when your provider accepts more. If your deployment accepts 1M-token requests for a model that sessions assume 200K tokens for, declare the larger window on the model's `inferenceModels` entry:

* **A gateway routing alias for a Claude model with a native 1M context window**, such as Claude Sonnet 5: set [`behavesAs`](#map-an-unrecognized-model-id-to-a-claude-model) to that model's ID. New sessions on the alias assume that model's window.
* **Any other model that your deployment serves with a 1M context window**: set `supports1m` and `prefer1m`. New chats, tasks, and Code sessions on the model request the 1M context window from your provider. With `supports1m` alone, only sessions that a user starts on the **1M context window** entry get the larger window.

The following configuration declares a larger window for two gateway routing aliases:

```json theme={null}
{
  "inferenceModels": [
    {
      "name": "acme-claude-sonnet",
      "behavesAs": "claude-sonnet-5"
    },
    {
      "name": "acme-claude-large",
      "supports1m": true,
      "prefer1m": true
    }
  ]
}
```

After users [relaunch Claude Desktop](/docs/third-party/claude-desktop/configuration-format#when-a-configuration-change-on-a-device-takes-effect) and start a new session on either alias, the session goes past 200K tokens without compacting. To confirm it in your gateway's logs, see [Use the 1M context window](/docs/third-party/claude-desktop/gateway-context-window#use-the-1m-context-window).

Declare a larger window only for a model that accepts the larger requests. If the model accepts less, requests past its real limit fail at your provider. Through a gateway, the session then compacts only if the gateway forwards the provider's too-long error unchanged.

## Effort levels

An effort level sets how much thinking Claude puts into each response. Higher levels give more thorough answers but take longer and use more tokens. Users choose the level with the **Effort** control in the model picker.

Each model starts at Anthropic's recommended level unless you configure otherwise. The **Effort** control marks the starting level: **Recommended** for Anthropic's recommended level, or **Default** where your `defaultModelEffort` or `maxEffort` sets the level. Before Claude Desktop 19.28495.1, the mark is always **Default**. For a model that Claude Desktop can't identify from its ID, see [Map an unrecognized model ID to a Claude model](#map-an-unrecognized-model-id-to-a-claude-model).

### Per-model effort cap

[`maxEffort`](/docs/third-party/claude-desktop/configuration#inferencemodels) on an `inferenceModels` entry sets the highest effort level Claude Desktop offers for that model in the Claude and Code tabs. Set it to `low`, `medium`, `high`, `xhigh`, or `max`. The picker shows `xhigh` as **Extra**. The **Effort** control doesn't offer levels above the cap.

In Code sessions, the cap also limits Claude Code's own effort settings, such as a `CLAUDE_CODE_EFFORT_LEVEL` environment variable or the `/effort` command. If a model's recommended level is above its cap, the model starts at the cap. If Claude Desktop doesn't recognize the `maxEffort` value, it caps the model at low.

### Starting effort level for the default model

[`defaultModelEffort`](/docs/third-party/claude-desktop/configuration#defaultmodeleffort) sets the effort level the default model starts at, in place of its recommended level. Other models keep their recommended level. If you set a level the default model doesn't offer, or one above its `maxEffort`, the default model starts at the nearest lower level it offers.

In Code, the `CLAUDE_CODE_EFFORT_LEVEL` environment variable or `effortLevel` in Claude Code's settings takes priority over `defaultModelEffort`.

`defaultModelEffort` also applies when [model discovery](/docs/third-party/claude-desktop/configuration#modeldiscoveryenabled) fills the picker instead of an `inferenceModels` list.

### Map an unrecognized model ID to a Claude model

Some model IDs, such as a gateway routing alias, don't name a specific Claude model, so the picker shows no **Effort** control for them. To give such an ID the controls of the Claude model behind it, set [`behavesAs`](/docs/third-party/claude-desktop/configuration#inferencemodels) on its `inferenceModels` entry to that model's ID. In the [in-app configuration window](/docs/third-party/claude-desktop/in-app-configuration), enter that ID in the model's **Claude model behind this ID** field. Requires Claude Desktop 4.29.0 or later.

```json theme={null}
{
  "inferenceModels": [
    {
      "name": "acme-claude-sonnet",
      "behavesAs": "claude-sonnet-5"
    }
  ]
}
```

With this entry, the picker shows `acme-claude-sonnet` with the controls of Claude Sonnet 5: its effort levels in the Claude and Code tabs, and its **Thinking** switch in the Claude tab. The model starts at Claude Sonnet 5's recommended level, and `defaultModelEffort` and `maxEffort` still apply. Claude Desktop still sends `name` to your provider. Through an LLM gateway, sessions also assume Claude Sonnet 5's [context window](/docs/third-party/claude-desktop/gateway-context-window).

If the ID contains a Claude model version, set `behavesAs` to that same model. If the ID routes to a different model, use an ID without a version. Whatever `behavesAs` says, sessions treat both `acme-claude-sonnet-4-6` and `acme-claude-sonnet-4.6` as Claude Sonnet 4.6. Before Claude Desktop 4.16336.0, sessions treat `acme-claude-sonnet-4.6` as Claude Sonnet 4 and send no effort level. Until every device runs Claude Desktop 4.16336.0 or later, write the model version with hyphens, such as `acme-claude-sonnet-4-6`.

To check a value, go to **Help > Troubleshooting > Generate Diagnostic Report**, click **Export to file**, and open the saved `.zip` file:

* **`model-selection.txt`**: the entry's `behavesAs` line says whether the picker uses the value. `(the picker offers that model's options)` means it does.
* **`managed-config.txt`**: `behavesAs dropped: not an accepted value` under `Parse errors` means the value isn't a model ID. Enter a full ID such as `claude-sonnet-5`, not a family name such as `sonnet`.

Without `behavesAs`, users can't change an unrecognized model's effort level. What `maxEffort` and [`defaultModelEffort`](/docs/third-party/claude-desktop/configuration#defaultmodeleffort) do for the model differs by provider:

* **Amazon Bedrock and Google Cloud's Agent Platform, before Claude Desktop 20.24353.0**: Claude Desktop might not send an effort level for the model, and then neither setting has any effect. To make both settings apply, set `behavesAs`.
* **Other providers, and every provider in Claude Desktop 20.24353.0 or later**: the model's conversations and sessions never run above the `maxEffort` on its entry. When it's the default model, its new conversations and sessions start at `defaultModelEffort`, up to that cap. With only `maxEffort` set, they start at that cap or, in Claude Desktop 20.24353.0 or later, at High if the cap is higher.

## Start every conversation on the default model

Set [`alwaysStartWithDefaultModel`](/docs/third-party/claude-desktop/configuration#alwaysstartwithdefaultmodel) to `true` to start every new chat, task, and Code session on the [default model](#model-list-and-default-model) at its [starting effort level](#effort-levels), not on the user's last choice. When the user picks another model, or another effort level for the default model, the choice applies only to that conversation or session. In Claude Desktop 19.56994.0 or later, Claude Desktop remembers the effort level that the user picks for any other model, and uses it when the user next picks that model.

If you leave `alwaysStartWithDefaultModel` unset, the default model and its starting effort level apply until a user picks a different model or effort level. Claude Desktop remembers that choice and starts the user's new conversations and sessions from it. In Claude Desktop 20.12914.0 or later, a model that the user picks on a project's page applies only to the chats and tasks that the user starts there. In Claude Desktop 19.28495.1 or later, a new [project chat](/docs/third-party/claude-desktop/data-storage#project-chats) starts on the model that the user saved for new projects in **Settings**, if it is on your list, and on the default model if the user saved none. If the saved model has left your list, the project chat starts on the default model. In Claude Desktop 20.10192.0 or later, it starts on [the model that replaces it](#when-a-model-leaves-your-list) if there is one.

When you turn the setting on, Claude Desktop keeps the choices users saved earlier. If you later turn it off, those choices apply again.

`alwaysStartWithDefaultModel` also applies when [model discovery](/docs/third-party/claude-desktop/configuration#modeldiscoveryenabled) fills the picker instead of an `inferenceModels` list.

### When you change the default model

In Claude Desktop 20.12914.0 or later, when you put another model first in `inferenceModels`, that model replaces users' earlier choices once, at the latest when they next start Claude Desktop. Users can then pick another model again. A change that reaches a device before the user has started that version replaces nothing.

The change doesn't replace these choices:

* **Models of another family**: if the new default model is in the same family as the earlier one, such as a newer Sonnet model, users who picked an Opus or Haiku model keep it
* **Models in another region or on another gateway route**: a user who picked an `eu.anthropic.` model keeps it when a `global.anthropic.` model becomes the default
* **Models with names of your own**: a user who picked a gateway alias such as `claude-smart`, or an application inference profile, keeps it
* **Projects, and folders in Code**: new work there starts on the model that the user last picked on the project's page or in the folder. The model that a user saved for new projects in **Settings** also stays.

A scheduled task saved with **Default model** can use the new default model from its next run, which can cost more. In the Claude tab, such a task follows the user's own choice of model unless `alwaysStartWithDefaultModel` is `true`, so the task keeps its model if the change doesn't replace that choice. To keep a task on one model, have the user pick that model in the task.

## Offer fast mode in Code

[Fast mode](https://code.claude.com/docs/en/fast-mode) makes some Claude models answer significantly faster at the same quality, and costs more per token. In Claude Desktop 20.10192.0 or later, users can turn on fast mode in Code sessions for the models that you mark. Set `supportsFastMode` to `true` on each of those models in `inferenceModels`:

```json theme={null}
{
  "inferenceModels": [
    { "name": "claude-opus-5", "supportsFastMode": true },
    "claude-sonnet-5"
  ]
}
```

Before you mark a model, check these points:

* **Your provider offers fast mode for the model**: the setting works on the Claude API, on Google Cloud's Agent Platform, and through an LLM gateway. Where the Claude Console organization doesn't allow fast mode, or Google Cloud refuses a fast request, the session continues at standard speed. Where the Claude API or your gateway refuses fast mode for the model, the user's message can fail until the user turns fast mode off.
* **Google Cloud's Agent Platform**: the setting works for Claude Fable 5.2, with `inferenceVertexRegion` set to `global`, `us`, or `eu`.
* **Claude API with an API key**: the Claude Console organization that owns the key must also allow fast mode.
* **Several entries for one Claude model**: mark all of them. Otherwise, users can't turn on fast mode for any of them.
* **A model ID that ends in a hyphen and a date (`-YYYYMMDD`)**: users can't turn on fast mode for that entry.
* **Where fast mode stays off**: users can't turn on fast mode in sessions that start through a [corporate launcher](/docs/third-party/claude-desktop/code-launcher), or on devices that a [Claude apps gateway](https://code.claude.com/docs/en/claude-apps-gateway) configures, because that gateway supplies the model list and can't mark models in it.

## Models that Claude Desktop switches to

In Claude Desktop 20.10192.0 or later, Claude Desktop can continue work on another model of your list when a model is overloaded or fails, or has left your list. Claude Desktop doesn't ask the user before it switches.

### When a model is overloaded

If your provider reports that the model is overloaded, returns a server error, or says that the model doesn't exist or isn't allowed, a run of a [scheduled task](/docs/third-party/claude-desktop/scheduled-tasks) continues on another model. So does a [project chat](/docs/third-party/claude-desktop/data-storage#project-chats), and so do the other chats and tasks of a project that has a project chat. Claude Desktop picks up to two other Opus models and one Sonnet model from your list. It prefers entries that you mark with `isFamilyDefault`, and then the newest models. Claude Desktop leaves out models whose context window is smaller than the one that the work uses. In other chats, tasks, and Code sessions, the model stays the same.

### When a model leaves your list

If the model of a chat, a task, a scheduled task, a project, or a Code session is no longer on your list, the work continues on a model of the same family, such as Opus, that is the same version or newer. Claude Desktop uses the entry that you mark with `isFamilyDefault`, or else the newest one. If no such model is on your list, or if [`alwaysStartWithDefaultModel`](#start-every-conversation-on-the-default-model) is `true`, the work continues on the default model. In Claude Desktop 20.24353.0 or later, for a [project chat's thread](/docs/third-party/claude-desktop/data-storage#project-chats), Claude Desktop first tries the model that is saved in the project's settings, even if `alwaysStartWithDefaultModel` is `true`. A scheduled task returns to its own model if you list that model again.

### Regions and gateway routes when the model changes

Claude Desktop reads the region or route from the parts of the model ID around the model's name, such as `eu.anthropic.` in `eu.anthropic.claude-opus-5`.

* **When a model is overloaded**: Claude Desktop switches only to IDs with the same parts, so work on `eu.anthropic.claude-opus-5` continues only on other `eu.anthropic.` models. Work on a `global.anthropic.` model can continue on any ID in your list.
* **When a model leaves your list**: Claude Desktop prefers IDs with the same parts. It can also switch to an ID with the same parts as the first entry in your list, and from a `global.anthropic.` model to any ID in your list. If no model replaces the one that left, the work continues on the default model, wherever that runs.

To keep work in one region, list only model IDs for that region.

## Example configuration

The following configuration offers Claude Sonnet 5 and Claude Opus 5. It makes Claude Sonnet 5 the default model at medium effort, caps both models at high effort, and starts every new conversation and session from those defaults:

```json theme={null}
{
  "inferenceModels": [
    { "name": "claude-sonnet-5", "maxEffort": "high" },
    { "name": "claude-opus-5", "maxEffort": "high" }
  ],
  "defaultModelEffort": "medium",
  "alwaysStartWithDefaultModel": true
}
```

With this configuration, a user who starts a new task sees Claude Sonnet 5 selected at medium effort. The **Effort** control offers low, medium, and high for every entry.

The example is plain JSON, which is the form a [bootstrap server](/docs/third-party/claude-desktop/bootstrap) response and the Linux managed file use. For a macOS profile or the Windows registry, encode the same values as the [Value types](/docs/third-party/claude-desktop/configuration-format#value-types) section describes.