# Migrate Claude Desktop from a cloud provider to Claude Enterprise
Source: https://claude.com/docs/third-party/claude-desktop/move-to-claude-enterprise

Migrate Claude Desktop from a cloud provider such as Amazon Bedrock to Claude Enterprise and keep each user's local chats, sessions, projects, tasks, and skills

Move Claude Desktop from your cloud provider to Claude Enterprise. These steps call the app on your cloud provider Claude (third-party), and after the move Claude Desktop's own messages call it `your other Claude setup`. After a configuration change, each user's work migrates when they sign in to Claude Enterprise on the same computer. You choose one option: move everyone to Claude Enterprise, or let each user switch between your cloud provider and Claude Enterprise at sign-in.

To migrate:

1. Check [what is migrated](#what-is-migrated) and [which security controls stop applying](#what-changes-for-your-security-controls).
2. [Prepare your computers and your organization's settings](#before-you-begin).
3. [Change the configuration](#migrate-your-fleet), on a few computers first.
4. Send users the [steps for each user](#steps-for-each-user).
5. [Check that each computer has finished migrating](#check-whether-a-computer-has-finished-migrating).

![Flow diagram: IT updates Claude Desktop, turns on two skills settings, and changes the configuration. Cloud provider controls don't apply in Claude Enterprise. Each user signs in to Claude Enterprise. Claude Desktop migrates earlier work (chats, sessions, projects, scheduled tasks), then adds skills, plugins, extensions, and local MCP servers. The user approves tools in scheduled tasks, adds their instructions and memory, and checks their skills.](https://mintcdn.com/claude-ai/C_MTUdJ2MQezIRgj/images/third-party/diagrams/move-to-claude-enterprise-flow.svg?fit=max\&auto=format\&n=C_MTUdJ2MQezIRgj\&q=85\&s=ee00e2da0e9d53a7cb6dc31015128713)

## What is migrated

The migration never changes or deletes the Claude (third-party) data. Nothing migrates until you turn the migration on, as described under [Migrate your fleet](#migrate-your-fleet).

**Migrated automatically:**

* Chats, which appear as tasks
* Tasks and projects, with their folders, except a few system or network folders and [folders that `allowedWorkspaceFolders` leaves out](#check-the-allowedworkspacefolders-list)
* Code sessions in folders that Claude Code on this computer trusts
* Scheduled tasks, on or off as before, except Code tasks in untrusted folders. Some scheduled tasks in the Claude tab can then [move to the cloud](#scheduled-tasks-that-move-to-the-cloud).
* Local MCP servers and desktop extensions, as before, except the desktop extensions that the **Not migrated** list names
* App preferences

**Migrated after one step:**

* Skills, and plugins users uploaded, after you turn on the [skills settings](#before-you-begin)
* Plugin marketplaces users added over HTTPS from github.com, gitlab.com, bitbucket.org, or a GitHub Enterprise host your organization connected to Claude, after the [skills settings](#before-you-begin). Claude must be able to access the repository. Users then install the plugins they want in [**Plugins**](https://claude.ai/customize/plugins) or **Customize > Plugins**, whichever the sidebar shows.
* Personal instructions the account doesn't have yet, after **Add instructions** in **Settings > Privacy > Import**
* [Memory](/docs/third-party/claude-desktop/data-storage#memory), after the [memory settings](#before-you-begin) and **Add to memory** in **Settings > Privacy > Import**. Claude saves what's useful to the user's memory, in its own words.
* Code sessions in untrusted folders on this computer, after the user trusts the folder and adds the sessions in **Settings > Privacy > Import**

**Migrated where Anthropic has turned on memory migration for your organization:**

* [Memory](/docs/third-party/claude-desktop/data-storage#memory) and [project memory](/docs/third-party/claude-desktop/data-storage#project-memory), copied word for word onto the same computer, as described under [How memory migrates](#how-memory-migrates)

**Not migrated:**

* Remote connectors, other plugin marketplaces, and plugins users didn't upload. Set them up again.
* Desktop extensions that users installed from the extension directory, and desktop extensions that have `"type": "uv"` under `server` in their `manifest.json`. An extension of this type downloads its Python packages with the uv tool when it is installed. Users can add both kinds again in **Settings > Desktop app > Extensions**, if your organization's extension policy allows them. To add an extension that came from a `.mcpb` file, the user needs that file.
* All desktop extensions, when desktop extensions are off for your organization, or when your Claude Enterprise configuration sets `isDesktopExtensionEnabled` to `false`, `isDesktopExtensionSignatureRequired` to `true`, or `developerModeEnabled` to `false`.
* Desktop extension settings that are marked sensitive, such as API keys. If the user had typed a value into such a setting, Claude installs the extension but leaves it off and notifies the user. The user types the value again in **Settings > Desktop app > Extensions** and then turns the extension on.
* The on/off switches of a desktop extension's tools. Users set them again after the migration.
* Skills with plugin components or an unreadable header, or over about 10 MB or 200 files
* Scheduled Code tasks in folders Claude Code doesn't trust
* Code sessions on SSH hosts, unless Claude Code on this computer trusts the session's matching folder in the user's home folder. For example, for a session in `/home/alice/work/repo` on the host, the matching folder is `~/work/repo` on this computer. Sessions that don't migrate stay in the Claude (third-party) data and on the host. A migrated session is a session on this computer, not on the host. The following sessions never migrate, even when the matching folder is trusted:
  * On a Mac, sessions in host folders under `/home`
  * Sessions in which the user continued an earlier conversation on the host with `/resume`, and sessions forked from those sessions
* A few system or network folders. The user can attach most of them again.
* Session and project folders that [`allowedWorkspaceFolders` leaves out](#check-the-allowedworkspacefolders-list)
* Live artifacts (interactive pages). The **Artifacts** page in Claude Enterprise doesn't list them. Their files stay on the computer, by default in [`~/Claude/`](/docs/third-party/claude-desktop/data-storage#data-shared-with-standard-claude-desktop).
* [Designs and slide decks](/docs/third-party/claude-desktop/design-and-slides), and design systems that users added on their computers. They stay on the computer, in the [application-data directory](/docs/third-party/claude-desktop/data-storage#where-data-lives) of Claude (third-party). If you move everyone to Claude Enterprise, first have users [export the designs and decks they need](#before-you-begin).
* [Project memory](/docs/third-party/claude-desktop/data-storage#project-memory), unless Anthropic has turned on the [migration of memory](#how-memory-migrates) for your organization. Where that migration is off, a migrated project starts without the memory that Claude kept for it in Claude (third-party), and **Notes from Cowork** in **Settings > Privacy > Import** doesn't include it.

Migrated sessions stay on the computer and don't sync to claude.ai. Continuing one sends its content to Anthropic. Uploaded skills, added instructions, added memory, plugin marketplaces, and the tool on/off switches of local MCP servers other than desktop extensions go to the user's account. Claude also sends standard usage data.

If [**Chat and Cowork unified**](https://support.claude.com/en/articles/17444462-set-up-and-manage-the-new-unified-claude-experience-for-your-enterprise-organization) is on for a user, Claude Desktop also moves their local projects to their Claude account, migrated ones included. A project's details, such as its name, description, and instructions, go to the user's Claude account, and its folders, files, and sessions stay on the computer. See [Local projects moved to your Claude account](https://support.claude.com/en/articles/14116274-organize-your-tasks-with-projects-in-claude-cowork#h_6a11f1ee1d). Claude Desktop can also move the user's scheduled tasks in the Claude tab, as described under [Scheduled tasks that move to the cloud](#scheduled-tasks-that-move-to-the-cloud).

### Scheduled tasks that move to the cloud

If a user can run tasks in the cloud, for example because [**Chat and Cowork unified**](https://support.claude.com/en/articles/17444462-set-up-and-manage-the-new-unified-claude-experience-for-your-enterprise-organization) is on for them, Claude Desktop can move their scheduled tasks in the Claude tab that are on, migrated tasks included, to run in your Claude Enterprise organization in the cloud. The move happens in the background. The user isn't asked first, and sees the change in the app afterward. If your organization has the [HIPAA configuration](/docs/cowork/hipaa-setup) applied, Claude Desktop doesn't move any tasks.

* **What leaves the computer**: the task's settings, such as its name, prompt, model, and schedule, and the paths of any folders and files the task uses, but not the files themselves. A paused copy of the task stays on the computer.
* **What a moved task's runs do**: each run reaches the task's folders through Claude Desktop on the user's computer, which must be open. A run can read and change files in those folders, and run commands on them in the sandbox on that computer. The contents of files that a run reads go to Anthropic.
* **Approvals during a run**: a run reads, changes, and runs commands on files in the task's folders without waiting for anyone's approval, whatever the task's permission mode. It deletes files there only after a person approves. A migrated task that uses folders or files on the computer arrives set to **Manually approve** and, where your organization allows the [**Automatically approve**](https://code.claude.com/docs/en/permission-modes#eliminate-prompts-with-auto-mode) mode, switches to **Automatically approve** when it moves.
* **How to keep tasks on users' computers**: before users first sign in to Claude Enterprise, in [**Organization settings > Capabilities**](https://claude.ai/admin-settings/capabilities#claude-code-routines), turn off the **Scheduled tasks** toggle. Members then can't use tasks that run in the cloud on a schedule or from a webhook, whether from Claude or Claude Code. If you turn the toggle off later, tasks that already moved stop running, and their copies on the computers stay paused.

### How memory migrates

Anthropic turns on this part of the migration separately for each organization, and your Anthropic account team can tell you whether it's on for your organization. It runs only on computers where `importThirdPartyHistoryIntoOrgUUID` is deployed. On your side, deploying the key is the only approval, and Claude doesn't ask users first. If Anthropic turns it on after a computer has migrated, Claude still copies the memory on that computer, as long as the key is still deployed. With this part of the migration on:

* **What Claude copies**: the memory notes that Claude kept for the user in Claude (third-party), and the project memory of migrated projects. Claude copies the notes word for word, and the user doesn't choose or review them first.
* **Where the copies go**: into Claude Enterprise on the same computer, as the user's memory on that computer and as each migrated project's memory. Tasks in Claude Enterprise can read the copied notes, so the content of the notes can reach Anthropic with those tasks. This copy is separate from **Add to memory** in **Settings > Privacy > Import**, which saves notes to the user's Claude account in Claude's own words.
* **What Claude doesn't copy**: if the **Use memory in sessions** toggle in **Settings > Your Claude** is off in Claude (third-party) when Claude Desktop runs this copy, Claude copies no memory for that user and doesn't try again, even if the user turns the setting on later. Among other things, Claude also leaves out the user's **Instructions for Claude**, a note with the same name as one already in Claude Enterprise on that computer, memory that Claude can't confirm belongs to your organization, and the memory of a project whose memory Claude Desktop has already started to move to the user's Claude account.
* **Afterward**: with **Chat and Cowork unified** on, Claude Desktop can move migrated projects to the user's Claude account, starting soon after the user first opens Claude Enterprise.
  * **If the user's memory setting in Claude Enterprise is on when a project moves**: Claude Desktop 6.6395.0 or later first waits, for up to 30 days, until this copy has run. The project's memory, including the copied notes, then goes to the account with the project.
  * **If the user's memory setting is off**: the project moves without its memory, and the memory stays in Claude Enterprise on the computer. Anthropic can also turn on a later upload of that memory for your organization. With the later upload on, Claude Desktop 7.37095.0 or later adds the memory to the project in the user's Claude account once memory is on for the user. Claude Desktop doesn't add the memory if the user has shared or archived the project since it moved.
  * **In a HIPAA-ready organization**: a migrated project's memory doesn't go to the user's Claude account, whether the memory setting is on or off.

## Before you begin

1. **Keep idle chats and sessions.** If you set `chatSessionRetentionDays`, `taskSessionRetentionDays`, or `codeSessionRetentionDays`, Claude Desktop deletes chats and sessions that nobody has used for that many days. Deleted chats and sessions can't migrate. To keep idle chats and sessions so that they can migrate, set all three keys to `3650` before you update Claude Desktop. If your configuration has `coworkSessionRetentionDays`, the earlier name of `taskSessionRetentionDays`, set the value under that name. If it has both names, set both values. If your settings come from a bootstrap server or a Claude apps gateway, set the keys there. On a Claude apps gateway, use the name `coworkSessionRetentionDays`, and set the keys in the catch-all policy and in every other policy that sets any of them, as described under [Keep sessions for some users](/docs/third-party/claude-desktop/data-storage#keep-sessions-for-some-users).
2. **Update Claude Desktop.** Update every computer to Claude Desktop 4.16336.0 or later before the configuration change. Each user's work migrates on the version installed when they first open Claude Enterprise after the change. A computer that migrated on an earlier release writes the [status file](#check-whether-a-computer-has-finished-migrating) after it updates, if `importThirdPartyHistoryIntoOrgUUID` is still deployed. A computer that migrated before 3.1623.0 also adds plugin marketplaces after it updates, but doesn't add folders to the sessions and projects that it already migrated. If a user moved to a new computer with a [Claude Desktop export](/docs/third-party/claude-desktop/move-to-new-device#move-data-with-an-export), update the new computer to 5.11492.0 or later before the configuration change. Earlier releases don't migrate the export's scheduled tasks, its projects that have no sessions, or the project instructions that the user accepted. Where Anthropic has turned on the [migration of memory](#how-memory-migrates) for your organization, update every computer to 6.6395.0 or later. Earlier releases can move a migrated project to the user's Claude account before Claude copies its memory, and then the project's memory isn't copied.
3. **Turn on the skills settings.** In [**Organization settings > Plugins & skills > Policy**](https://claude.ai/admin-settings/skills?tab=policy), turn on **User-created skills** and **Skill and plugin security scanning**. For custom roles, also give them the skills permissions in [**Organization settings > Roles**](https://claude.ai/admin-settings/roles). Skills need both settings. Plugins and plugin marketplaces need only **User-created skills**.
4. **Turn on memory.** For tasks to use each user's memory, turn on **Memory** and [**Chat and Cowork unified**](https://support.claude.com/en/articles/17444462-set-up-and-manage-the-new-unified-claude-experience-for-your-enterprise-organization) in [**Organization settings > Capabilities**](https://claude.ai/admin-settings/capabilities). Users turn on memory for themselves. When **Chat and Cowork unified** is on, Claude Desktop also moves each user's local projects to their Claude account and can move their [scheduled tasks in the Claude tab to the cloud](#scheduled-tasks-that-move-to-the-cloud), as described under [What is migrated](#what-is-migrated). Where Anthropic has turned on the [migration of memory](#how-memory-migrates) for your organization, make sure that each user's memory is on before they first open Claude Enterprise. Claude Desktop can start to move their migrated projects to their Claude account within minutes after that. A project that moves while the user's memory is off goes without its memory, as described under [How memory migrates](#how-memory-migrates). Unless memory is already on for your users, have them turn it on at claude.ai in a browser first, as the [steps for each user](#steps-for-each-user) describe.
5. **Replace the controls** listed in [What changes for your security controls](#what-changes-for-your-security-controls).
6. **Check the folder list.** If you set `allowedWorkspaceFolders`, follow [Check the `allowedWorkspaceFolders` list](#check-the-allowedworkspacefolders-list).
7. **Export designs and slide decks.** If you move everyone to Claude Enterprise, have users [export the designs and decks they need](/docs/third-party/claude-desktop/design-and-slides#use-design-and-slides) to files before the configuration change.

Special cases:

* If you turned memory off with `mcp__memory` in [`disabledBuiltinTools`](/docs/third-party/claude-desktop/configuration#disabledbuiltintools), keep that entry in the policy or profile so that Claude doesn't copy the memory notes. If your bootstrap server sends the entry, copy the entry into the policy or profile. To migrate memory instead, remove the entry and have users restart Claude (third-party) before the configuration change. Claude also skips the [migration of memory](#how-memory-migrates) on a computer whose Claude Code managed settings set `autoMemoryEnabled` to `false`. Skipping memory with either setting requires Claude Desktop 20.24353.0 or later.
* If you use a [Claude apps gateway](https://code.claude.com/docs/en/claude-apps-gateway), keep it running until every user has migrated and Claude Code no longer uses it on any computer. To stop Claude Code from using the gateway, follow the step for Claude Code's managed settings under [Migrate your fleet](#migrate-your-fleet).
* If the policy or profile that carries your Claude settings sets [`requireCoworkFullVmSandbox`](/docs/third-party/claude-desktop/configuration#requirecoworkfullvmsandbox) to `true`, Claude Enterprise applies the key, although Claude (third-party) ignores it. Tasks then run only in the VM sandbox, and the migration waits until you remove the key. Remove the key as part of the configuration change, and keep it removed afterward. If you set it again, users can't continue their migrated tasks. If your organization needs tasks to run only in the VM sandbox in Claude Enterprise, ask your Anthropic account team before you migrate.
* If your organization needs HIPAA, make it HIPAA-ready before users first sign in. A HIPAA-ready organization migrates no skills, local MCP servers, extensions, plugins, or plugin marketplaces. In **Settings > Privacy > Import**, its users see no instructions or **Notes from Cowork** to add. Where Anthropic has turned on the [migration of memory](#how-memory-migrates) for a HIPAA-ready organization, Claude still copies memory and project memory into Claude Enterprise on the same computer, and tasks there can send the copied notes to Anthropic. In a HIPAA-ready organization, a project's memory doesn't go to the user's Claude account later.
* If your organization has the [HIPAA configuration](/docs/cowork/hipaa-setup#when-claude-desktop-deletes-cowork-tasks) applied, Claude Desktop deletes migrated chats, tasks, and Code sessions that are inactive for more than `cleanupPeriodDays` days (30 by default), starred ones included. For chats and tasks, the inactive days count from the migration. For a Code session, they count from its last activity in Claude (third-party), so Claude Desktop deletes Code sessions that were already inactive that long at its first check after the migration. Users see no message. The deletion removes only the copies in Claude Enterprise and doesn't touch the Claude (third-party) data on the computer.
* If **Skill and plugin security scanning** is locked off for your organization for a reason other than HIPAA, such as zero data retention or customer-managed encryption keys, skills don't migrate, but plugins and plugin marketplaces do. **Settings > Privacy > Import** doesn't offer the skills. Tell users to upload them in **Customize > Skills** instead.
* With the MSIX install on Windows versions before Windows 11 (build 22000), for example on Windows 10, update Claude in place. Uninstalling or resetting it can delete the [Claude (third-party) data](/docs/third-party/claude-desktop/data-storage#other-data-locations-on-windows).
* On Linux, where Claude Desktop is in [beta](https://code.claude.com/docs/en/desktop-linux), the same steps apply, with the keys as JSON in the root-owned file [`/etc/claude-desktop/managed-settings.json`](/docs/third-party/claude-desktop/configuration-format#the-linux-configuration-file). If that file doesn't meet the ownership and permission rules described there, Claude ignores every key in it. Use an unlocked desktop keyring on each computer, such as GNOME Keyring or KDE Wallet, so that Claude can protect what it saves.

### Check the `allowedWorkspaceFolders` list

Unlike most cloud provider keys, [`allowedWorkspaceFolders`](/docs/third-party/claude-desktop/configuration#allowedworkspacefolders) also applies in Claude Enterprise, and it limits which folders the migration brings. This applies to a list in the policy or profile itself. A list that only your bootstrap server sends doesn't reach Claude Enterprise until you copy it into the policy or profile.

Tasks in Claude Enterprise open without folders that are outside the list. The migration handles those folders this way:

* **Sessions** arrive without them
* **Projects** arrive with a new, empty folder instead, in the `Projects` folder of the [Claude files folder](/docs/third-party/claude-desktop/data-storage#data-shared-with-standard-claude-desktop)
* **Projects that are already directly inside that `Projects` folder** keep their folder, and projects that had no folder get one there
* **Scheduled tasks and Code sessions** keep their folders, but can't work in a folder that is outside the list

The files stay where they were. Changing or removing the list later doesn't bring back the folders that the migration left out, so users have to attach them again.

When the migration leaves folders out, `gaps` in the [status file](#check-whether-a-computer-has-finished-migrating) lists `sessions`, `projects`, or both. Claude also writes a warning with the words `left one or more folders unconnected` to `main.log`. The warning counts the folders but doesn't name them. A migration that ran on a release before Claude Desktop 7.37095.0 didn't write these `gaps` entries or this warning, so an empty `gaps` from that migration doesn't show that every folder arrived.

Before the configuration change, make the list cover the folders that hold users' work, but don't list a home folder:

* **Claude files folder**: by default `~/Claude`, or `~/Documents/Claude` on older installs. In Claude (third-party), **Settings > Desktop app** shows it under **Storage folder**. If the list doesn't cover it, sessions open without the project folders inside it.
* **Environment variables**: if the only entry uses a variable, such as `%OneDriveCommercial%`, that isn't set when Claude starts, Claude allows no folder, and the migration treats every folder as outside the list.

If users' work is in folders that you won't list, or you can't tell, keep the key out of the policy or profile for now. Until you add the key, it limits no folders in Claude Enterprise and doesn't turn on the command sandbox in Code sessions. Add it to a computer after its users have [finished migrating](#check-whether-a-computer-has-finished-migrating). From then on, sessions that run on the computer open without folders that are outside the list, so first have users move that work into a listed folder and attach it.

A list that you set under [**Allow workspace folders**](https://support.claude.com/en/articles/12622667-enterprise-configuration-for-claude-desktop) in [**Organization settings > Capabilities**](https://claude.ai/admin-settings/capabilities) can limit the migration in the same way. If you keep the key out, don't choose **Allow only the folders on the list** or turn the setting off until all users have [finished migrating](#check-whether-a-computer-has-finished-migrating).

## What changes for your security controls

While a user works in Claude Enterprise, most of your cloud provider settings in the [configuration reference](/docs/third-party/claude-desktop/configuration) don't apply to them, including permission, plugin, and browser limits. Claude shows no warning, even if the keys stay deployed. Set up replacements first:

* Telemetry and network egress of tasks: your organization settings.
* Code sessions' telemetry, SSH host limits (any host is allowed until you set a list), and session retention (`cleanupPeriodDays`): Claude Code's managed settings.
* Remote [managed MCP servers](/docs/third-party/claude-desktop/configuration#managedmcpservers): add them as connectors. The Microsoft 365 connector keeps working.

Telemetry opt-outs, the egress list for Code sessions, and locally run managed MCP servers have no replacement. The retention of tasks has no replacement unless your organization has the HIPAA configuration applied. In that case, `cleanupPeriodDays` also applies to tasks, including migrated chats, as described under the special cases in [Before you begin](#before-you-begin). Migrated plugins aren't scanned. Migrated skills and plugins arrive on or off as before, with their hooks and tool permissions.

The command sandbox in Code sessions stays on only where the policy or profile itself sets [`allowedWorkspaceFolders`](/docs/third-party/claude-desktop/configuration#allowedworkspacefolders). The same list decides which folders tasks keep, as described under [Check the `allowedWorkspaceFolders` list](#check-the-allowedworkspacefolders-list).

## Migrate your fleet

Update the policy or profile that carries your Claude settings: an `HKEY_LOCAL_MACHINE` policy on Windows (not `HKEY_CURRENT_USER`), a [configuration profile](/docs/third-party/claude-desktop/mdm) on macOS, or the root-owned [`/etc/claude-desktop/managed-settings.json`](/docs/third-party/claude-desktop/configuration-format#the-linux-configuration-file) on Linux.

**1. Remove or keep the cloud provider keys**

Choose one option for the keys that connect Claude to your cloud provider, such as keys that start with `inference` or `bootstrap`:

* **To move everyone to Claude Enterprise**, remove those keys. Also remove [`disableDeploymentModeChooser`](/docs/third-party/claude-desktop/configuration#disabledeploymentmodechooser), [`deploymentMode`](/docs/third-party/claude-desktop/mdm#restrict-a-device-to-one-deployment-mode), and [`deploymentOrganizationUuid`](/docs/third-party/claude-desktop/configuration#deploymentorganizationuuid). If your settings come from a [bootstrap server](/docs/third-party/claude-desktop/bootstrap), copy the keys you want to keep into the policy or profile itself.
* **To let each user switch between your cloud provider and Claude Enterprise**, keep those keys and `deploymentOrganizationUuid`. They must be in the same `HKEY_LOCAL_MACHINE` policy or configuration profile as `importThirdPartyHistoryIntoOrgUUID`, because on Windows Claude [reads one policy location](/docs/third-party/claude-desktop/mdm#4-deploy-the-configuration).

  Make sure [`disableDeploymentModeChooser`](/docs/third-party/claude-desktop/configuration#disabledeploymentmodechooser) isn't set in the policy or profile, or by your bootstrap server, and that [`deploymentMode`](/docs/third-party/claude-desktop/mdm#restrict-a-device-to-one-deployment-mode) is unset or `any`. Claude's welcome screen then offers **Or sign in with Claude.ai**.

  Your cloud provider settings still apply while a user works with your cloud provider. With your cloud provider and with Claude Enterprise, Claude uses some of the same folders on the computer, as described under [Data shared with standard Claude Desktop](/docs/third-party/claude-desktop/data-storage#data-shared-with-standard-claude-desktop).

For either option:

* Remove `requireCoworkFullVmSandbox`, unless your organization needs tasks to run only in the VM sandbox, as described under the special cases in [Before you begin](#before-you-begin).
* Before you keep `allowedWorkspaceFolders` or copy it from a bootstrap server, [check the list](#check-the-allowedworkspacefolders-list).
* Leave other keys in place. In Claude Enterprise, the desktop extensions feature is on unless [`isDesktopExtensionEnabled`](/docs/third-party/claude-desktop/configuration#isdesktopextensionenabled) is set to `false`.

**2. Set your organization ID**

For either option, copy the **Organization ID** from [**Organization settings > Organization and access**](https://claude.ai/admin-settings/organization). Set `importThirdPartyHistoryIntoOrgUUID` to this ID without braces, and in the registry or a profile without quotation marks. To keep Claude on these computers from using another organization or a personal account, where nothing migrates, you can also set `forceLoginOrgUUID` to the same ID. The app then blocks Claude accounts that aren't in that organization.

If you keep the cloud provider keys and users click **Sign in with Claude Console**, also add to `forceLoginOrgUUID` the ID of each Claude Console organization that you allow, as described under [Limit Claude Console sign-in to your organizations](/docs/third-party/claude-desktop/claude-api#limit-claude-console-sign-in-to-your-organizations).

> [tab] Windows
>
> Run these commands in an elevated PowerShell window:
>
> ```powershell theme={null}
> reg add "HKLM\SOFTWARE\Policies\Claude" /v importThirdPartyHistoryIntoOrgUUID /t REG_SZ /d "YOUR-ORGANIZATION-UUID" /f
> # Optional: keeps these computers on this organization
> reg add "HKLM\SOFTWARE\Policies\Claude" /v forceLoginOrgUUID /t REG_SZ /d "YOUR-ORGANIZATION-UUID" /f
> ```

> [tab] macOS
>
> Add these keys to a custom settings payload for the preference domain `com.anthropic.claudefordesktop`:
>
> ```xml theme={null}
> <key>importThirdPartyHistoryIntoOrgUUID</key>
> <string>YOUR-ORGANIZATION-UUID</string>
> <!-- Optional: keeps these computers on this organization -->
> <key>forceLoginOrgUUID</key>
> <string>YOUR-ORGANIZATION-UUID</string>
> ```

> [tab] Linux
>
> Add these keys at the top level of the existing object in `/etc/claude-desktop/managed-settings.json`, next to your other keys, with the ID in quotation marks as a JSON string. `forceLoginOrgUUID` is optional:
>
> ```json theme={null}
> {
>   "importThirdPartyHistoryIntoOrgUUID": "YOUR-ORGANIZATION-UUID",
>   "forceLoginOrgUUID": "YOUR-ORGANIZATION-UUID"
> }
> ```

**3. Check Claude Code's managed settings**

Claude Code has its own [managed settings](https://code.claude.com/docs/en/managed-settings#where-each-mechanism-stores-the-policy), separate from Claude Desktop's configuration. On Windows, for example, they can be in the `Settings` value under `HKLM\SOFTWARE\Policies\ClaudeCode`, or in `managed-settings.json` and the `managed-settings.d` folder in `C:\Program Files\ClaudeCode\`.

If you use a [Claude apps gateway](https://code.claude.com/docs/en/claude-apps-gateway), Code in Claude Enterprise can go on using it. This happens if Claude Code's managed settings set `forceLoginMethod` to `"gateway"` or set `forceLoginGatewayUrl`. It also happens if the computer has no Claude Code managed settings and the user signed in to the Claude apps gateway in Claude Code.

* **To move everyone to Claude Enterprise**, remove both keys from every place that sets them, and leave the other keys in place. If Claude Code then has no managed settings on the computer, add one: set `parentSettingsBehavior` to `"merge"`.
* **To let each user switch**, keep both keys if your gateway policy puts its Claude Code settings under the [`code`](https://code.claude.com/docs/en/claude-apps-gateway-config#apply-code-settings-in-the-code-tab) key, because Code sessions with your cloud provider need them in that case. Code sessions in Claude Enterprise then also use the Claude apps gateway. If your gateway policy doesn't use the `code` key, remove both keys as for moving everyone.

After you remove both keys, Claude Code in a terminal also stops using the Claude apps gateway and asks users to sign in again. This includes users who keep working with your cloud provider.

If Claude Code's managed settings set [`allowedProviders`](https://code.claude.com/docs/en/settings-reference#allowedproviders), make sure the list includes `"anthropic"`. Tasks need this value to start in Claude Enterprise, and so do Code sessions and Claude Code in a terminal that don't use the Claude apps gateway.

After you remove both keys or add `"anthropic"` to the list, Claude Code in a terminal also accepts sign-ins from Anthropic accounts outside your organization. To limit these sign-ins, see [Restrict login to your organization](https://code.claude.com/docs/en/authentication#restrict-login-to-your-organization).

**4. Roll out in stages**

Deploy to a few computers on each operating system, then to the rest. If the policy or profile sets `allowedWorkspaceFolders`, first open a migrated project and a session in it on those few computers, and check that their files are there. Send users the [steps for each user](#steps-for-each-user).

Afterward, keep `importThirdPartyHistoryIntoOrgUUID` deployed and keep the Claude (third-party) data. **Settings > Privacy > Import** needs both. Work done in Claude Enterprise stays there and doesn't appear in Claude (third-party).

### Roll back the migration

To roll everyone back, restore your earlier configuration, Claude Code's managed settings included. If users could switch, also set [`deploymentMode`](/docs/third-party/claude-desktop/mdm#restrict-a-device-to-one-deployment-mode) to `3p` and `disableDeploymentModeChooser` to `true` in the policy or profile. Claude then opens with your cloud provider for everyone.

### Nothing migrated

Claude shows no error on screen when nothing migrates. The app's `main.log` usually gives the reason. Check for each of these causes:

* `importThirdPartyHistoryIntoOrgUUID` didn't arrive as a device policy.
* Claude opened with your cloud provider instead of asking the user to sign in to Claude Enterprise. If you removed the cloud provider keys, one of them is still set. If you kept them, the user didn't click **Or sign in with Claude.ai** yet.
* The user signed in to another organization.
* Tasks run only in the VM sandbox in Claude Enterprise, so the migration waits. Claude doesn't show **Import** in **Settings > Privacy**, and writes `Cowork is not in host-loop mode` to `main.log` each time it opens. If [`requireCoworkFullVmSandbox`](/docs/third-party/claude-desktop/configuration#requirecoworkfullvmsandbox) is in the policy or profile, remove it as described under the special cases in [Before you begin](#before-you-begin), then have the user quit Claude fully and open it again. If the key isn't there, ask your Anthropic account team.
* If you kept the cloud provider keys and the welcome screen doesn't show **Or sign in with Claude.ai**, `disableDeploymentModeChooser` is still set or `deploymentMode` is `3p`. Remove both keys from the policy or profile, and `disableDeploymentModeChooser` from what your bootstrap server returns.
* On Linux, Claude rejected `/etc/claude-desktop/managed-settings.json`, for example because of its ownership, its permissions, or invalid JSON, and read none of its keys. Search `main.log` in `~/.config/Claude/logs/` for `managed-settings.json`.

### Check whether a computer has finished migrating

Claude Desktop 4.16336.0 and later write a status file, `history-import-status.json`, for each user and update it during the migration. The file's `schemaVersion` is `1`. Read it with a device-management script from the user's Claude data folder. This is the `Claude` folder that Claude Enterprise uses, not the `Claude-3p` folder:

* macOS: `~/Library/Application Support/Claude/`
* Windows: `%APPDATA%\Claude\`
* Windows, with the MSIX installer from Anthropic: `%LOCALAPPDATA%\Packages\Claude_pzs8sxrjxfjjc\LocalCache\Roaming\Claude\`, or `%LOCALAPPDATA%\Claude-Data\claude_pzs8sxrjxfjjc\` on computers where Claude moved its data out of the package
* Linux: `~/.config/Claude/`

A script that runs as SYSTEM or root must read each user's own folder.

Claude adds an entry under `imports` when a Claude account signs in to your organization in that Windows, macOS, or Linux user account. Each entry gives its `account` and `organization` IDs in lowercase. Check the entries whose `organization` is your organization ID. If there is no such entry, the user hasn't signed in to your organization yet, Anthropic has paused the migration, or one of the causes under [Nothing migrated](#nothing-migrated) applies. Each entry has:

* `state`:
  * `complete`: every migration step that applies on this computer has run. `completedAt` is the time Claude first found the entry complete.
  * `in_progress`: `pending` lists the steps that haven't run yet.
  * `nothing_to_copy`: Claude has nothing to migrate, and doesn't run the steps left in `pending`. `reason` says why.
  * `unknown`: Claude can't read its own record of the migration, and stops the migration for this user. Ask your Anthropic account team.
* `reason`, with `nothing_to_copy` or `unknown`:
  * `no_third_party_profile`: this user account has no Claude (third-party) chats or sessions folder.
  * `third_party_profile_removed`: that folder was removed after the migration began.
  * `third_party_profile_not_recognized`: Claude can't confirm that the folder belongs to Claude (third-party).
  * `no_third_party_sessions`: the folder holds no chats or sessions that Claude offers to migrate.
  * `import_record_unreadable`: the reason for `unknown`.
* `gaps`: the steps that found something and couldn't migrate all of it, such as a plugin that Claude couldn't install or local MCP servers left for **Settings > Privacy > Import**. A `complete` entry can still list gaps. If a user later uses **Settings > Privacy > Import** to add items that a step left behind, Claude doesn't remove the step from `gaps`. `gaps` never lists chats that a user starts with your cloud provider after the migration. It also never lists Code sessions that Claude doesn't offer to migrate, such as sessions in untrusted folders, or sessions on an SSH host whose matching folder on this computer isn't trusted. `null` means that an earlier release started the migration for this entry and didn't record gaps.
  * `memory`: some memory stays only in the Claude (third-party) data.
* `pending` and `gaps` use Claude's step names, such as `sessions`, `projects`, `scheduledTasks`, `memory`, `skills`, `plugins`, and `extensions`.

An entry has finished when its `state` is `complete` or `nothing_to_copy`. A computer has finished when it has at least one entry for your organization and every such entry has finished. After that, keep `importThirdPartyHistoryIntoOrgUUID` deployed and keep the Claude (third-party) data, even when `gaps` is empty. **Settings > Privacy > Import** needs both.

A finished entry can change later. A Claude Desktop update, or a new step that Anthropic turns on, can change a `complete` entry back to `in_progress`. An entry with `no_third_party_profile` or `no_third_party_sessions` changes if the user later creates chats or sessions with your cloud provider.

An entry can stay `in_progress`:

* Until the user opens Claude again
* While tasks run only in the VM sandbox, as described under [Nothing migrated](#nothing-migrated)
* While the [skills settings](#before-you-begin) are off
* While Anthropic has paused a step

Where **Skill and plugin security scanning** is locked off for a reason other than HIPAA, such as zero data retention or customer-managed encryption keys, an entry stays `in_progress` with only `skills` in `pending`. The entry stays like this even when the user's Claude (third-party) folder has no chats or sessions. Count this entry as finished.

In a HIPAA-ready organization, Claude Desktop 18.19841.0 and later doesn't leave the `skills`, `plugins`, and `marketplaces` steps in `pending`. Before Claude Desktop 18.19841.0, a HIPAA-ready organization's entry stays `in_progress` with `skills` in `pending`, and `pending` can also list `plugins` and `marketplaces`. When `pending` lists no other steps, count the entry as finished.

If you delete the file, Claude writes it again the next time Claude opens signed in to your organization.

## Steps for each user

If your IT team asked you to turn on memory first, sign in to [claude.ai](https://claude.ai) in a browser with your company account, and turn on [memory](https://support.claude.com/en/articles/11817273-use-claude-s-chat-search-and-memory-to-build-on-previous-context#h_c9b905eb3f) in your settings. Then:

1. Quit Claude fully, including from the menu bar or system tray. Then open it again.
2. If Claude opens as before instead of asking you to sign in to Claude Enterprise, choose **Log out** from the account menu. Then, on the welcome screen, click **Or sign in with Claude.ai**. Claude restarts.
3. Sign in to your company's Claude Enterprise organization on this computer, in the same Windows, macOS, or Linux user account as before. If macOS asks for access to Documents, allow it, so that scheduled tasks can migrate.

Your chats (now tasks), sessions, projects, and scheduled tasks appear. Your Claude (third-party) work doesn't change. Then:

* If a scheduled task asks to use a tool, choose **Allow for all scheduled runs**.
* If a session or project is missing its folder, your files are still where they were. Attach the folder again. If Claude refuses it, ask your IT team which folders are allowed, and move the files there.
* On Windows, a migrated project can list a folder inside the Claude app's own data folder. Claude leaves such a folder out of every session in the project and doesn't show a message. To check a project, open it and hold the pointer over each folder name under **Context**. If the path of a folder contains `cowork-user-files\Projects`, add the folder that you want to use under **Context**. Then move any files from the incorrect folder into the new folder, and remove the incorrect folder from the project.
* Turn on [memory](https://support.claude.com/en/articles/11817273-use-claude-s-chat-search-and-memory-to-build-on-previous-context#h_c9b905eb3f) in your settings, if it isn't on yet. You can add **Notes from Cowork** to your memory only while memory is on.
* In **Settings > Privacy > Import**, click **Add instructions** for each set of instructions listed, **Add to memory** until **Notes from Cowork** disappears, and **Import…** if a skill is missing from **Plugins** or **Customize > Skills**, whichever your sidebar shows. Claude may leave out notes on how it should respond, so add those to your [instructions](https://support.claude.com/en/articles/10185728-understanding-claude-s-personalization-features).
* Set up remote connectors and any missing plugin marketplaces again, install the plugins you want in [**Plugins**](https://claude.ai/customize/plugins) or **Customize > Plugins**, whichever your sidebar shows, and add any keys or sign-ins your plugins and extensions need.

If your IT team kept your cloud provider available, you can switch between it and Claude Enterprise:

* **To go back to your cloud provider**, choose **Log out** from the account menu, then quit Claude and open it again. Claude opens with your cloud provider whenever you start it while logged out of Claude Enterprise. Sign in to your cloud provider again if Claude asks. Your Claude Enterprise work is kept for when you return.
* **To return to Claude Enterprise**, choose **Log out** from the account menu. Then click **Or sign in with Claude.ai** on the welcome screen. Claude restarts. Sign in, and your work is where you left it. Projects and scheduled tasks that you created with your cloud provider also appear. In **Settings > Privacy > Import**, click **Import…** to add chats and sessions that you started with your cloud provider, and click **Add to memory** until **Notes from Cowork** disappears.

> [!WARNING]
>
> Don't click **Remove** on the home page banner or in **Settings > Privacy > Import**. It deletes your migrated chats, sessions, and projects, including any work you added after the migration.