# Move to a new device
Source: https://claude.com/docs/third-party/claude-desktop/move-to-new-device

Move a user's chats, tasks, projects, and other Claude Desktop on 3P data to a new device with an export and import, or by copying their folders

Claude Desktop on third-party (3P) keeps a user's conversations and settings [on the device](/docs/third-party/claude-desktop/data-storage). To take that data to a new device, use an export or a copy:

* **[Export and import](#move-data-with-an-export)**: an administrator turns on two settings. The user exports their data to a zip file on the old device and imports it on the new device.
* **[Copy the data](#move-data-with-a-copy)**: on devices that get their configuration from MDM (directly or through a [bootstrap server](/docs/third-party/claude-desktop/bootstrap)) or from the [Enterprise Admin Console](/docs/third-party/claude-desktop/admin-console), an administrator copies the user's [application-data directory](/docs/third-party/claude-desktop/data-storage#where-data-lives) and related folders to the same paths on the new device.

If you're moving your own data, ask your administrator which way your organization uses. Your data stays on the old device, so keep that device until you finish the move.

## When to use an export or a copy

Both ways need the same platform (macOS, Windows, or Linux) on both devices. A copy moves more data.

As an administrator, copy the data if:

* **The user's projects and scheduled tasks use many folders.** After an import, the user adds each folder again.
* **On Windows, the user's Code sessions or Code scheduled tasks use folders on a mapped network drive.** An import leaves out those sessions and tasks.
* **The user needs their live artifacts, or the comments on their designs and slide decks, on the new device.** An export leaves both out.
* **Your policies don't let users save their conversations and files to a zip file**
* **Claude Desktop doesn't open on the old device**, so the user can't start an export
* **You set `allowedOrganizationUuids`** under [`claudeAiImport`](/docs/third-party/claude-desktop/configuration#claudeaiimport), which turns off import from a file
* **The user has more than 20 GB of data or 5,000,000 files to export.** An export leaves out some of their files, or stops.

Use an export and import if:

* **The new device has a different OS user name or home-directory path.** A copy needs the same user name and path.
* **The user already works on the new device.** An import adds to their data, and a copy replaces it.

## Move data with an export

For an export, both devices need Claude Desktop 4.23118.0 or later, the same operating system (macOS, Windows, or Linux), and [the same organization](#requirements-for-the-new-device). If either device runs an earlier version, update it first. Otherwise, the export moves only sessions, their output files, and project names. Designs and slide decks need Claude Desktop 18.19841.0 or later on both devices.

After an administrator turns on export and import, the user does the remaining steps.

### Turn on export and import

Both settings are off by default. As an administrator, review [what can leave and enter a device](/docs/third-party/claude-desktop/data-storage#what-can-leave-and-enter-a-device), then turn them on:

* **Managed configuration**: set [`claudeAiImport`](/docs/third-party/claude-desktop/configuration#claudeaiimport) to `{"enabled": true, "exportEnabled": true}`, along with any fields you already set in it
* **[Enterprise Admin Console](/docs/third-party/claude-desktop/admin-console)**: go to the **Capabilities** page and turn on the **Enable import** and **Enable export for import on another device** switches under **Claude.ai data import**. To turn them on for some users, use a [per-group permission policy](/docs/third-party/claude-desktop/admin-console#per-group-permission-policies).

Then send the user [the export steps](#export-your-data-from-the-old-device). The old device keeps its data until you [remove it](/docs/third-party/claude-desktop/data-storage#removing-data).

### Export your data from the old device

Before you export, check the [requirements for both devices](#move-data-with-an-export) and [what an export moves](#what-a-claude-desktop-export-moves).

> [!WARNING]
>
> The zip file isn't encrypted. Anyone who opens it can read your data, including any passwords or API keys written in it. Keep the file private, and delete every copy when you no longer need it.

1. Go to **Settings > Import & export** and click **Export…**.
2. Select how far back to include sessions, then click **Export**. A design or slide deck made in a session that you leave out stays behind.
3. Choose where to save the zip file.
4. Check the last screen, which lists what the export left out.
5. Copy the zip file to the new device in a way that your organization allows.

![Export your data dialog with the date ranges Last 30 days, Last 90 days, and Everything, a count of 7 sessions, a list headed Export will include, a paragraph on what is not included, and Cancel and Export buttons.](https://mintcdn.com/claude-ai/N1iPOvc6aWC33eM5/images/third-party/import/export-dialog.png?fit=max\&auto=format\&n=N1iPOvc6aWC33eM5\&q=85\&s=55012d77e1e63bf4868f58bd7cbc6f71)

The export dialog, with the date range and what the export includes.

If the export shows an error or leaves out something that you need, see [Export problems](#export-problems).

### Import your data on the new device

Set up Claude Desktop on the new device first. The import adds to the data there and replaces nothing.

1. If you use the **Code** tab, copy the folders of your Code sessions and Code scheduled tasks to the same paths on the new device, or to the same place under your new home folder if its path changed. Then open each folder in the **Code** tab and click **Trust workspace**.
2. Go to **Settings > Import & export**, click **Import…**, click **Choose file…**, and select the zip file.
3. Continue to the **Review** step and click **Import**.
4. When Claude Desktop asks whether the file is your own export, click **Import as my own**. Click it only for a file that you made yourself. **Import sessions only** imports the sessions, and only the projects and attached files that they use.
5. If the file has local MCP servers, a second dialog lists up to five of them with their commands. If you click **Add**, Claude Desktop tries to start all the listed servers right away, so click it only if you recognize every command. If a message then says that a server couldn't start, close it and finish the import. If you click **Don’t add**, the rest of the import continues.
6. Note the folders that the last screen lists. Then look for these lists on that screen:
   * **Local MCP servers not imported yet**: import the same file again.
   * **Folders with Code sessions not imported yet**: repeat step 1 for those folders, then import the same file again.
   * **Artifacts not imported yet**: the sessions in which you made those designs and decks weren't imported. Import the same file again, and where the import asks how far back to include sessions, include those sessions.
   * **Artifacts already on this computer**: those designs and decks may have changes on the old device that weren't imported. To replace one, delete it under **Artifacts** on the new device, then import the same file again. The delete also removes its comments and any changes that you made on the new device.
7. Finish the setup:
   * Accept each project's instructions on [the project's page](/docs/third-party/claude-desktop/import#open-the-page-of-a-project).
   * Copy your folders, and add them again with **Add** next to **Folder** on the same page.
   * [Turn on the plugins, skills, and scheduled tasks that you want](#turn-on-imported-plugins-skills-and-scheduled-tasks).
   * [Set up your local MCP servers](#set-up-imported-local-mcp-servers).
   * Reconnect your connectors.

If something goes wrong, see [Import errors](#import-errors) or [Data is missing after an import](#data-is-missing-after-an-import).

If you import more than once:

* **The same file**: you don't get duplicates, unless the first import [couldn't copy a session's attached files or output files](#data-is-missing-after-an-import) or the [automatic copy](/docs/third-party/claude-desktop/import#automatic-import-of-earlier-third-party-sessions) has since copied the imported data to a new configuration.
* **A new export**: a session that changed on the old device since the last export arrives as a separate session.
* **Designs and slide decks**: if a design or slide deck is already on the new device, importing again doesn't update it, even if you changed it on the old device. When you import the same file again, a design or deck that you deleted on the new device comes back.

### Turn on imported plugins, skills, and scheduled tasks

Plugins, skills, and scheduled tasks from an export file are turned off, even if they were on before. The import's last screen names the ones that were on. Before you turn on a scheduled task, turn it off on the old device, or it runs on both devices.

Turn on the ones you want:

* **Plugins and skills**: go to **Plugins > Your plugins > Show all**. The ones that are turned off are under **Not active**. Enter any keys or settings a plugin needs.
* **Scheduled tasks in the Claude tab**: go to **Scheduled** in that tab. If a task used folders or files, choose them again.
* **Code scheduled tasks**: go to **Scheduled** in the **Code** tab

### Set up imported local MCP servers

The programs that the servers run don't move, and each server's command keeps the paths of the old device. Install the programs at the same paths, or change the paths in the config file. Tools that you blocked on the old device aren't blocked on the new one. To block them again, go to **Plugins > Your plugins > Show all**, select the server, and open the **Permissions** tab.

The export leaves the values of these servers' environment variables empty. Until you enter the values, a server might not work, or might run without a limit that you set in a variable. To enter the values or change a path:

1. Go to **Settings > Developer** and click **Edit config** to find the config file. If Settings has no **Developer** page, go to **Settings > Desktop app**, click **Manage** next to **Extensions**, and click **Edit config** under **Local MCP servers**.
2. Quit Claude Desktop. If you edit the file while the app is open, the app can overwrite your changes.
3. Open the file in a text editor, make your changes, and save it. The values are in the same file on the old device.
4. Open Claude Desktop again.

## Move data with a copy

As an administrator, you can copy a user's data on devices that get their configuration from MDM or the Enterprise Admin Console. A copy moves:

* Chats, tasks, and Code sessions
* Projects, project instructions, and memory
* Live artifacts (interactive pages), [designs and slide decks](/docs/third-party/claude-desktop/design-and-slides), and design systems that the user added
* Scheduled tasks, skills, and plugins
* Attached files
* Local MCP server settings and app preferences

### Requirements for the new device

On Windows with the MSIX installer, contact your Anthropic representative before you copy the data to the new device if at least one of these is true:

* The Windows build of one or both devices is below 22000 (for example, Windows 10)
* On the old device, the user's `C:\Users\<user>\AppData\Local\Packages\Claude_pzs8sxrjxfjjc\LocalCache` folder has a `Local\Claude-3p` or `Roaming\Claude-3p` folder

For a copy, the new device needs:

* The same platform (macOS, Windows, or Linux) and CPU architecture as the old device
* The same OS user name and home-directory path. Otherwise, Code sessions, scheduled tasks, plugins, and project folders stop working.
* The same organization as the old device:
  * **MDM**: the managed configuration in place before Claude Desktop launches. A profile that only points to a [bootstrap server](/docs/third-party/claude-desktop/bootstrap) counts as MDM. Both devices' managed configurations set the same [`deploymentOrganizationUuid`](/docs/third-party/claude-desktop/configuration#deploymentorganizationuuid), or neither sets it.
  * **Enterprise Admin Console**: no managed configuration to deploy. When the app asks the user to sign in to Claude, they use the same account and organization as on the old device.
* Anything on the device that your configuration relies on for credentials, set up as on the old device. For example, a [credential helper](/docs/third-party/claude-desktop/credential-helper) or other helper script, an [AWS named profile](/docs/third-party/claude-desktop/bedrock#named-profile), or a [Google Cloud credentials file](/docs/third-party/claude-desktop/vertex#credentials-file).
* The same Claude Desktop version, or a newer one

### Copy the data to the new device

Before you start, check that both devices meet the [requirements](#requirements-for-the-new-device).

> [!WARNING]
>
> The copy holds full conversations. Encrypt any intermediate copy, restrict access to it, and delete it when you're done.

1. Quit Claude Desktop on both devices, without signing out. Closing its window isn't enough.
2. If the new device has an application-data directory (see [Where data lives](/docs/third-party/claude-desktop/data-storage#where-data-lives)), delete it. This removes anything the user created in it. If you copy on top of it instead, replacing files of the same name, the chats that the user made on the new device no longer appear in the app.
3. Copy these to the same paths. On Windows, use a copy tool that supports paths longer than 260 characters.
   * The application-data directory, except these files and folders in it:

     * `ccd-session-secrets/`, `spaces-present/*/*/link-key`, `ccd-environment-config.json`, and `cowork-enabled-cli-ops.json`, which the app creates again when it needs them
     * `plugin-mcp-auth/` and `connectors/*/plugin-mcp/`, which on Windows and Linux hold the user's sign-ins to plugin servers. The user signs in to those servers again on the new device.
     * Any `host-creds-*.json` file, which an earlier version of Claude Desktop can leave behind
     * Any `reset-app-data` file, which makes the app delete the user's chats and other data at its next launch

     If you copied any of these files or folders, quit Claude Desktop on the new device, then delete them.
   * The user's Claude files folder: `~/Claude/`, or `~/Documents/Claude/` on legacy installs. If the user changed it, note the folder shown under **Storage folder** in **Settings > Desktop app** on the old device before step 1, and copy that folder instead. Also copy the folder that the app used before the change, because projects that already had a folder there keep using it. Before Claude Desktop 19.9903.0, the app shows the folder under **Cowork files** in **Settings > Cowork**.
   * `~/.claude/` and `~/.claude.json`
   * In Claude Desktop 20.24353.0 or later, any `Claude/Projects` folder that the app created [inside a folder that you list in `allowedWorkspaceFolders`](/docs/third-party/claude-desktop/local-access#workspace-folder-allowlist), which holds the files that the user added to projects
   * The folders and repositories that the user's projects, scheduled tasks, and Code sessions use
4. Make the user the owner of the copied files, with read and write access. Give no other user account access to the application-data directory, the user's Claude files folder, `~/.claude/`, or `~/.claude.json`. On Windows, let SYSTEM and the Administrators group keep their access.
5. Have the user launch Claude Desktop and sign in if the app asks. If your users sign in to get their configuration from a [bootstrap server](/docs/third-party/claude-desktop/bootstrap) or the [Enterprise Admin Console](/docs/third-party/claude-desktop/admin-console), expect the app to ask for that sign-in once after the copy. Then have the user confirm that their chats, tasks, Code sessions, and projects appear. If any are missing, see [Data is missing after a copy](#data-is-missing-after-a-copy).
6. Have the user [set up what the copy doesn't move](#what-the-user-sets-up-again).
7. Retire the old device, or turn off its scheduled tasks in Claude Desktop there. If the old device stays in use, its enabled scheduled tasks run on both devices. Any scheduled task that recently missed a run also runs once, soon after launch on the new device. To remove the user's data from the old device, see [Removing data](/docs/third-party/claude-desktop/data-storage#removing-data).

### What the user sets up again

After a copy, ask the user to:

* Sign in to the inference provider, if the app asks
* Enter the provider API key again, if the user saved it in the in-app configuration window (see [Unreadable saved API keys](/docs/third-party/claude-desktop/data-storage#unreadable-saved-api-keys))
* Reconnect each connector
* Enter the environment variables for Code sessions from their original source, because the app masks saved values
* In each project that they use from Chat, click **Add** next to **Folder**, select **Choose a different folder**, and select the same folders again, then start a new conversation in the project. If the menu shows **Choose a folder** instead, select that first. In Claude Desktop 20.3155.0 or later, this includes the folder with the files that they added under **Files**. After the copy, the project's page lists that folder in the **Folder** row, not the files under **Files**.
* Add any keys, sign-ins, or settings that their plugins need
* Set command permissions for plugins

## What a Claude Desktop export moves

An export holds up to 20 GB of data and 5,000,000 files. Past either limit, it leaves out all of a project's files, all of a session's attached files, or all of a session's output files, starting with whichever is largest in total. Versions before 6.6395.0 leave out any of the three that totals more than 100 MB. Update the old device before you export. An export past either limit can also leave out a whole design or slide deck, and the export's last screen lists it.

**Moves:**

* Chats and tasks
* Their attached files and output files
* Memory, including project memory. If you paused memory on the old device, it's in the file but isn't imported.
* Some app preferences, such as keep-awake settings and prompt suggestions
* With Claude Desktop 18.19841.0 or later on both devices, [designs and slide decks](/docs/third-party/claude-desktop/design-and-slides), without comments on them. Designs and slide decks are imported if your administrator has turned on Design and Slides, and you find them under **Artifacts**. Before you can send a comment to Claude from an imported design's or deck's own page, [continue the imported chat or task](/docs/third-party/claude-desktop/import#continue-an-imported-conversation) that made the design or deck.

**Moves, but needs a step from you:**

* Projects. Accept each project's instructions on [the project's page](/docs/third-party/claude-desktop/import#open-the-page-of-a-project).
* Each project's files, if the project's folder is directly inside the **Projects** folder of your [Claude files folder](/docs/third-party/claude-desktop/data-storage#data-shared-with-standard-claude-desktop) and holds no more than 10,000 files and folders. By default, the **Projects** folder is `~/Claude/Projects`.
  * If you chose more than one folder there for a project, only the files of the first folder move.
  * A project that you create in Claude Desktop 19.9903.0 or later has only the folders that you choose, so its files move only if you chose a folder that is directly inside the **Projects** folder.
  * In Claude Desktop 20.3155.0 or later, files that you add to a project yourself also move, because the app keeps them in such a folder. On the new device, the project's page lists that folder in the **Folder** row, and doesn't list the files under **Files**.
  * To use a project's files in Chat, [add the project's folder again](/docs/third-party/claude-desktop/import#make-an-imported-project-folder-readable-in-chat).
  * Hidden files and symbolic links don't move, and some files arrive under another name, such as `CLAUDE.md.txt`.
* Code sessions and Code scheduled tasks. [Copy and trust their folders](#import-your-data-on-the-new-device) before you import.
* Skills you saved, plugins you uploaded, and scheduled tasks. [Turn on the ones you want](#turn-on-imported-plugins-skills-and-scheduled-tasks).
* Local MCP servers that you added, if your organization allows them. [Enter the values of their environment variables again](#set-up-imported-local-mcp-servers).

**Doesn't move:**

* Other folders that your projects, tasks, and scheduled tasks in the Claude tab use. Copy them yourself, then choose them again, or ask your administrator to [copy your data](#copy-the-data-to-the-new-device).
* Your **Instructions for Claude** (**Settings > Your Claude**). Copy the text to the new device yourself. Before Claude Desktop 19.9903.0, the old device has the text under **Instructions for Claude** (**Settings > Appearance**) and **Global instructions** (**Settings > Cowork**).
* Live artifacts (interactive pages). To move them, ask your administrator to [copy your data](#copy-the-data-to-the-new-device).
* Design systems that you added on the computer. Copy their folders and [add them again](/docs/third-party/claude-desktop/design-and-slides#add-a-design-system-on-one-computer). The folders don't hold the [changes that Claude made](/docs/third-party/claude-desktop/design-and-slides#ask-claude-to-change-a-design-system) to a design system after you added it.
* Sign-ins, saved API keys, connectors, and tool permissions such as **Always allow** and **Blocked**
* Desktop extensions, other plugins and marketplaces, plugin settings, other app preferences such as language, theme, and notifications, environment variables for Code sessions, and the values of environment variables for the local MCP servers that you added
* Plugins that you uploaded in the **Code** tab on a version before 4.23118.0. Upload them again on the new device.
* Files that you attached to Code sessions. Attach them again on the new device.
* On Windows, Code sessions and Code scheduled tasks whose folder is on a mapped network drive
* Code sessions on an [SSH host](/docs/third-party/claude-desktop/ssh-remote-sessions) or in Windows Subsystem for Linux (WSL). The zip file can hold copies of their conversations. If the import brings a copy, that copy is a session on the new device and isn't connected to the host or to WSL. If your organization uses Amazon Bedrock, see [Resume a session that is saved on the host](/docs/third-party/claude-desktop/ssh-bedrock#resume-a-session-that-is-saved-on-the-host) to continue an SSH session on the new device.
* Claude Code sessions that you started in a terminal, and Claude Code's own settings and plugins

## Problems when you move to another device

If a move goes wrong, find the message or the problem that you see.

### Export problems

> [accordion] Settings has no Import & export page, or the page has no Export… button
>
> Ask your administrator to [turn on export and import](#turn-on-export-and-import).

> [accordion] This export is over the import limit of 20 GB or 5,000,000 files
>
> If the dialog offers **Shorten date range**, click it, select a shorter range, and click **Export**. If it doesn't, delete sessions from the last 30 days that you no longer need and export again. Deleting a chat also deletes the live artifacts, designs, and slide decks made in that chat, so first, on the old device, save a copy of each live artifact, design, or deck that you need, in the way that step 2 of [Get files that an earlier export left out](#get-files-that-an-earlier-export-left-out) explains.
>
> To move all your sessions, ask your administrator to [copy your data](#copy-the-data-to-the-new-device).

> [accordion] The export stopped before it finished, and no file was saved
>
> Click **Try again**. If it stops again, ask your administrator to [copy your data](#copy-the-data-to-the-new-device).

> [accordion] The export's last screen lists items that you need
>
> * On Windows, close other programs and export again, because the export can leave out a file that another program has open.
> * If the old device runs a version before 6.6395.0, update it and export again, because earlier versions have a [100 MB limit](#what-a-claude-desktop-export-moves) on some files.
> * If a design or slide deck is listed and you chose **Last 30 days** or **Last 90 days**, export again with **Everything**.
>
> If the items are still listed, ask your administrator to [copy your data](#copy-the-data-to-the-new-device).

> [accordion] The export's last screen lists Code sessions resumed from an SSH host
>
> Each of these sessions continues a conversation that you selected with `/resume`. An export doesn't move these sessions, but their conversations are saved on the SSH host. To continue one of these sessions on the new device, see [Resume a session that is saved on the host](/docs/third-party/claude-desktop/ssh-bedrock#resume-a-session-that-is-saved-on-the-host). Your other sessions on an SSH host [don't move](#what-a-claude-desktop-export-moves) either.

> [accordion] The export's last screen lists other items, and a project's folder has symbolic links
>
> An export doesn't move symbolic links. Copy the files that the links point to onto the new device yourself.

### Import errors

* **Couldn’t read that file. Choose a different zip.** On Windows, if you chose the file from a network path such as `\\server\share`, copy the file to a local folder on the new device, or choose it from a mapped network drive such as `Z:\`. Otherwise, copy the file from the old device again, or export again.
* **That export was made in another organization. Choose an export made in this organization.** Ask your administrator to check that both devices are in the same organization.
* **Couldn’t unpack this export**, with the code `UNPACK_FOLDER_BLOCKED` under the message. Wait a moment, then choose the file again. If the message comes back, ask your administrator to [fix the `UNPACK_FOLDER_BLOCKED` error](#fix-the-unpack_folder_blocked-error).

### Fix the `UNPACK_FOLDER_BLOCKED` error

When a user chooses an export file to import, Claude Desktop unzips the file into the `import-bundles` folder of the user's [application-data directory](/docs/third-party/claude-desktop/data-storage#where-data-lives). If the app can't use that folder, for example because the user's account can't open it, the import wizard shows **Couldn’t unpack this export** with the code `UNPACK_FOLDER_BLOCKED`. As an administrator, take these steps on the user's device:

1. Have the user quit Claude Desktop. Closing its window can leave the app running.
2. Delete `import-bundles`, whether it's a folder, a file, or a link. If it's a link, delete only the link, not what it points to. The `import-bundles` folder holds only unzipped copies of export files. The export files themselves stay where the user saved them.
3. Have the user open Claude Desktop and import the same export file. The app creates the folder again.

If the message comes back, send the code and a [diagnostic report](/docs/third-party/claude-desktop/installation-troubleshooting#generate-a-diagnostic-report) to your Anthropic representative.

### Data is missing after an import

First check that the missing item is one that [an export moves](#what-a-claude-desktop-export-moves).

> [accordion] Only your sessions were imported
>
> These steps also apply if the import's last screen shows **Memory and project files weren’t imported**, **Memory, project files, designs, and slide decks weren’t imported**, or **Memory, project files, and artifacts weren’t imported**.
>
> If you imported a zip file, import the same file again. On the **Review** step, click **Import** even if it shows **Nothing new to import**. Then click **Import as my own** when Claude Desktop asks. If it doesn't ask, or you can't click **Continue** on the step before **Review**, update both devices to Claude Desktop 4.23118.0 or later and export again.
>
> If you imported a folder, this is expected. [A folder doesn't bring memory or project files](/docs/third-party/claude-desktop/import#step-2-local-tasks-and-code-sessions).

> [accordion] Chats or tasks are missing their attached files, and the new device had little free disk space
>
> Claude Desktop 5.11492.0 and later don't copy an attached file if free disk space would fall below 512 MB during the import. Until the import ends, the unzipped export also takes up space on the same disk.
>
> Free up disk space, then import the same file again and click **Import as my own**. The import adds a second copy of each of those sessions, with its attached files, and the first copy stays.
>
> Keep both imports under **Import history** in **Settings > Import & export**. **Remove** next to the first import deletes every session that it brought, not only the copies without files. **Remove** next to the newer import deletes the copies that have the files.

> [accordion] A Code session is missing
>
> A session that ran on an SSH host or in WSL [doesn't move](#what-a-claude-desktop-export-moves). Otherwise, first [copy and trust its folder](#import-your-data-on-the-new-device), then import the same file again and click **Import as my own**. On the last screen, Claude Desktop 5.1231.0 and later list the folders that you still need to copy and trust, under **Folders with Code sessions not imported yet**.
>
> If the last screen lists the folder under **Folders with Code sessions that can’t be imported**, or on Windows the folder is on a mapped network drive, the session doesn't move. A Code session that you started without choosing a folder doesn't move either, and the last screen doesn't list a folder for that session. Ask your administrator to [copy your data](#copy-the-data-to-the-new-device).

> [accordion] Folders with Code sessions on an SSH host or in WSL that weren’t imported
>
> These sessions [don't move](#what-a-claude-desktop-export-moves). They stay on the old device, where you can still open them. An SSH session's conversation is also saved on the host.

> [accordion] A Code scheduled task is missing
>
> On Windows, if its folder is on a mapped network drive, it doesn't move. Ask your administrator to [copy your data](#copy-the-data-to-the-new-device), or create the task again. Otherwise, [copy its folder and trust it](#import-your-data-on-the-new-device), then import the file again. If the task is still missing, create it again.

> [accordion] A chat or task is missing attached files or output files, and the export is from a version before 6.6395.0
>
> Those versions can leave out these files. [Get the files with a new export](#get-files-that-an-earlier-export-left-out).

> [accordion] A project is missing files or folders, and the export is from a version before 6.28899.2
>
> Those versions can leave out some of a project's files. What to do depends on whether you merged the project into another project:
>
> * **You didn't merge the project**: update the old device and [export again](#export-your-data-from-the-old-device). If a chat or task is missing files too, [delete it on the new device before you import](#get-files-that-an-earlier-export-left-out). Then import the new file on the new device. On the **Review** step, click **Import** even if it shows **Nothing new to import**, then click **Import as my own**. The import adds the missing files to the project's folder.
> * **You merged the project**: a later import doesn't bring its files, so copy the project's folder from the old device yourself. To find the folder, go to **Settings > Desktop app** on the old device and read the path under **Storage folder**. Before Claude Desktop 19.9903.0, the path is under **Cowork files** in **Settings > Cowork**. By default, the project's folder is in the **Projects** folder there. Don't let the copy replace a folder with the same name on the new device. Then [add the copied folder](/docs/third-party/claude-desktop/import#if-a-project-already-exists) to the project that you merged it into.

> [accordion] A Code session that was imported before the move is missing, and the export is from a version before 7.37095.0
>
> An export from a version before 7.37095.0 leaves out a Code session that the [import wizard](/docs/third-party/claude-desktop/import#open-the-import-wizard) or the [automatic copy](/docs/third-party/claude-desktop/import#automatic-import-of-earlier-third-party-sessions) added, unless you [sent a message in it](/docs/third-party/claude-desktop/import#continue-an-imported-conversation) afterward. The export's last screen doesn't list the session. Update the old device to 7.37095.0 or later and export again, with a date range that covers the session. Then [import the new file](#import-your-data-on-the-new-device).

### Get files that an earlier export left out

Use these steps only if an earlier [Claude Desktop export](#move-data-with-an-export) left out the attached files or output files of chats or tasks. If the new device had little free disk space, [import the same file again](#data-is-missing-after-an-import) instead. To get a project's files, see [Data is missing after an import](#data-is-missing-after-an-import).

A later import doesn't add files to a session that's already there. To get the files, make a new export. Then delete the sessions that are missing files on the new device. When you import the new file, it brings them back with their files. If many sessions are missing files, read [Remove the whole earlier import instead](#remove-the-whole-earlier-import-instead) before you export.

1. Update both devices to Claude Desktop 6.6395.0 or later. Then [export again](#export-your-data-from-the-old-device) on the old device. Select a date range that covers the sessions that are missing files. If the export's last screen lists items that you need, stop here and see [Export problems](#export-problems).
2. Deleting a chat or task deletes anything that you added to it since the import. Deleting a chat also deletes the live artifacts, [designs, and slide decks](/docs/third-party/claude-desktop/design-and-slides) made in that chat, and importing the new file doesn't bring back what you made or changed on the new device.

   First, on the new device, save a copy of each live artifact, design, or deck that you need. [Export a design or deck to a file](/docs/third-party/claude-desktop/design-and-slides#use-design-and-slides). For a live artifact, open it, click **⋯**, select **Export**, and click **PDF**. Before Claude Desktop 20.3155.0, click **⋯**, and then click **Download as PDF**. The PDF shows the page as it looks now and isn't interactive.

   Open each copy to check that it has what you need. Then delete each chat or task that's missing files.
3. [Import the new file](#import-your-data-on-the-new-device) and click **Import as my own**. With Claude Desktop 18.19841.0 or later on both devices, importing the new file brings the designs and decks that are in that file, as they were on the old device when you exported.

These steps don't delete your other sessions, your projects, or your scheduled tasks.

> [accordion] Remove the whole earlier import instead
>
> If many sessions are missing files, you can remove the whole earlier import. This replaces step 2 of [Get files that an earlier export left out](#get-files-that-an-earlier-export-left-out).
>
> **Remove** can't be undone. It deletes more than the sessions with missing files:
>
> * All the sessions that the earlier import brought, and anything that you added to those sessions since.
> * The projects that the earlier import made. Their folders stay on the computer, and sessions that you started in these projects stay in the app. In Claude Desktop 20.24353.0 or later, **Remove** deletes a project's memory notes with the project, and keeps a project in which you started a session. In earlier versions, a session that you started no longer belongs to a project.
> * The designs and slide decks that the earlier import brought, with your changes to them.
>
> Scheduled tasks stay, but a scheduled task in the Claude tab that belonged to one of those projects no longer has a project, even after the new import. Other imported data, such as memory that doesn't belong to a project, stays. In Claude Desktop 20.24353.0 or later, notes in the deleted projects' memory that aren't in the new file are lost. In earlier versions, those notes stay on the computer without showing in the app, and your administrator can restore them.
>
> In step 1, select a date range that covers every session that you want to keep. A session that isn't in the new file doesn't come back. Instead of step 2, go to **Settings > Import & export** on the new device. Under **Import history**, click **Remove** next to the earlier import. Then do step 3.

### Data is missing after a copy

If chats, tasks, Code sessions, or projects are missing after you [copy a user's data](#copy-the-data-to-the-new-device), check that:

* The user owns the copied files. On Windows, if the user's account has no access to the application-data directory, the app shows **Claude Desktop failed to launch**. Repeat step 4 of the copy.
* The [`ant-did`](/docs/third-party/claude-desktop/data-storage#identity) file in the application-data directory has the same contents as on the old device. If it doesn't, start the copy again from step 1.
* With MDM, both devices' managed configurations set the same `deploymentOrganizationUuid`, or neither sets it
* With the Enterprise Admin Console, the account menu at the bottom of the sidebar shows the same organization as on the old device. If it shows another name, look for a managed profile that [keeps the device off the admin console](/docs/third-party/claude-desktop/admin-console-sign-in#keep-a-device-on-its-managed-profile). If you find one, remove it, then have the user relaunch Claude Desktop and sign in if the app asks. Otherwise, have the user choose your organization from the account menu and sign in if the app asks.