# Network proxy
Source: https://claude.com/docs/third-party/claude-desktop/network-proxy

How Claude Desktop on 3P and the Claude Code engine it runs use your network proxy: the default behavior, pinning a proxy from managed configuration, what is and is not routed through it, and how to troubleshoot.

Claude Desktop on 3P works behind a corporate HTTP proxy without extra configuration in most environments. Check whether your network needs any of this setup:

* **To use a different proxy from the one in the OS settings**: [pin a proxy from managed configuration](#pin-a-proxy-from-managed-configuration)
* **If your proxy inspects TLS traffic**: [have devices trust its certificate](#tls-intercepting-proxies)
* **If your proxy asks for a username and password**: [run a local forwarding proxy](#proxy-limits-for-the-agent)

Three parts of the product make most of its network connections, and they do not all resolve the proxy the same way:

* **The app**: the Claude Desktop window itself, including sign-in, the connection test, Web Fetch in the Claude tab, remote managed MCP servers, and sync of the plugin marketplaces you configure.
* **The agent**: the Claude Code engine the app runs for every session in the Claude and Code tabs. It sends inference requests and makes its own remote MCP connections, for example to [a server that a marketplace plugin or a user-added plugin bundles](/docs/third-party/claude-desktop/plugin-mcp-servers). In Code sessions, it also makes its own web fetches and plugin installs.
* **The sandboxed shell**: the isolated environment where commands the agent runs in a task (`curl`, `pip`, `npm`, and so on) execute.

With [Unified Claude](/docs/third-party/claude-desktop/unified-claude) on, a task started from the home screen runs its commands in the sandboxed shell.

## Default behavior

With no proxy-related configuration, the app follows the operating system's proxy settings, including a PAC (proxy auto-configuration) script or automatic proxy detection if the OS is set up that way. PAC rules are evaluated per request, so different hosts can go to different proxies or connect directly, exactly as the script says.

The agent does not read the OS settings itself. When a session starts, the app asks the OS which proxy applies to your inference endpoint (your gateway URL, or the provider endpoint for Google Cloud's Agent Platform, Amazon Bedrock, and Microsoft Foundry):

* **The OS answers with a proxy**: the app hands that one proxy to the agent as `HTTPS_PROXY` and `HTTP_PROXY`, with `NO_PROXY` set to `localhost,127.0.0.1,::1,.local`. The agent then [uses that proxy for its own traffic](#the-agent-uses-one-proxy).
* **The OS answers with a direct connection**: the agent gets no proxy variables and connects directly, unless the OS has [named an `http://` or `https://` proxy for that endpoint since Claude Desktop started](#new-sessions-keep-using-a-proxy-after-the-device-leaves-its-network)

On macOS and Windows, the sandboxed shell also follows the OS proxy settings, including a PAC script, which the sandbox evaluates per request itself. On Windows, the shell follows only the user's own proxy settings. If a policy sets the proxy for the whole PC, [pin the proxy](#pin-a-proxy-from-managed-configuration) for the shell to use it. On Linux, no proxy settings reach the sandboxed shell and its commands connect directly.

### Proxy limits for the agent

A few limits apply to the agent regardless of how the proxy is chosen:

* **SOCKS**: only `http://` and `https://` proxies are handed to the agent. If the OS or PAC answer is a SOCKS proxy, the app skips it, and the agent connects directly or through the last `http://` or `https://` proxy named for the inference endpoint since Claude Desktop started.
* **A local Code session can run with no proxy**: if a PAC script answers with one proxy and `DIRECT` for both the inference endpoint and an ordinary website, that proxy accepts no connection, and the inference endpoint accepts a direct one, the session connects directly to every host. That includes hosts that the script sends only through the proxy. To keep Code sessions behind the proxy, leave `DIRECT` out of the script's answer for the inference endpoint.
* **No interactive proxy sign-in**: if your proxy requires a username and password, neither the app, the agent, nor the built-in GitHub connector's server can prompt for them and requests fail. The connector's server gets the proxy's address and no credential, so a proxy that signs devices in with NTLM or Kerberos refuses it too. On the device, run a local forwarding proxy that authenticates to your proxy (for example, Cntlm or Px), and point the OS proxy settings or the `egressProxyUrl` key at that local proxy.
* **TLS interception**: see [TLS-intercepting proxies](#tls-intercepting-proxies)

### PAC script for the sandboxed shell

On macOS and Windows, the sandboxed shell works from its own copy of the PAC script, which the app downloads from the address in the OS proxy settings when the sandbox starts. Without a copy, the shell's commands connect directly, or through a proxy server that the OS proxy settings also name.

* **PAC script address on macOS.** macOS refuses the download of the sandboxed shell's copy from a plain `http://` address such as `http://pac.example.com/proxy.pac`. The app and the agent are then still proxied as the script directs, and the sandboxed shell gets no copy. macOS accepts plain `http://` only when the host is a name with no dot in it, a `.local` name, a loopback address, or a private-network IPv4 address such as `10.0.0.5`. Serve the script over `https://`.
* **Failed downloads.** The download can fail when the sandbox starts, for example right after a VPN change. A response that isn't a PAC script, such as a sign-in page, counts as a failed download. For the address in the OS proxy settings, the app retries for about a minute and then again when new commands start in the sandbox. When a retry succeeds, commands that start afterward use the script without an app restart. A failed download leaves in place a script the shell already has from the same address.
* **Host names with no dot.** Inside the sandbox, a host name with no dot in it is looked up under the device's DNS search domains when the name alone doesn't resolve. One example is a proxy that the PAC script names as `proxy-server`. A name with a dot in it is looked up as written.
* **Rules that test the device's address.** Inside the sandbox, in the OS's PAC script or a [pinned one](#pin-a-proxy-from-managed-configuration), `myIpAddress()` returns the sandbox's internal address, not the device's, so a script that chooses a proxy by client subnet can give the shell a different answer than it gives the device.

## Pin a proxy from managed configuration

> [!NOTE]
>
> Pinning requires Claude Desktop 1.44121.1 or later. Earlier releases ignore the `egressProxyUrl` and `egressProxyPacUrl` keys and keep following the OS proxy settings.

If you want the app, the agent, and (on macOS and Windows) the sandboxed shell to use a specific proxy regardless of what the device's OS settings say, set one of two managed configuration keys:

| Key | Value | Effect |
| - | - | - |
| `egressProxyUrl` | An `http://` or `https://` proxy URL, for example `http://proxy.example.com:8080` | The app sends its traffic through this proxy, and the agent receives it as `HTTPS_PROXY` and `HTTP_PROXY` in every session on the device. On macOS and Windows, commands in the sandboxed shell receive the same variables. Loopback and `.local` hosts still connect directly. |
| `egressProxyPacUrl` | An `http://` or `https://` URL to a PAC script, for example `http://wpad.example.com/proxy.pac` | The app evaluates the script per request. The agent receives the single proxy the script returns for your inference endpoint. On macOS and Windows, the sandboxed shell is handed a copy of the script when the sandbox starts and evaluates it per request itself. If both keys are set, this one wins. |

Add the key to the configuration that you [deploy with MDM](/docs/third-party/claude-desktop/mdm), then quit and reopen Claude Desktop, which reads both keys once at launch:

> [tab] macOS
>
> Add the key to the `com.anthropic.claudefordesktop` payload of your configuration profile:
>
> ```xml theme={null}
> <key>egressProxyUrl</key>
> <string>http://proxy.example.com:8080</string>
> ```

> [tab] Windows
>
> Add a `REG_SZ` value named `egressProxyUrl` under `HKLM\SOFTWARE\Policies\Claude`, or under `HKCU\SOFTWARE\Policies\Claude` if the rest of your registry policy is there. The app [ignores `HKCU` policy when machine policy is present](/docs/third-party/claude-desktop/mdm#4-deploy-the-configuration).

> [tab] Linux
>
> Add the key alongside your other settings. A local configuration file on any platform takes the same JSON:
>
> ```json /etc/claude-desktop/managed-settings.json theme={null}
> {
>   "egressProxyUrl": "http://proxy.example.com:8080"
> }
> ```

Then [confirm which proxy is in effect](#confirm-which-proxy-is-in-effect).

### Requirements for a pinned proxy

Neither key accepts a SOCKS URL or a URL with embedded credentials (`user:password@`).

If you point `egressProxyUrl` at a local forwarding proxy on the device, write the proxy's address as `http://127.0.0.1:<port>`. An `https://` loopback proxy cannot pass TLS verification from inside the sandboxed shell, so the shell's commands fail to connect. The app logs a warning at sandbox start when it sees that combination.

The app reads `egressProxyUrl` and `egressProxyPacUrl` only from an MDM profile, registry policy, or local configuration file, and ignores them in a bootstrap server's response. When an MDM profile or registry policy sets either key, the app ignores both keys in a local configuration file. Some other keys in the profile, such as `disableAutoUpdates`, do the same, as listed under [Update keys and managed precedence](/docs/third-party/claude-desktop/mdm#update-keys-and-managed-precedence).

### When a pinned proxy fails

Plan for these behaviors:

* Start the address in `egressProxyUrl` with `http://` or `https://`, and leave out any user name and password. Otherwise, the app ignores the key and follows the OS proxy settings.
* If the proxy in `egressProxyUrl` is unreachable, requests fail. The app does not fall back to a direct connection.
* In Claude Desktop 20.24353.0 or later, if a pinned PAC script takes more than 2 seconds to answer, new sessions use a proxy that the script named earlier for your inference endpoint. If that proxy blocks the endpoint, requests fail. A session connects directly if it starts before the script has named a proxy. A session can also connect directly when the script allows `DIRECT` and the proxy accepts no connection.
* If a pinned PAC script sends one of the [local Microsoft 365 connector's hosts](/docs/third-party/claude-desktop/connectors-m365-local#set-up-the-local-connector) to a proxy that blocks the host or requires a sign-in, the connector's requests to that host can fail. Users then can't sign in to the connector, or Claude can't read some files. Allow the host at the proxy without a sign-in. If your firewall allows direct connections to Microsoft, you can instead have the script return `DIRECT` for that host and for the Microsoft Graph host, then restart Claude Desktop.
* If a pinned PAC script cannot be downloaded, the app connects directly and the agent gets no proxy. The sandboxed shell gets its own copy of the script through a separate download when the sandbox starts. If that download fails or returns something other than a PAC script, such as a sign-in page, the shell connects directly. The download isn't tried again until the sandbox next starts, so quit and reopen Claude Desktop on the affected device once the script is reachable. Combine the key with network-layer egress rules if a silent fallback to direct is not acceptable.

## What is and is not routed

"The pinned key" means `egressProxyUrl` or `egressProxyPacUrl`, described under [Pin a proxy from managed configuration](#pin-a-proxy-from-managed-configuration). "App proxy" means the proxy from the pinned key if one is set, and otherwise the proxy from the OS proxy settings, with PAC rules applied per request.

| Traffic | Proxy it follows |
| - | - |
| App window, in-app sign-in, connection test, model list | App proxy |
| Inference requests from sessions in the Claude and Code tabs | The single proxy resolved for the inference endpoint (from the pinned key or the OS), or Claude Code managed settings if deployed |
| Agent web fetch, plugin installs, and the agent's own remote MCP connections in Code sessions | Same single proxy as inference |
| Git fetches and pushes over HTTP or HTTPS that the app itself makes for local Code sessions | In Claude Desktop 20.24353.0 or later, the pinned key if one is set. [Claude Code managed settings](#interaction-with-claude-code-managed-settings) take precedence over the pinned key. |
| The agent in a Code session in Windows Subsystem for Linux (WSL) | In Claude Desktop 20.24353.0 or later, the pinned key if one is set, unless the WSL distribution has a proxy setting of its own or the pinned proxy is at a loopback address. If your proxy intercepts TLS, install its root certificate in the distribution. |
| The agent's remote MCP connections in the Claude tab, to servers that a marketplace plugin or a user-added plugin bundles | Same single proxy as inference |
| Web Fetch in the Claude tab, and remote managed MCP servers | App proxy (the app makes these connections) |
| Local (`stdio`) servers in [`managedMcpServers`](/docs/third-party/claude-desktop/configuration#managedmcpservers) | The app gives the server no proxy variables. Set `HTTPS_PROXY` in the entry's `env`, or have its `envHelper` script print it. In the admin console, use the **Environment helper script** field. |
| Sync of the plugin marketplaces you configure, and `aws` CLI calls the app makes for Bedrock sign-in | App proxy, resolved for the specific host |
| The built-in [GitHub connector](/docs/third-party/claude-desktop/connectors-github#local-connector)'s calls to GitHub | App proxy, resolved for the host that serves the GitHub API (`api.github.com`, `api.<tenant>.ghe.com` for a tenant on `ghe.com`, or your GitHub Enterprise Server instance's own host) when the app starts the connector's server, such as at launch or after a sign-in. If the answer names only SOCKS proxies, the server connects directly. |
| The [local Microsoft 365 connector](/docs/third-party/claude-desktop/connectors-m365-local)'s calls to Microsoft | App proxy, resolved for the Microsoft Graph host when the app starts the connector. In Claude Desktop 20.24353.0 or later, if you set `egressProxyPacUrl` and the connector starts without a proxy, the connector follows the script for each host. |
| Sandbox download from `downloads.claude.ai` | App proxy |
| Telemetry and crash reports to Anthropic, if enabled | App proxy |
| OpenTelemetry export to your collector | App proxy for the app's own events; the same single proxy as inference for Claude Code metrics and logs |
| Commands in the sandboxed shell of tasks on macOS and Windows | The pinned key if one is set (a pinned PAC script is evaluated per request inside the sandbox), otherwise the OS proxy settings |
| Commands in the sandboxed shell of tasks on Linux | None; commands connect directly |
| The sandbox virtual machine's [own update checks](/docs/third-party/claude-desktop/firewall#updates-inside-the-virtual-machine) | None; the checks connect directly, and `allowedEgressHosts` doesn't limit them |
| An [EDR sensor in Claude's virtual machine](https://support.claude.com/en/articles/17828685-run-your-endpoint-detection-and-response-edr-sensor-in-claude-cowork) | None; the app gives the sensor no proxy settings |
| The agent in an [SSH remote Code session](/docs/third-party/claude-desktop/ssh-remote-sessions) | None from the device: not the pinned key, the OS proxy settings, or proxy variables from Claude Code managed settings on the device. The host's own network route applies, with any Claude Code managed settings on the host. See [Inference credentials on the remote host](/docs/third-party/claude-desktop/ssh-remote-sessions#inference-credentials-on-the-remote-host). |
| App update check and download | On macOS and Windows, both the app proxy and the OS proxy settings: the app contacts the update hosts through the app proxy, and the platform's updater follows the OS proxy settings. Allow the [update hosts](/docs/third-party/claude-desktop/firewall#required-egress-paths) on both. To keep updates off a direct path, set the OS proxy on the device, or distribute updates yourself with [`disableAutoUpdates`](/docs/third-party/claude-desktop/configuration#disableautoupdates). On Linux, your package manager's own proxy configuration. |
| `credentialHelper` scripts for [plugin marketplaces](/docs/third-party/claude-desktop/plugin-marketplaces#how-a-marketplace-credential-helper-runs) | App proxy, resolved for the marketplace's host and passed to the script as `HTTPS_PROXY` and `HTTP_PROXY` |
| `inferenceCredentialHelper`, `bootstrapHeadersHelper`, and helper scripts in `managedMcpServers` entries | None injected; the script runs with the app's environment. If it needs a proxy, set one inside the script. |
| [Brokered Microsoft Entra sign-in](/docs/third-party/claude-desktop/entra-broker) (Company Portal on macOS, Web Account Manager on Windows) | The OS proxy settings, which Company Portal and Web Account Manager follow. Set them through the MDM that manages the device. |
| Pages opened in the system browser, as in some sign-in flows | The browser's own settings, which normally track the OS. To pin them, use the browser's own policy (for example, the Chrome or Edge `ProxySettings` policy) or the device's network profile. |

## Traffic that bypasses the app proxy

Some traffic doesn't follow the pinned key or the proxy the app resolved. [What is and is not routed](#what-is-and-is-not-routed) says what each kind of traffic follows instead. These kinds follow the proxy only in some cases:

* **Commands in the sandboxed shell of tasks.** On Linux, these commands (`curl`, `pip`, `npm`, `git`, and the like) connect directly. On macOS and Windows, they follow a PAC script only while the sandbox has [its copy of the script](#pac-script-for-the-sandboxed-shell). On every platform, [`allowedEgressHosts`](/docs/third-party/claude-desktop/web-tools) still applies inside the sandbox and sits in front of any proxy.
* **SOCKS proxies in the sandboxed shell.** On macOS and Windows, the sandboxed shell skips SOCKS proxies. Its commands connect directly to a host for which a PAC script returns only SOCKS proxies, and to every host when the OS proxy settings name only a SOCKS proxy. Have the script return a `PROXY` or `HTTPS` entry for each host that must go through a proxy, or [pin a proxy from managed configuration](#pin-a-proxy-from-managed-configuration).
* **The sandboxed shell when every host is allowed.** With a list of hosts in [`allowedEgressHosts`](/docs/third-party/claude-desktop/web-tools), the shell's commands reach the network only through a filter inside the sandbox, and a program that ignores proxy variables has no route around it. When the list contains `*`, that filter is off and commands make their own connections. On macOS and Windows they get the proxy setting only as `HTTPS_PROXY`, `HTTP_PROXY`, and `NO_PROXY`, so a program that ignores those variables connects directly.
* **Marketplace credential helpers.** Unless the environment that starts Claude Desktop already sets proxy variables, a plugin marketplace's [`credentialHelper`](/docs/third-party/claude-desktop/extensions#how-a-marketplace-credential-helper-runs) script gets `HTTPS_PROXY` and `HTTP_PROXY` for the marketplace's host. They're empty for a direct connection. When a proxy is set, `NO_PROXY` lists `localhost`, `127.0.0.1`, and `::1`. If that host's proxies are all SOCKS proxies, or Claude Desktop can't resolve a proxy, the script gets no proxy variables. The same variables apply to every host the script calls, so if the server that issues your token needs a different proxy, set it inside the script.
* **Programs that ignore proxy variables.** The agent passes `HTTPS_PROXY`, `HTTP_PROXY`, and `NO_PROXY` to programs it launches on the device, such as hooks, but a program that does not honor those variables connects directly if the network allows it.

> [!WARNING]
>
> A proxy setting is routing, not enforcement. Nothing on this page prevents a process on the device from connecting directly if the network permits it. If you need a guarantee that traffic leaves only through your proxy, block direct egress at the firewall or secure web gateway and allow only the proxy. On an open network, a misconfigured or unreachable PAC script can quietly result in direct connections.

### The agent uses one proxy

The agent sends its own traffic (inference, its remote MCP connections, and in Code sessions its web fetches and plugin installs) through the one proxy resolved for your inference endpoint. Per-host PAC rules are not re-evaluated inside the agent. For a local Code session, the app does ask the PAC script about GitHub's hosts. The app then adds to `NO_PROXY` GitHub hosts that the script sends direct, by the rule in the [`egressProxyPacUrl`](/docs/third-party/claude-desktop/configuration#egressproxypacurl) entry.

This needs attention only when that one proxy is not right for everything the agent reaches: typically some hosts (an internal MCP server, a private package registry, a self-hosted plugin marketplace) must be reached directly while the proxy only carries public traffic, or the reverse. Choose from these options, in order of preference:

1. Let the proxy these devices use carry both kinds of traffic. Nothing else needs configuring.
2. Otherwise, list the domains that must connect directly in `NO_PROXY` through Claude Code managed settings (see the next section), using leading-dot suffixes such as `.example.corp`, and accept that everything not listed goes to the proxy.

In the inverse case, your PAC script returns `DIRECT` for the inference endpoint (common when the gateway is on your internal network). The agent then gets no proxy at all, even for hosts the script would proxy. If the agent's other traffic must go through a proxy in that layout, set `HTTPS_PROXY` and a `NO_PROXY` entry for the gateway's domain through Claude Code managed settings.

## Interaction with Claude Code managed settings

> [!NOTE]
>
> The precedence described here requires Claude Desktop 1.44121.1 or later, the same release as the pinned-proxy keys above.

In Claude Code [managed settings](https://code.claude.com/docs/en/settings#settings-files) on the device (a `managed-settings.json` file or an OS-level Claude Code policy), you can set `HTTPS_PROXY`, `HTTP_PROXY`, or `NO_PROXY` in the `env` block. Those values apply to the agent in the Claude and Code tabs and take precedence over what the app would have supplied. Precedence is per variable:

* A managed `HTTPS_PROXY` replaces the app's proxy, and the app's loopback `NO_PROXY` entries stay in place.
* A managed `NO_PROXY` replaces the app's list. When the app is also supplying the proxy, the app appends its loopback entries to the managed value.

See Claude Code's [network configuration](https://code.claude.com/docs/en/network-config) page for the variables themselves.

```json managed-settings.json theme={null}
{
  "env": {
    "HTTPS_PROXY": "http://proxy.example.com:8080",
    "NO_PROXY": "localhost,127.0.0.1,::1,.example.corp"
  },
  "parentSettingsBehavior": "merge"
}
```

In a device's first managed settings, include `parentSettingsBehavior`, or they can replace Claude Desktop's policy, including the sandbox. In existing settings, leave that key as it is. Follow [Add a key to Claude Code managed settings](/docs/third-party/claude-desktop/code-managed-settings).

`NO_PROXY` matching in the agent follows these rules:

* A bare hostname matches that host exactly. To cover a domain and its subdomains, use a leading dot: `.example.corp` matches `example.corp` and `api.example.corp`.
* IP addresses match literally. CIDR ranges such as `10.0.0.0/8` are not supported.
* `host:port` entries match that host on that port only.
* `*` disables the proxy entirely, but only when `*` is the whole value. Inside a list, `*` is not a wildcard.

The proxy variables in Claude Code managed settings reach the agent process only. They don't affect the app itself, the sandboxed shell, or the other [traffic that bypasses the app proxy](#traffic-that-bypasses-the-app-proxy).

In Claude Desktop 20.24353.0 or later, there is one exception. While you pin a proxy, these variables also apply to the Git fetches and pushes that the app itself makes for local Code sessions. If Git can't reach a host through your proxy, list the host in `NO_PROXY`.

## TLS-intercepting proxies

If your proxy performs TLS interception, it presents its own certificate authority. The app trusts the operating system's certificate store. On Windows, install that authority's root certificate in the computer's (Local Machine) **Trusted Root Certification Authorities** store, not in a user's own store. Then exit Claude from the system tray and open it again.

On macOS, the app also configures the agent to trust the System keychain in addition to the bundled CA roots, so a corporate CA installed there normally works without extra setup.

To clone a [git plugin marketplace](/docs/third-party/claude-desktop/plugin-marketplaces), the app runs the device's `git`, which reads git's system-level configuration, not the user's own.

### Check private root and intermediate certificates

In Claude Desktop 19.28495.1 or later, the agent can refuse a private root or intermediate certificate that isn't marked as a certificate authority, or whose extended key usage leaves out server authentication. Sessions then fail with `Unable to connect to API (INVALID_PURPOSE)`, even if **Test connection** passes.

Before devices update, check each private root and intermediate certificate in the chain. Save one certificate by itself in PEM format as `corp-ca.pem`, and run this command in a terminal:

```bash theme={null}
openssl x509 -in corp-ca.pem -noout -text
```

* **The output shows `CA:TRUE`, and any extended key usage includes `TLS Web Server Authentication`**: the certificate keeps working
* **Any other output**: update one device first. If sessions there fail with `INVALID_PURPOSE`, install a reissued certificate everywhere that the old one is, on devices and on your proxy or gateway, and then remove the old copies.

### Give the agent a certificate file on macOS

On macOS, if the agent's inference requests or remote MCP connections fail certificate verification even with your CA in the System keychain, give the agent your private CA certificates as a file. Requires Claude Desktop 4.16336.0 or later.

1. Create one PEM file with the root certificate of every private CA that sessions need. You can include intermediate certificates with their roots. In sessions in the Claude tab, the agent uses this file in place of the CA list that the app gives it. A private CA that you leave out can stop working in those sessions.

2. Put the file at a path that every user of the device can read and only administrators can change.

3. Set `NODE_EXTRA_CA_CERTS` to that path in the `env` block of Claude Code [managed settings](#interaction-with-claude-code-managed-settings). Follow [Add a key to Claude Code managed settings](/docs/third-party/claude-desktop/code-managed-settings).

   ```json /Library/Application Support/ClaudeCode/managed-settings.json theme={null}
   {
     "env": {
       "NODE_EXTRA_CA_CERTS": "/Library/Application Support/ClaudeCode/corp-ca.pem"
     },
     "parentSettingsBehavior": "merge"
   }
   ```

4. Quit and reopen Claude Desktop.

In the Claude tab and in local Code sessions, the agent then trusts the CA certificates in that file. A `NODE_EXTRA_CA_CERTS` value set with `launchctl setenv` has no effect on Claude Desktop.

On macOS, `curl` and `git` commands in a local Code session don't read `NODE_EXTRA_CA_CERTS`. If those commands fail certificate verification, give them a separate PEM file:

1. Create a file that holds the contents of `/etc/ssl/cert.pem` followed by every private CA certificate that `curl`, `git`, `pip`, and Python's `requests` library need. After step 3, those tools use this file in place of a CA file named in git's `http.sslCAInfo` setting, in pip's own settings, or on a `requests` session.
2. Store the file under `/Library/Application Support/ClaudeCode/`, where every user of the device can read it and only administrators can change it.
3. In the `env` block of Claude Code [managed settings](#interaction-with-claude-code-managed-settings), set both `CURL_CA_BUNDLE` and `GIT_SSL_CAINFO` to the file's path. New managed settings can replace Claude Desktop's policy, including the sandbox, so follow [Add a key to Claude Code managed settings](/docs/third-party/claude-desktop/code-managed-settings).
4. Quit and reopen Claude Desktop.

## Troubleshoot

For certificate errors, see [TLS-intercepting proxies](#tls-intercepting-proxies).

### "Can't reach" banner

The app could not get a response from the host the banner names. Behind a proxy this usually means the proxy resolved for that host is unreachable, requires a sign-in the app cannot perform, or does not allow the host.

Use **Copy report for IT** on the banner to capture the details, confirm the device's OS proxy settings (or the pinned key) point at a reachable HTTP proxy, and confirm the proxy allows the inference host listed in [Inference provider hosts](/docs/third-party/claude-desktop/firewall#inference-provider-hosts).

### Confirm which proxy is in effect

Open `main.log` in the app's [logs directory](/docs/third-party/claude-desktop/data-storage) and look for these lines:

* **Key pinned**: at startup, `[egress-proxy] pinned to fixed proxy at proxy.example.com:8080; OS proxy settings ignored` (or `pinned to PAC script at …`)
* **Proxy handed to the agent**: logged the first time and whenever it changes, for example `Resolved system proxy for Code sessions: http://proxy.example.com:8080`
* **Last proxy reused**: a `Keeping system proxy` line, when the OS answer was direct, SOCKS, or missing
* **Proxy not handed to a local Code session**: a line that contains `handing out no proxy`
* **SOCKS answer from the OS**: a `Skipping SOCKS proxy entry` line
* **Proxy variables from Claude Code managed settings**: a line that names the variables set or replaced, and the settings file they came from
* **Proxy handed to the built-in GitHub connector**: a `[github-mcp] bundled server connected` line that lists `HTTPS_PROXY` under `envKeys`

For the sandboxed shell, open `cowork_vm_node.log` in the same directory and look for these lines:

* **Key pinned when the sandbox starts**: `[VM:start] guest egress pinned to fixed proxy at …` (or `PAC script at …`)
* **Sandbox's copy of the script not downloaded**: `[VM:start] PAC fetch from … failed (…); guest connects directly`

### Agent connects directly while the app is proxied

The OS or PAC answer for the inference endpoint was `DIRECT` or SOCKS-only, or it allowed `DIRECT` beside a proxy that accepted no connection when a local Code session started. Adjust the PAC rule for the inference host, or pin `egressProxyUrl`.

### New sessions keep using a proxy after the device leaves its network

Once the app has been given a proxy for the inference endpoint, it keeps handing that proxy to new sessions while the OS or PAC answer is a direct connection, a SOCKS proxy, or no answer. To clear the proxy, quit and reopen Claude Desktop.

Local Code sessions are an exception: before one starts while the OS or PAC answer is a direct connection, the app skips that proxy if the inference endpoint accepts a connection and the proxy doesn't. A session that a [corporate launcher](/docs/third-party/claude-desktop/code-launcher) starts doesn't get this check.

### Built-in GitHub connector tools fail after the device changes networks

The connector's server keeps the proxy that the app resolved when the server started. Quit and reopen Claude Desktop.

### The sandboxed shell has no proxy on macOS while the app is proxied

macOS can refuse the download of the shell's [copy of the PAC script](#pac-script-for-the-sandboxed-shell) from a plain `http://` address. The app's [logs](/docs/third-party/claude-desktop/data-storage) then record `PAC fetch from … refused: macOS requires https for this address (App Transport Security)`. Serve the script over `https://`.

### Web fetches or MCP connections fail in Code sessions but inference works

Either the proxy resolved for the inference endpoint does not carry that traffic, or the answer for the inference endpoint was `DIRECT` and the agent has no proxy. See [The agent uses one proxy](#the-agent-uses-one-proxy).