# Offline installation
Source: https://claude.com/docs/third-party/claude-desktop/offline-installation

Install Claude Desktop on 3P on networks that can't reach downloads.claude.ai, or replace the standard package with the offline package on Windows or Linux.

Use the offline installer to install Claude Desktop on third-party (3P) on networks that can't reach `downloads.claude.ai`.

[Standard installs](/docs/third-party/claude-desktop/installation#install-the-app) fetch the VM workspace bundle and the Claude CLI binary from `downloads.claude.ai`. The offline installer has both components built in and verified against checksums compiled into the application, so sessions can start without any connection to Anthropic. The offline installers are much larger than the standard ones.

## Deploy the offline installer

Check the [system requirements](/docs/third-party/claude-desktop/installation#system-requirements), then follow these steps.

**1. Download the installer**

From a connected machine, download the installer from [your platform's download URL](#offline-installer-download-urls). For Linux, download the package's signature too, and check it, as described in [Install the offline package on Linux](#install-the-offline-package-on-linux).

**2. Turn off automatic updates**

Set [`disableAutoUpdates`](/docs/third-party/claude-desktop/configuration#disableautoupdates) to `true`. The app cannot reach the update feed from an air-gapped network, and you update the fleet by distributing each new offline installer through your MDM. In Claude Desktop 19.28495.1 or later, with `disableAutoUpdates` set to `true`, the app doesn't turn to `downloads.claude.ai` for a component that the offline installer includes.

**3. Turn off or mirror the model catalog**

Set [`modelCatalogEnabled`](/docs/third-party/claude-desktop/configuration#modelcatalogenabled) to `false`, or point [`modelCatalogUrl`](/docs/third-party/claude-desktop/configuration#modelcatalogurl) at a mirror inside your network. Otherwise the app keeps requesting the [model catalog](/docs/third-party/claude-desktop/telemetry#model-catalog) from `downloads.claude.ai`.

**4. Distribute the installer**

Bring the installer across your network boundary with your usual software-distribution process.

* **Windows devices without the app**: provision the package for all users, as described in [Deploy to Windows devices](/docs/third-party/claude-desktop/installation#deploy-to-windows-devices).
* **Windows devices that already have the standard package**: follow [Replace the standard package with the offline package on Windows](#replace-the-standard-package-with-the-offline-package-on-windows).
* **Linux devices**: follow [Install the offline package on Linux](#install-the-offline-package-on-linux).

With updates and the catalog fetch handled this way, the only egress an air-gapped deployment needs to run sessions is your inference provider. See [Firewall rules](/docs/third-party/claude-desktop/firewall). In Claude Desktop 19.28495.1 or later, the diagnostic report then doesn't test `downloads.claude.ai`.

[Web Fetch in Code sessions](/docs/third-party/claude-desktop/web-tools#web-fetch) checks each domain against Anthropic's blocklist, and fails if it can't reach `api.anthropic.com`. To let it fetch pages without that check, set [`skipWebFetchPreflight`](/docs/third-party/claude-desktop/configuration#skipwebfetchpreflight) to `true`.

### Offline installer download URLs

Each supported platform and architecture has a fixed download URL that serves the current offline installer:

| Platform | Format | Download URL |
| - | - | - |
| Windows (x64) | `.msix` | `https://claude.ai/api/desktop/win32/x64/offline/latest/redirect` |
| Windows (Arm) | `.msix` | `https://claude.ai/api/desktop/win32/arm64/offline/latest/redirect` |
| macOS (Apple silicon) | `.dmg` | `https://claude.ai/api/desktop/darwin/arm64/offline/latest/redirect` |
| macOS (Intel) | `.dmg` | `https://claude.ai/api/desktop/darwin/x64/offline/latest/redirect` |
| Linux (Ubuntu, x64, beta) | `.deb` | `https://claude.ai/api/desktop/linux/x64/offline/latest/redirect` |
| Linux (Ubuntu, Arm, beta) | `.deb` | `https://claude.ai/api/desktop/linux/arm64/offline/latest/redirect` |

Each URL redirects to the installer for the newest version whose rollout has completed. The redirect's `Location` header contains the version number, so tooling can detect a new version by sending a `GET` request to the URL without following the redirect. In a script, replace `claude.ai` in the URL with `api.anthropic.com`, because `claude.ai` can answer a script's request with HTTP 403.

If the offline installer for the version the URL serves is not yet available, the download fails with HTTP 404 rather than falling back to an older installer. This can happen just after a new version appears in the `Location` header. Keep the installer you last downloaded and retry later. On Linux, some versions might have no offline installer, and the download then works again with the next version.

## Replace the standard package with the offline package on Windows

In an elevated Windows PowerShell session, list the installed and provisioned packages:

```powershell theme={null}
Get-AppxPackage -AllUsers -Name Claude
Get-AppxProvisionedPackage -Online | Where-Object DisplayName -eq 'Claude'
```

* **One installed package, provisioned, an older `Version` than your offline package**: remove nothing. Have each signed-in user select **☰ > File > Exit** in Claude Desktop. [Back up each user's data](#back-up-user-data-before-a-package-change). Then run `Add-AppxProvisionedPackage -Online -PackagePath <path to offline .msix> -SkipLicense`. Users get the new version after they next sign in to Windows.
* **One installed package, the same `Version`**: follow [Replace a package when the versions match](#replace-a-package-when-the-versions-match). `Add-AppxProvisionedPackage` alone fails with error `0x80073CFB` ("The provided package is already installed") and removes the standard package's provisioning. If the package is provisioned, Anthropic's [`Install-Claude.ps1`](https://downloads.claude.ai/releases/enterprise/intune/Claude-Intune-README.md) prints "Nothing to do.", exits with code 0, and leaves the standard package in place.
* **More than one installed package**: have each user sign out of Windows, sign in, start Claude Desktop, and select **☰ > File > Exit**. Then list the packages again.
* **Anything else, or still more than one**: remove nothing and contact your Anthropic representative.

### Back up user data before a package change

As a precaution before you change the package, back up these folders, where they exist, for every user of the device. They can hold the user's [conversations and settings](/docs/third-party/claude-desktop/data-storage#where-data-lives). Before you copy, run `Get-Process -Name claude -ErrorAction SilentlyContinue` in an elevated Windows PowerShell session, and go on only when it lists nothing.

* `C:\Users\<user>\AppData\Local\Claude-3p`
* `C:\Users\<user>\AppData\Local\Packages\Claude_pzs8sxrjxfjjc\LocalCache`

For the backup:

* **Tool**: use a copy tool that supports paths longer than 260 characters, and check that it copied every file
* **Size**: each folder can be 10 GB or more
* **Profiles you can't reach**: a profile in a container that isn't attached, for example, isn't in the backup
* **Protection**: the backup holds full conversations and sign-ins. Encrypt it, restrict access to it, and delete it when you no longer need it.
* **Restore**: contact your Anthropic representative

### Replace a package when the versions match

Copy the offline `.msix` to each device. Complete these steps on one device first.

> [!WARNING]
>
> Once you remove the standard package, no user has Claude Desktop until you provision the offline package. In that time, Windows can delete each user's `C:\Users\<user>\AppData\Local\Packages\Claude_pzs8sxrjxfjjc` folder, for example when the user signs in. Make sure nobody signs in to Windows, signs out, or restarts the device until provisioning succeeds.

**1. Check where each user's data is**

Do this on each device, before you remove its package. From the system account or an elevated session, look in every user's profile, including users who aren't signed in, for these folders:

* `C:\Users\<user>\AppData\Local\Packages\Claude_pzs8sxrjxfjjc\LocalCache\Local\Claude-3p`
* `C:\Users\<user>\AppData\Local\Packages\Claude_pzs8sxrjxfjjc\LocalCache\Roaming\Claude-3p`

Find the first case that fits the device:

* **At least one user has one of these folders, or the device's Windows build is below 22000 (for example, Windows 10)**: don't remove the package, and contact your Anthropic representative. The `Claude_pzs8sxrjxfjjc` folder can hold [conversations and settings](/docs/third-party/claude-desktop/data-storage#where-data-lives) of Claude Desktop on 3P.
* **You can't look in a user's profile, for example because the user's profile container isn't attached or access is denied**: don't remove the package, and contact your Anthropic representative.
* **Any other device**: go on to the next step. The conversations and settings of Claude Desktop on 3P stay in `C:\Users\<user>\AppData\Local\Claude-3p`, outside the folder that Windows can delete. The `Claude_pzs8sxrjxfjjc` folder can hold data from Claude Desktop used outside 3P. The [backup](#back-up-user-data-before-a-package-change) in a later step covers its `LocalCache` folder.

**2. Quit Claude Desktop**

Have each signed-in user select **☰ > File > Exit**. The removal doesn't close an open app, and the provisioning then fails.

List the `claude` processes:

```powershell theme={null}
Get-Process -Name claude -ErrorAction SilentlyContinue
```

Go on only when it lists nothing.

**3. Back up each user's data**

Follow [Back up user data before a package change](#back-up-user-data-before-a-package-change).

**4. Remove the standard package**

Run `Get-Process -Name claude -ErrorAction SilentlyContinue` again, and go on only when it lists nothing.

From the system account, run `Uninstall-Claude.ps1`, one of Anthropic's [Intune scripts](https://downloads.claude.ai/releases/enterprise/intune/Claude-Intune-README.md). Otherwise, run these commands with the `PackageFullName` that `Get-AppxPackage` listed:

```powershell theme={null}
Get-AppxProvisionedPackage -Online | Where-Object DisplayName -eq 'Claude' | Remove-AppxProvisionedPackage -Online
Remove-AppxPackage -Package <PackageFullName> -AllUsers
```

Run `Get-AppxPackage -AllUsers -Name Claude` again. If it still lists a package, don't provision, don't have users sign out, and contact your Anthropic representative.

**5. Provision the offline package**

Right after the removal, run Anthropic's [Intune script](https://downloads.claude.ai/releases/enterprise/intune/Claude-Intune-README.md) `Install-Claude.ps1 -MsixPath <path to offline .msix>` from the system account, or this command from an elevated session:

```powershell theme={null}
Add-AppxProvisionedPackage -Online -PackagePath <path to offline .msix> -SkipLicense
```

If the command fails with error `0x80070005` ("Access is denied"), or the script prints "ERROR: Access is denied." and exits with code 1, have each signed-in user select **☰ > File > Exit**. Then run it again right away. If it fails again or with another error, don't restart or have users sign out, and contact your Anthropic representative.

**6. Check the result**

Users get the app after they next sign in to Windows. Have a user without administrator rights who has used Claude Desktop sign in and confirm that a conversation and a task start and that earlier conversations are listed. If they don't, contact your Anthropic representative.

## Install the offline package on Linux

The offline `.deb` supports Ubuntu 22.04 or later, on x64 and Arm. It doesn't support Debian, and there is no RPM package.

The package includes Claude Desktop, the Claude CLI binary, and the VM workspace bundle. It doesn't include the system packages that Claude Desktop uses. `apt` installs those from the package mirror that your devices already use, so check that your mirror has them:

* **For tasks**: the [QEMU and UEFI firmware packages](https://code.claude.com/docs/en/desktop-linux#cowork-requirements). That list also names `virtiofsd`, which is optional with the offline package. If the device has no `virtiofsd`, Claude's virtual machine uses the copy in the package, even if the [readiness check](/docs/third-party/claude-desktop/installation#check-device-readiness) reported `virtiofsd` as missing before the install.
* **For the sandbox in Code sessions**: `bubblewrap` and `socat`
* **For SSH remote sessions**: `openssh-client`
* **For saved sign-ins and keys**: `gnome-keyring`, unless the device has KDE Plasma

Check each device's storage too:

* **Disk space**: the package takes about 3 GB. Each user who runs tasks also needs the free space listed under [System requirements](/docs/third-party/claude-desktop/installation#system-requirements), in their home folder.
* **Mount options**: allow programs to run from `~/.config/Claude-3p`. If that folder is on a file system that's mounted with `noexec`, sessions can't start. The app then says to reinstall Claude, which doesn't help.

Run the commands in each step in your terminal.

**1. Deliver your configuration**

Deliver [your configuration](/docs/third-party/claude-desktop/installation#choose-a-configuration-delivery-model) to the devices before you install the package. To stop the app from contacting Anthropic, that configuration needs the keys under [Turn off connections to Anthropic](/docs/third-party/claude-desktop/telemetry#turn-off-connections-to-anthropic) too.

* **If you use the [in-app configuration window](/docs/third-party/claude-desktop/in-app-configuration)**: change those settings in the window before you export the file, because the app can ignore the settings in an exported file that you edit.
* **If you use `/etc/claude-desktop/managed-settings.json`**: don't put those keys in the file on their own. The app then [ignores the user's local configuration](/docs/third-party/claude-desktop/configuration-format#which-configuration-source-applies-on-a-device), including its inference provider, and tries to load claude.ai.

**2. Download the package and its signature**

Use a computer that's connected to the internet and has `curl`, `dpkg-deb`, and `gpg` 2.4.1 or later, such as an Ubuntu 24.04 computer. Start in an empty folder. For Arm devices, change `x64` to `arm64` in the first command. If you have both kinds of device, use a folder for each.

```bash theme={null}
arch=x64
url=$(curl -fsS -o /dev/null -w '%{redirect_url}' "https://api.anthropic.com/api/desktop/linux/$arch/offline/latest/redirect")
curl -fo claude-desktop-offline.deb "$url"
curl -fo claude-desktop-offline.deb.asc "$url.asc"
```

You now have both files in the current folder.

**3. Check the signature**

`apt` doesn't check the signature of a file that you download, so check it yourself. On the same computer, import Anthropic's signing key and verify the package:

```bash theme={null}
curl -fsSLO https://downloads.claude.ai/claude-desktop/key.asc
gpg --import key.asc
gpg --assert-signer 31DDDE24DDFAB679F42D7BD2BAA929FF1A7ECACE \
  --verify claude-desktop-offline.deb.asc claude-desktop-offline.deb
```

Go on only if `gpg` prints both of these lines.

```text theme={null}
gpg: Good signature from "Anthropic Claude Code Release Signing <security@anthropic.com>" [unknown]
gpg: asserted signer '31DDDE24DDFAB679F42D7BD2BAA929FF1A7ECACE'
```

`gpg` also warns that the key isn't certified with a trusted signature. You can ignore that warning. Stop if `gpg` says that the key is revoked or expired.

The signature doesn't tell you which package the file is. Run `dpkg-deb -f claude-desktop-offline.deb Version Architecture`. Check that the version is the one you expect and ends in `+offline`, and that the architecture is `amd64` for x64 devices or `arm64` for Arm devices.

**4. Install the package**

Copy the `.deb` to each device. If other people can change the file before it reaches the device, check the file again on the device:

* **Ubuntu 24.04 or later**: copy the `.asc` file and `key.asc` too, and repeat the `gpg` and `dpkg-deb` checks.
* **Ubuntu 22.04**: `gpg` is too old for that check. Instead, run `sha256sum` on the `.deb` on the computer where you checked the signature and again on the device, and go on only if the two results match. Don't send the first result along with the file, because someone who can change the file could change the result too.

From the folder that holds the `.deb`, run:

```bash theme={null}
sudo apt install ./claude-desktop-offline.deb
```

If `apt` can't reach a mirror, it stops with `Failed to fetch`. Run this command instead:

```bash theme={null}
sudo apt install --no-install-recommends ./claude-desktop-offline.deb
```

This command skips the packages for tasks, the sandbox, and SSH remote sessions. It also skips `gnome-keyring`, which the app needs to save sign-ins and encrypt saved keys, unless the device has KDE Plasma. Install the skipped packages before people start work. If `apt` still stops with `Failed to fetch`, Claude Desktop needs the package that the message names, so install that package first.

**5. Add users to the kvm group**

Tasks need access to the device's virtualization. Run `sudo usermod -aG kvm <username>` for each person who uses the device, then restart the device. Logging out and back in isn't always enough.

**6. Check the result**

* Run `dpkg-query -W claude-desktop`. The version ends in `+offline`.
* Run `ls /usr/bin/bwrap /usr/bin/socat`. If either file is missing, install `bubblewrap` and `socat`. Without them, Code sessions run commands outside the sandbox. On Ubuntu 24.04 or later, AppArmor can also block the sandbox, and shell commands in Code sessions then fail or run outside it. For what to do on your Ubuntu version, see [AppArmor on Ubuntu](/docs/third-party/claude-desktop/code-sandbox#apparmor-on-ubuntu).
* Open Claude Desktop, and start a Code session and a task.

If the app reports missing or damaged files or a download error, [repair the package](#repair-the-offline-package-on-linux).

### Repair the offline package on Linux

If a file in the package is damaged and [`disableAutoUpdates`](/docs/third-party/claude-desktop/configuration#disableautoupdates) is `true`, the app shows one of these messages:

* **Failed to start Claude's workspace**, followed by a message that begins **Claude couldn't install a file from its own package**. The damaged file belongs to the VM workspace bundle.
* A message that begins **Claude Code's files are missing or damaged**. The damaged file belongs to the Claude CLI binary.

Without `disableAutoUpdates`, the app first tries to download a replacement from `downloads.claude.ai`. If your network blocks that host, the app shows a download error instead, and the fix is the same.

To list the damaged files, run `dpkg --verify claude-desktop` in a terminal. Then run `sudo apt install --reinstall ./claude-desktop-offline.deb` with the `.deb` of the installed version, and restart the app. If the device gets the package from your own apt repository, run `sudo apt-get install --reinstall claude-desktop` instead.

### Update the offline package on Linux

The offline package doesn't add Anthropic's apt repository, so you deliver each new version. Repeat the steps in [Install the offline package on Linux](#install-the-offline-package-on-linux), or serve the package from your own apt repository:

1. Download the new `.deb` and check its signature.
2. Rename the file with `dpkg-name`, from the `dpkg-dev` package, and add the file to your repository.
3. Sign your repository with your own key, and name that key with `signed-by` in each device's apt source. Don't use `trusted=yes`, because `apt` then accepts your repository without a valid signature.

Keep the offline package in an apt repository of its own. If a device with the standard package can reach this repository, `apt` replaces that package with the same or a newer offline version. The offline package writes an apt pin that blocks standard versions. A pin of your own on `claude-desktop` can override it. If you repackage the file, keep `+offline` in its version.

#### Schedule updates on Linux devices

Each update needs administrator rights. To update devices without a password prompt, add your apt repository to each device's apt sources. Then run these commands as root once a day, from a systemd timer or your management agent:

```bash theme={null}
dpkg --configure -a
apt-get update
apt-get install -y --only-upgrade -o DPkg::Lock::Timeout=600 -o APT::Keep-Downloaded-Packages=false claude-desktop
apt-get clean
```

Run all four commands, even if one fails. Plan for the following:

* **Monitoring**: the commands can succeed without an update when your repository is down, so monitor the version that each device has.
* **Disk space**: keep 6 GB free on each device for an update. If the app is open during the update, about 2.5 GB of that space stays in use until the app restarts.
* **An interrupted update**: the commands finish it the next time they run. If your repository no longer holds the new version, run `sudo apt-get install --reinstall claude-desktop` on the device. This command puts back the version that the device had before the update, so keep that version in your repository until every device has the new one.
* **An interrupted install from a `.deb` file**: run the install command again. Until you do, `apt` installs nothing else, including Ubuntu's security updates.
* **`unattended-upgrades`**: don't add your repository to it. When one download fails, it skips Ubuntu's security updates too.

To move open apps to the new version, see [Restart open apps after you install a new version](/docs/third-party/claude-desktop/updates#restart-open-apps-after-you-install-a-new-version).

### Switch between the standard and offline packages on Linux

You can install one package over the other. Each user's conversations and settings stay in `~/.config/Claude-3p`.

#### From the standard package to the offline package

1. Choose an offline package whose version is the same as the installed version or newer.
2. Follow [Install the offline package on Linux](#install-the-offline-package-on-linux).
3. Remove Anthropic's apt repository. If the repository stays, `apt` keeps contacting `downloads.claude.ai`.

   ```bash theme={null}
   sudo rm -f /etc/apt/sources.list.d/claude-desktop.list /etc/apt/sources.list.d/claude-desktop.sources /etc/apt/sources.list.d/claude-desktop-updates.sources
   ```

#### From the offline package to the standard package

1. If the device gets the offline package from your own apt repository, remove that apt source.
2. Add Anthropic's apt repository, so that `apt` checks the package's signature. Follow only step 1 under [Install](https://code.claude.com/docs/en/desktop-linux#install).
3. Install the standard package. If `apt` lists the change as a downgrade, confirm it.

   ```bash theme={null}
   sudo apt update && sudo apt install claude-desktop/stable
   ```

The app then downloads its components from `downloads.claude.ai` again. On Ubuntu 24.04 or later, tasks in the standard package need `virtiofsd` from the `universe` component of your mirror.

The offline package turned off unattended upgrades for Claude Desktop. To turn them back on:

1. If you set `CLAUDE_DESKTOP_ADD_REPO` in `/etc/default/claude-desktop`, remove that line.

2. Delete the repository entry that you added, and have the package write its own entry and the setting for unattended upgrades:

   ```bash theme={null}
   sudo rm -f /etc/apt/sources.list.d/claude-desktop.list /etc/apt/sources.list.d/claude-desktop.sources /etc/apt/sources.list.d/claude-desktop-updates.sources && sudo dpkg-reconfigure claude-desktop
   ```

3. Check that `/etc/apt/apt.conf.d/50claude-desktop` exists.

## SSH remote sessions with the offline installer

With the offline installer, neither the device nor the host needs to reach `downloads.claude.ai` to set up a Linux host for an [SSH remote session](/docs/third-party/claude-desktop/ssh-remote-sessions). The installed Claude Desktop package then includes copies of the two programs that Claude Desktop [puts on a host](/docs/third-party/claude-desktop/ssh-hosts#files-on-the-host), the remote server and the Claude Code engine. Claude Desktop uses those copies without a setting.

* **Linux hosts**: both programs are included for x64 and arm64, with glibc or musl. Claude Desktop uploads them over the SSH connection. Expect an upload for each user account on a host and each Claude Desktop version, of about 3 MB for the remote server and 100 MB for the engine.
* **macOS and Windows hosts**: neither program is included. If `downloads.claude.ai` is blocked, the session fails with a message that the installer doesn't include the programs, so connect to Linux hosts only.
* **Updates of both programs**: the Claude Desktop version determines the version of both programs. With [`disableAutoUpdates`](/docs/third-party/claude-desktop/configuration#disableautoupdates) set, both programs change on your hosts only when you distribute a new installer. Claude Desktop also starts the engine with [`DISABLE_AUTOUPDATER`](https://code.claude.com/docs/en/env-vars) set to `1`, which turns off the engine's background updates.

The host still has to reach your inference endpoint and, if configured, your OTLP collector. See [Host requirements](/docs/third-party/claude-desktop/ssh-hosts#host-requirements).