# Notice about older servers
Source: https://claude.com/docs/third-party/claude-desktop/older-servers

Dismiss the Claude Desktop notice about older servers (Some servers may need an update), and check whether your HTTPS and SSH servers need a change.

The Claude Desktop notice "Claude may stop connecting to some older servers" is an advance warning of a security change. Nothing is broken, and the notice appears even when none of your servers is affected. The notice's **Details** window is titled **Some servers may need an update** or **An upcoming change for some servers**.

The steps apply to Claude for Government and [Claude Desktop on third-party (3P)](/docs/third-party/claude-desktop/overview).

> [!NOTE]
>
> Hosts for [SSH remote sessions](/docs/third-party/claude-desktop/ssh-remote-sessions) have a separate notice, with different requirements and dates. See the [changelog](/docs/cowork/changelog#v19-39161-1).

## Affected connections and dates

In chats and tasks, Claude runs commands such as `curl`, `git`, and `ssh`. When Claude runs them there, these commands will stop connecting to HTTPS and SSH servers that support only older encryption methods, such as finite field Diffie-Hellman key exchange or DSA keys.

Have your servers ready by January 4, 2027. That date replaces any other one in the notice or the changelog. The change also applies to 3P with the [Enterprise Admin Console](/docs/third-party/claude-desktop/admin-console), where users don't see the notice.

## Dismiss the notice

To dismiss the notice, click **Done** if the **Details** window is open. Then click the **X** on the notice at the top of the app. The notice can return, for example after an app update.

Whether an administrator can hide the notice depends on your deployment:

* **Claude for Government**: the notice goes away by itself within 24 hours of appearing. The admin portal has no setting that hides it.
* **3P**: an administrator can hide the notice and the app's other deprecation warnings until their last 24 hours. Set [`disableConfigDeprecationWarnings`](/docs/third-party/claude-desktop/configuration#disableconfigdeprecationwarnings) to `true` in the [configuration source that your devices use](/docs/third-party/claude-desktop/configuration-format#which-configuration-source-applies-on-a-device).

## Check your servers

Run the checks from your users' network. Check the servers that your plugins' command-line tools connect to, and the servers on your list of allowed hosts. To find that list, follow the steps for your deployment:

* **Claude for Government**: in the admin portal, go to **Settings > Config > Sessions and access > Allowed network hosts**. [**Allowed network hosts**](/docs/government/config/settings#allowed-network-hosts) can differ by organization and directory group.
* **3P**: find [`allowedEgressHosts`](/docs/third-party/claude-desktop/configuration#allowedegresshosts), or its earlier name `coworkEgressAllowedHosts`, in your configuration. In the Enterprise Admin Console, go to **Organization settings > Desktop 3P > Capabilities > Allowed egress hosts**.

For a wildcard entry, such as `*` or `*.example.com`, check the servers that your users have Claude connect to.

### Check an HTTPS server

You need a Bash terminal in which the output of `openssl version` starts with `OpenSSL` and shows version 3 or later:

* **Windows**: use Git Bash or Windows Subsystem for Linux (WSL).
* **macOS**: install OpenSSL first, because the built-in `openssl` is LibreSSL, which can give wrong results.

In that terminal, run this command with your server's name and port. If your users reach the server through a proxy, add the proxy after `s_client`, as in `-proxy proxy.example.com:8080`.

```bash theme={null}
openssl s_client -connect git.example.com:443 \
  -cipher ECDHE+AESGCM -groups P-256:P-384:P-521 \
  </dev/null 2>&1 | grep -E 'Cipher is|sigalg'
```

Find the first result in this list that matches your output, and follow its instructions. After each change, run the command again.

* **No output**: the check didn't run or didn't reach the server. Run the command without the `| grep` part to see the error.
* **`Cipher is (NONE)`**: confirm that the port is right and that no firewall or proxy blocks the connection. Then turn on ECDHE cipher suites that use AES-GCM, and turn on the P-384 curve. Keep the server's current cipher suites turned on too. If the server's certificate has a DSA key, replace it with an ECDSA or RSA certificate.
* **A `sigalg` value that starts with `dsa` or `DSA`**: get a certificate from a certificate authority that signs with ECDSA or RSA
* **`Cipher is` followed by a cipher name**: the server needs no change

### Check an SSH or SFTP server

In a terminal, run this command with your server's name and port:

```bash theme={null}
ssh -o "KexAlgorithms=-diffie-hellman-*,mlkem*,sntrup*" -o "HostKeyAlgorithms=-ssh-dss*,ssh-rsa*" -p 22 git.example.com
```

Find the first result in this list that matches your output, and follow its instructions. After each change, run the command again.

* **`no matching key exchange method found`**: add `ecdh-sha2-nistp521` alongside the server's current key exchange methods
* **`no matching host key type found`**: add a 384-bit ECDSA host key alongside the server's current keys, and update any client that pins the server's fingerprint. If the server's `HostKeyAlgorithms` setting doesn't allow ECDSA, also add the new key's type to that setting, such as `ecdsa-sha2-nistp384`.
* **`REMOTE HOST IDENTIFICATION HAS CHANGED`**: you can get this warning after a host key is added to the server, but it can also mean that someone is intercepting the connection. If nobody recently added a host key to the server, don't remove or trust any keys, and contact your security team. Otherwise, follow these steps:
  1. On the server itself, not over this connection, get the fingerprint of the host key of the type that the warning names. For example, for an ECDSA key on a Linux or macOS server, run `ssh-keygen -lf /etc/ssh/ssh_host_ecdsa_key.pub`.
  2. Confirm that it matches the fingerprint in the warning. If it doesn't, stop and contact your security team.
  3. On your computer, run `ssh-keygen -R git.example.com` to remove the saved key, using the host name that the warning shows. For a port other than 22, include the port, as in `ssh-keygen -R "[git.example.com]:2222"`.
  4. Run the check again, and trust the server only if the prompt shows the same fingerprint.
* **A prompt to trust the server or enter a password, a successful sign-in, or `Permission denied` followed by sign-in methods such as `(publickey)`**: the server needs no change for chats and tasks

## Switch Azure DevOps and AWS CodeCommit to HTTPS

In chats and tasks, Git over SSH will stop working with Azure DevOps and AWS CodeCommit. If your users work with either service, have them set up HTTPS credentials for the service and change each clone's remote to the repository's `https://` URL.

If your [list of allowed hosts](#check-your-servers) allows the SSH host for Azure DevOps, also allow the host in the repository's `https://` URL, such as `dev.azure.com` or `your-org.visualstudio.com`. On 3P, if an entry for either service ends in `:22`, allow the HTTPS host on port 443.