# Deploy plugins from a directory
Source: https://claude.com/docs/third-party/claude-desktop/organization-plugins

Distribute organization plugins to Claude Desktop on 3P by copying them to the system-wide org-plugins directory on each device.

The organization plugins directory (`org-plugins/`) is a system-wide folder that Claude Desktop loads [plugins](/docs/plugins/overview) from. Use it when devices can't reach a git server or an HTTPS file host.

Plugins in this directory are available in the Claude tab. Code sessions don't load their skills, commands, sub-agents, or hooks, so use a marketplace for a plugin that must reach Code sessions.

> [!NOTE]
>
> For most deployments, use a [plugin marketplace](/docs/third-party/claude-desktop/plugin-marketplaces) instead.

## Deploy a plugin

1. Create the [directory](#plugin-directory-location) on each device, and let only administrators change it.
2. Copy each [plugin's folder](#plugin-structure) into the directory with your MDM or software-distribution tool.
3. Relaunch Claude Desktop. The plugin appears on the **Plugins** page for users to install, unless you [install it automatically](#install-a-plugin-automatically).

If a plugin or a server in its `.mcp.json` is missing, the **MCP servers** section of the [diagnostic report](/docs/third-party/claude-desktop/installation-troubleshooting#generate-a-diagnostic-report) says why.

## Plugin directory location

Use the path for each device's platform:

| Platform | Path |
| - | - |
| macOS | `/Library/Application Support/Claude/org-plugins/` |
| Windows | `C:\Program Files\Claude\org-plugins\` |
| Linux (Claude Desktop 18.35363.0 or later) | `/etc/claude-desktop/org-plugins/` |

Claude Desktop treats this directory, when it exists, as a source that an admin provisioned, so only administrators should be able to create or modify it:

* **macOS**: make `root` the owner of the directory, everything in it, and the `Claude` folder above it. Give group and others no write access to any of them.
* **Windows**: Claude Desktop reads the directory from `Program Files` (not `ProgramData`) so that only administrators can create or modify it
* **Linux**: make `root` the owner of the directory, everything in it, and the `/etc/claude-desktop` folder above it. Give group and others read access but no write access: mode `755` for folders and for the programs and scripts that a plugin runs, and `644` for other files. To create the folders, run `sudo install -d -m 755 /etc/claude-desktop /etc/claude-desktop/org-plugins` in a terminal.

If a plugin's folder is a symlink, Claude Desktop follows it, so protect the link's target, its contents, and the folders that hold it in the same way. Inside a plugin, Claude Desktop skips symlinks that point outside the plugin.

## Plugin structure

Each subdirectory of `org-plugins/` is one plugin. The directory name is the plugin's canonical name.

```text theme={null}
org-plugins/
└── code-reviewer/
    ├── .claude-plugin/
    │   └── plugin.json
    ├── version.json
    ├── .mcp.json
    ├── agents/
    │   └── code-reviewer.md
    ├── commands/
    │   └── find-all-bugs.md
    └── skills/
        └── security-review/
            └── SKILL.md
```

* **`.claude-plugin/plugin.json`**: the manifest. Claude Desktop ignores a folder without one, unless a top-level `SKILL.md` declares `agents` or `mcpServers` in its frontmatter.
* **`version.json`**: the version that [triggers updates](#update-or-withdraw-a-plugin), such as `{"version": "1.2.3"}`
* **`.mcp.json`**: the plugin's [MCP servers](#mcp-servers-in-a-directory-plugin)
* **`agents/`, `commands/`, `skills/`, and `hooks/`**: sub-agents, slash commands, skills, and [hooks](/docs/third-party/claude-desktop/hooks), in the [Claude Code plugin format](https://code.claude.com/docs/en/plugins)

To distribute a single skill, place it under `skills/<name>/SKILL.md` in a plugin that has a `plugin.json`.

### MCP servers in a directory plugin

List the plugin's servers by name in `.mcp.json`:

```json .mcp.json theme={null}
{
  "mcpServers": {
    "internal-search": { "type": "http", "url": "https://mcp.example.corp", "oauth": true }
  }
}
```

* **Remote servers**: set `type`, not `transport`, to `http` or `sse`. An entry supports only `url`, `headers`, and `oauth`. Give the final address in `url`, because Claude Desktop [doesn't follow redirects to another address](/docs/third-party/claude-desktop/managed-mcp-servers#troubleshoot-a-managed-server).
* **Local servers**: set `command`, with optional `args` and `env`. Give `command` as a program name on `PATH` or an absolute path, using `${CLAUDE_PLUGIN_ROOT}` for the plugin's directory under `org-plugins/`. A local entry that references `${user_config.<key>}` is skipped.
* **Tool permissions**: [set them in your managed configuration](/docs/third-party/claude-desktop/plugin-mcp-servers#set-tool-permissions-for-a-plugin-server), because `.mcp.json` can't set a `toolPolicy`
* **Desktop extensions**: in Claude Desktop 20.10192.0 or later, a plugin can bundle a local server as a `.mcpb` or `.dxt` file. Put the file in the plugin's folder, and give its path from that folder in `plugin.json`, such as `"mcpServers": "./internal-search.mcpb"`. Claude Desktop doesn't start a file that requires a setting from the user, such as an API key, or a file that `plugin.json` names by its web address. Earlier versions don't start any such file from this directory.

Claude Desktop starts the plugin's local servers even when [`isLocalDevMcpEnabled`](/docs/third-party/claude-desktop/configuration#islocaldevmcpenabled) is `false`, except the servers in `.mcpb` and `.dxt` files. To keep those files from starting, see [Restrict MCP servers](/docs/third-party/claude-desktop/extensions#restrict-mcp-servers).

A plugin's local MCP server runs as the user, so have the server keep its caches and logs outside this directory, such as in the user's home folder. A server in a `.mcpb` or `.dxt` file also loses what it saves in its own folder, because Claude Desktop unpacks the file again after each launch.

## Install a plugin automatically

To install a plugin automatically for every user, set `installationPreference` in the plugin's `.claude-plugin/plugin.json`:

```json theme={null}
{
  "name": "code-reviewer",
  "version": "1.0.0",
  "description": "Internal code review assistant",
  "installationPreference": "required"
}
```

* **`"available"` (default)**: users install the plugin themselves
* **`"auto_install"`**: the plugin installs automatically. If a user uninstalls it, it stays uninstalled.
* **`"required"`**: the plugin installs automatically, and **Uninstall** is hidden. If a user's copy is removed, it reinstalls at the next sync.

A change takes effect at the next sync, which happens at launch or when a session starts.

## Update or withdraw a plugin

To roll out a new version, update the plugin's files and change the `version` string in `version.json`. Users get the change at their next launch, even if the version is lower. Without `version.json`, Claude Desktop uses the folder's modification time.

To withdraw a plugin, remove its folder from `org-plugins/`. Claude Desktop 1.46388.1 or later unregisters each user's copy at the next sync. Earlier versions leave the copy installed.