# Overview
Source: https://claude.com/docs/third-party/claude-desktop/overview

Run Claude Desktop against your own cloud inference provider

Claude Desktop on third-party (3P) is a deployment mode of Claude Desktop that routes all model inference through a provider you configure: Google Cloud's Agent Platform, Amazon Bedrock, Microsoft Foundry, Claude Platform on AWS, Claude Models on Google Cloud (Anthropic managed), any compatible gateway you operate, or the Anthropic API directly.

You get the full Claude Desktop experience (the Claude and Code tabs, including file creation, multi-step research, and sub-agent coordination) with inference and billing handled by the provider you choose. [Unified Claude](/docs/third-party/claude-desktop/unified-claude) combines chats and longer tasks into one experience.

## Who it's for

Claude Desktop on 3P is designed for organizations whose security, regulatory, or contractual requirements prevent them from sending data through Anthropic's first-party products (claude.ai or the Claude API).

How far a deployment is separated from Anthropic depends on the provider you choose. On Google Cloud's Agent Platform and Amazon Bedrock, the cloud provider processes conversation data in the regions that your configuration allows. On Microsoft Foundry, Anthropic operates the Claude models, and residency depends on the Foundry deployment type. On the Claude API, Claude Platform on AWS, and Claude Models on Google Cloud (Anthropic managed), conversations are sent to Anthropic. Review [Data handling by provider](#data-handling-by-provider) and [Data residency and international deployment](#data-residency-and-international-deployment) before choosing a provider.

If your organization can use Anthropic's first-party products directly, [standard Claude Desktop](/docs/cowork/overview) on a Team or Enterprise plan is simpler to deploy and releases new features more quickly than Claude Desktop on 3P.

## Set up Claude Desktop on 3P

You install the Claude Desktop app and give it a configuration that points to your inference provider.

![Diagram of a deployment. The Enterprise Admin Console, an MDM profile, or a bootstrap server delivers your configuration to Claude Desktop on each user's device. Claude Desktop sends model requests to the inference provider that you choose.](https://mintcdn.com/claude-ai/OfGHVSmx8v2xN56x/images/third-party/diagrams/deployment-parts.svg?fit=max\&auto=format\&n=OfGHVSmx8v2xN56x\&q=85\&s=b496a93345c50a15306aebcfc60f508d)

> [!NOTE]
>
> To try Claude Desktop on 3P before a rollout, [set up a single machine](/docs/third-party/claude-desktop/installation#single-machine-setup).

**1. Check your devices**

Review the [system requirements](/docs/third-party/claude-desktop/installation#system-requirements), then [check device readiness](/docs/third-party/claude-desktop/installation#check-device-readiness).

**2. Prepare your inference provider**

Follow the guide for an [LLM gateway](/docs/third-party/claude-desktop/gateway), [Amazon Bedrock](/docs/third-party/claude-desktop/bedrock), [Amazon Bedrock Mantle](/docs/third-party/claude-desktop/mantle), [Claude Platform on AWS](/docs/third-party/claude-desktop/claude-platform-on-aws), [Google Cloud's Agent Platform](/docs/third-party/claude-desktop/vertex), [Claude Models on Google Cloud (Anthropic managed)](/docs/third-party/claude-desktop/google-cloud-anthropic-managed), [Microsoft Foundry](/docs/third-party/claude-desktop/foundry), or the [Claude API](/docs/third-party/claude-desktop/claude-api).

**3. Allow network access**

Allow the [required hosts](/docs/third-party/claude-desktop/firewall) through your firewall. If you plan to use the Enterprise Admin Console, also allow the [console's sign-in and configuration hosts](/docs/third-party/claude-desktop/admin-console#required-hosts). If your devices use a proxy, see [Network proxy](/docs/third-party/claude-desktop/network-proxy).

**4. Deliver the configuration**

[Choose a delivery model](/docs/third-party/claude-desktop/installation#choose-a-configuration-delivery-model), then follow the guide for the [Enterprise Admin Console](/docs/third-party/claude-desktop/admin-console), [MDM](/docs/third-party/claude-desktop/mdm), or a [bootstrap server](/docs/third-party/claude-desktop/bootstrap). If your provider is the Claude API, use MDM or a bootstrap server.

**5. Install the app**

[Install Claude Desktop](/docs/third-party/claude-desktop/installation#install-the-app) on users' devices, then [verify the deployment](/docs/third-party/claude-desktop/installation#verifying-the-deployment).

## Architecture

| Component | Standard Claude Desktop | Claude Desktop on 3P |
| - | - | - |
| Model inference | Anthropic API | Your configured provider endpoint (Google Cloud's Agent Platform, Amazon Bedrock, Microsoft Foundry, Claude Platform on AWS, Claude Models on Google Cloud (Anthropic managed), or gateway), or the Anthropic API |
| Web application | Loaded from claude.ai | Bundled inside the desktop app |
| User identity | Anthropic account | A random device identifier, plus an account where the deployment uses one (see [User identity and local data](/docs/third-party/claude-desktop/data-storage)) |
| Conversation storage | Anthropic backend | Local disk on the user's machine, and the remote host for [SSH remote sessions](/docs/third-party/claude-desktop/ssh-remote-sessions) |
| Code execution sandbox | Local VM | Local VM (identical) |
| Configuration | Admin console at claude.ai | OS-native configuration (MDM-managed or per-user), a bootstrap server, or the claude.ai admin console |

### Security posture

* **Conversation content goes only to your configured endpoint.** The app sends prompts, responses, files, and tool outputs only to your configured inference endpoint and stores them only on the local machine. If you enable [SSH remote sessions](/docs/third-party/claude-desktop/ssh-remote-sessions), Claude Code runs those sessions on a remote host, which also receives that content, sends it to your endpoint, and stores it. What happens to that content at the endpoint depends on the provider, as described under [Data handling by provider](#data-handling-by-provider).
* **Sandboxed tool execution.** In tasks, shell commands run in a hardened VM, file access is scoped to your allowed folders, and web fetches are scoped to your egress allowlist. For Code sessions, see [Sandbox and file access in Code sessions](/docs/third-party/claude-desktop/code-sandbox).
* **Auditable telemetry.** [Crash reports and product analytics](/docs/third-party/claude-desktop/telemetry#telemetry-categories) are scrubbed of conversation and user data before being sent to Anthropic, and can be fully disabled via configuration keys. Independently, you can export session activity to your own OpenTelemetry collector. The export is metadata only by default, with prompt and tool content available as an explicit opt-in. If you turn on [skill scanning](/docs/third-party/claude-desktop/extensions#skill-scanning), the export also carries records of scan results. A record's summary can quote the skill or plugin. In Claude Desktop 20.3155.0 or later, the export also carries [users' ratings of Claude's replies](/docs/third-party/claude-desktop/telemetry-export#what-the-export-carries), with the comments that the users type.
* **Centrally managed.** Configuration is delivered through your existing MDM (Jamf, Intune, Workspace ONE, Group Policy), a [bootstrap server](/docs/third-party/claude-desktop/bootstrap), or the [admin console](/docs/third-party/claude-desktop/admin-console). End users can't edit a configuration that MDM delivers. End users can switch from that configuration to standard Claude Desktop by signing in to claude.ai. On Claude Desktop 2.37337.0 or later, a user who signs in to any organization that uses the admin console can move the device to that organization's configuration. To prevent both changes, restrict the device to Claude Desktop on 3P in the MDM profile, as described under [Restrict a device to one deployment mode](/docs/third-party/claude-desktop/mdm#restrict-a-device-to-one-deployment-mode).

For a detailed treatment of the threat model, sandbox boundaries, and data flows, request access to the [Claude Cowork Desktop Security Architecture Overview](https://trust.anthropic.com/resources?s=2a7bbzo1lyymvdt551q7kl\&name=claude-cowork-desktop-security-architecture-overview) on Anthropic's Trust Center. For architecture, telemetry, and controls information specific to Claude Desktop on 3P, see the [Claude Desktop Security Overview (Third-party platforms)](https://trust.anthropic.com/resources?s=0c8rx4s7mm5ierz8ppetfs\&name=claude-cowork-security-overview-\(third-party-platforms\)) on the Trust Center.

## Data handling by provider

Once conversation content reaches your inference endpoint, how it is handled depends on the provider you configured.

For Google Cloud's Agent Platform and Amazon Bedrock, data handling is governed by [Google Cloud](https://cloud.google.com/vertex-ai/generative-ai/docs/data-governance) and [Amazon Bedrock](https://docs.aws.amazon.com/bedrock/latest/userguide/data-protection.html) respectively.

Microsoft Foundry offers Claude models in two hosting options, Hosted on Azure and Hosted on Anthropic, and you choose one when you configure the model deployment in Microsoft Foundry. Under both options, Anthropic operates the Claude models and handles conversation data as an independent processor for Microsoft. Your use of Claude through Microsoft Foundry is subject to Anthropic's data use terms.

* Deployments hosted on Azure run inference in an Anthropic-operated service on Azure infrastructure, not in your Azure tenant. For deployments hosted on Azure, Anthropic processes prompts and completions on Azure infrastructure and stores retained content there. Retained content includes content flagged by Anthropic's safety systems for Anthropic to review. Operational data that contains no prompts or completions is stored on Anthropic's systems outside Azure. Examples include safety classifier scores, identifiers, and usage and billing data.
* Deployments hosted on Anthropic send prompts and completions to Anthropic's own infrastructure for inference.

See [hosting options for Claude in Microsoft Foundry](https://platform.claude.com/docs/en/build-with-claude/claude-in-microsoft-foundry#hosting-options) for details.

On Claude Platform on AWS and Claude Models on Google Cloud (Anthropic managed), your users' conversations are sent to Anthropic and governed by Anthropic's [Commercial Terms of Service](https://www.anthropic.com/legal/commercial-terms).

For the Anthropic API, Anthropic processes conversation data under your Anthropic agreement, as described on the [Claude API](/docs/third-party/claude-desktop/claude-api) page. For an [LLM gateway](/docs/third-party/claude-desktop/gateway) you operate, data handling depends on the upstream provider your gateway routes each request to.

## Data residency and international deployment

**Google Cloud's Agent Platform and Amazon Bedrock:** Inference requests go directly from the user's machine to the regional endpoint you configure. Conversation data goes only to that endpoint, to local disk, and optionally to your configured OpenTelemetry collector. Residency is determined by:

1. The cloud region you select for inference and, on Amazon Bedrock, the [prefix of the inference profile](/docs/third-party/claude-desktop/bedrock#configuration-keys)
2. The physical location of the user's device, where conversations are persisted
3. The physical location of any [SSH remote session](/docs/third-party/claude-desktop/ssh-remote-sessions) host, which sends that session's inference requests and stores its conversation

For multi-region organizations, deploy distinct MDM configuration profiles per geography so that each group of users sends inference requests to an endpoint in its own region. Google Cloud's Agent Platform and Amazon Bedrock each offer Claude models in the EU, UK, and Asia/Pacific regions; consult your provider's model-availability documentation for the current list.

**Microsoft Foundry:** Residency is set by the [hosting option and deployment type](https://platform.claude.com/docs/en/build-with-claude/claude-in-microsoft-foundry#hosting-options) you select when you deploy the model in Microsoft Foundry. Deployments hosted on Azure offer two deployment types: Global Standard, which may run inference in any available region, and US Data Zone Standard, which keeps inference within the United States. Deployments hosted on Anthropic offer Global Standard only. Conversation history is stored on the user's device, and on the remote host for [SSH remote sessions](/docs/third-party/claude-desktop/ssh-remote-sessions).

**Claude Platform on AWS:** Your workspace's AWS region sets the address that Claude Desktop calls, not where inference runs. To keep inference in the United States on Claude 4.6 and later models, set the workspace's [default inference geography](https://platform.claude.com/docs/en/manage-claude/data-residency#workspace-level-restrictions) to `us` and allow only `us`. If you need AWS to be the sole data processor, use [Amazon Bedrock](/docs/third-party/claude-desktop/bedrock).

**Claude Models on Google Cloud (Anthropic managed):** Every workspace uses `global` as its [default inference geography](https://platform.claude.com/docs/en/manage-claude/data-residency#workspace-level-restrictions), and the setting is read-only. To select a region for inference, use [Google Cloud's Agent Platform](/docs/third-party/claude-desktop/vertex).

## Public sector and highly regulated environments

This section applies when using Google Cloud's Agent Platform or Amazon Bedrock.

Because inference runs in your cloud tenant, Claude Desktop on 3P operates inside whatever compliance boundary your provider and region give you.

The desktop application itself also connects to Anthropic-operated hosts. [Turn off connections to Anthropic](/docs/third-party/claude-desktop/telemetry#turn-off-connections-to-anthropic) lists each connection, what it carries, and how to turn it off. With all of them turned off, [some connections to Anthropic can remain](/docs/third-party/claude-desktop/telemetry#connections-to-anthropic-that-remain), for the standard installer's downloads, the Enterprise Admin Console, and optional features. Beyond that, the compliance posture of your deployment is determined by your inference provider.

## HIPAA

For Google Cloud's Agent Platform and Amazon Bedrock, Claude Desktop on 3P does not send user data, prompts, or completions to Anthropic, so Anthropic does not interact with PHI a user may upload to Claude Desktop on 3P. Claude Desktop on 3P transmits that data only to your cloud service provider and to any remote MCP servers you choose to configure. An exception applies on Google Cloud's Agent Platform: when your organization turns on [data sharing](https://platform.claude.com/docs/en/build-with-claude/claude-models-on-google-cloud/google-managed#data-sharing) for a Claude model, data sharing gives Anthropic access to your users' prompts to that model and to the model's responses. Some models, such as Claude Opus 5.6, require data sharing unless your Google Cloud project is approved to use them with zero data retention. For a HIPAA-compliant solution, ensure you have a BAA in place with your cloud service provider and review any MCP servers for HIPAA compliance before connecting them to Claude Desktop on 3P.

Anthropic's API accessed through Microsoft Foundry (Hosted on Anthropic or Hosted on Azure) is an Eligible Service, as long as you have the HIPAA configuration enabled. Either option requires a BAA with Anthropic. See Anthropic's [Trust Center](https://trust.anthropic.com/resources?s=l1wrssd9hsbi4gak0tp5a6\&name=%5Banthropic%5D-hipaa-ready-offering-implementation-guide) for more detail on implementation.

Claude Code and Cowork through Microsoft Foundry aren't Eligible Services, even with the HIPAA configuration enabled, so keep PHI out of Code and Cowork sessions that use Microsoft Foundry. This includes messages sent from the home screen. [Unified Claude](/docs/third-party/claude-desktop/unified-claude) is on by default, and it starts a task, which is a Cowork session, for each of those messages.

Anthropic's BAA doesn't cover Claude Desktop on Claude Platform on AWS or Claude Models on Google Cloud (Anthropic managed), even with HIPAA readiness enabled. Keep PHI out of sessions that use these providers.

## Next steps

> [card] [Installation and setup](/docs/third-party/claude-desktop/installation)
>
> Roll out Claude Desktop on 3P to your organization, or configure a single machine for evaluation.

> [card] [Configuration reference](/docs/third-party/claude-desktop/configuration)
>
> Every managed-configuration key and what it does.

> [card] [Extensions](/docs/third-party/claude-desktop/extensions)
>
> Deploy MCP servers, plugins, skills, and hooks across your fleet.

> [card] [Telemetry](/docs/third-party/claude-desktop/telemetry)
>
> What the app sends to Anthropic, how to turn it off, and where to find the firewall rules.