# Set up a plugin marketplace
Source: https://claude.com/docs/third-party/claude-desktop/plugin-marketplaces

Distribute plugins to Claude Desktop on 3P from a git repository or an HTTPS host, install them automatically, and roll out updates.

A plugin marketplace is a catalog file (`marketplace.json`) that lists Claude plugins, and it's the recommended way to distribute your organization's plugins. You host the marketplace [in a git repository](#create-the-marketplace-repository) or [over HTTPS](#host-the-marketplace-over-https-instead-of-git), then [add it to your configuration](#configure-the-marketplace). Claude Desktop keeps each device in sync, in both the Claude and Code tabs.

> [!NOTE]
>
> If devices can't reach a git server or an HTTPS file host, [deploy plugins from a directory](/docs/third-party/claude-desktop/organization-plugins) instead.

## Create the marketplace repository

**1. Install git on each device**

Install Git for Windows on Windows, the Xcode Command Line Tools on macOS, and the `git` package on Linux. In Claude Desktop 20.12914.0 or later, you can skip this step unless an entry sets `credentialKind` to `"userGit"`. Marketplaces that users add in **Code** also still need Git.

**2. Add your plugins to a repository**

Put each plugin in its own folder, such as `plugins/expense-policy`. Commit the plugin's files as regular files, because Claude Desktop doesn't fetch git submodules or files stored in Git Large File Storage (LFS).

If the plugin's hooks or MCP servers import npm packages, commit the plugin's `node_modules` folder too, because Claude Desktop doesn't run `npm install` for plugins from your marketplace.

**3. List the plugins**

Create this file at the repository's root, in [Claude Code's marketplace format](https://code.claude.com/docs/en/plugin-marketplaces):

```json .claude-plugin/marketplace.json theme={null}
{
  "name": "acme-internal",
  "owner": { "name": "Acme IT" },
  "plugins": [
    {
      "name": "expense-policy",
      "source": "./plugins/expense-policy",
      "description": "Answers questions about Acme travel and expense policy"
    }
  ]
}
```

The marketplace `name` can have up to 128 ASCII letters, digits, periods, underscores, and hyphens. It must start with a letter or digit and can't end with a period. The names `unknown`, `org`, and `org-provisioned` are reserved.

> [accordion] List a plugin from another repository
>
> A plugin's `source` can point at another git repository on your marketplace's git host, `github.com`, `gitlab.com`, or `bitbucket.org`. Give the `source` a full commit SHA in `sha` if your organization doesn't control that repository.
>
> * **Credential**: Claude Desktop uses your [marketplace credential](#marketplace-credentials) for the clone only if the plugin's repository is on the same git host as your marketplace. On a host that many organizations share, such as `github.com`, both repositories must also have the same owner.
> * **Automatic installation**: if your marketplace has a credential and no [pin](#pin-the-marketplace), a plugin without `sha` installs at its newest commit. In other marketplaces, including Anthropic's, the plugin installs automatically only with a full commit SHA in `sha`. Users can still install it themselves.
> * **Updates**: when you push a change to a plugin's own repository, devices don't get it until the marketplace changes, or until a user refreshes the marketplace or updates the plugin

## Host the marketplace over HTTPS instead of git

You can serve a marketplace as static files from a web server, artifact repository, or object store, so devices don't need git. The fetch goes through the same proxy and TLS path as the rest of the app.

1. Package each plugin as a zip archive, with the plugin and its `.claude-plugin/plugin.json` at the root. If the plugin's hooks or MCP servers import npm packages, include the plugin's `node_modules` folder, because Claude Desktop doesn't run `npm install` for plugins from your marketplace. Put the files themselves in the archive, not symbolic links. Claude Desktop 20.10192.0 or later replaces a symbolic link with a copy of the file that the link points to, if that file is in the same archive. Earlier versions replace the link with a text file that holds only the path of the other file.
2. List each archive's `url` and `sha256` in `marketplace.json`.
3. Serve the archives and `marketplace.json` from the same HTTPS origin. Claude Desktop sends the [marketplace credential](#marketplace-credentials) only to that origin.

```json marketplace.json theme={null}
{
  "name": "acme-internal",
  "owner": { "name": "Acme IT" },
  "plugins": [
    {
      "name": "expense-policy",
      "description": "Answers questions about Acme travel and expense policy",
      "source": {
        "source": "archive",
        "url": "https://plugins.acme.example.com/claude/expense-policy-1.3.0.zip",
        "sha256": "9f2c04d1...b8e7 (64-character hex SHA-256 of the zip)"
      }
    }
  ]
}
```

Claude Desktop verifies each archive's `sha256` before unpacking it. If an archive fails to download or fails its digest check, Claude Desktop doesn't install that archive, and the marketplace's other plugins stay available. A device that already has the plugin keeps the earlier version. Before Claude Desktop 19.39161.0, one failed archive makes the app install nothing from that fetch and retry on the next sync.

A plugin's `source` can also point at a git repository. Claude Desktop clones that repository without a credential, so your perimeter firewall must allow the repository's host. Before Claude Desktop 20.12914.0, the device also needs Git. The plugin installs automatically only when its `source` has a full commit SHA in `sha`.

## Configure the marketplace

Add the marketplace where you manage your configuration:

> [tab] MDM or bootstrap server
>
> Add an entry to [`allowedPluginMarketplaces`](/docs/third-party/claude-desktop/configuration#allowedpluginmarketplaces). This example has one GitHub marketplace and one HTTPS marketplace:
>
> ```json theme={null}
> [
>   {
>     "source": "github",
>     "repo": "acme-corp/claude-plugins",
>     "ref": "a1b2c3d4e5f6a7b8c9d0e1f2a3b4c5d6e7f8a9b0",
>     "credentialKind": "userGit",
>     "installationPreference": "auto_install"
>   },
>   {
>     "source": "url",
>     "url": "https://plugins.acme.example.com/claude/marketplace.json",
>     "credentialKind": "inferenceCredential",
>     "installationPreference": "available"
>   }
> ]
> ```
>
> In a macOS profile or the Windows registry, [encode the array as a string](/docs/third-party/claude-desktop/configuration-format#value-types). On Windows, use the [same registry hive](/docs/third-party/claude-desktop/mdm#4-deploy-the-configuration) as the rest of your configuration, because the app ignores user policy when machine policy is present.

> [tab] Enterprise Admin Console
>
> In **Organization settings**, go to the [**Plugins** page under **Desktop 3P**](/docs/third-party/claude-desktop/admin-console#plugin-marketplaces). Under **Plugin marketplaces**, click **Add**, fill in the entry, and click **Save changes**.

> [tab] In-app configuration
>
> In the [in-app configuration window](/docs/third-party/claude-desktop/in-app-configuration), go to **Plugins**, click **Add marketplace**, and choose **Blank**, **GitHub repo**, **Git URL**, or **Marketplace URL**. The form validates the entry and exports the encoded JSON for you.
>
> In Claude Desktop 20.3155.0 or later, click **Validate** in the entry to check the marketplace itself. Claude Desktop fetches the marketplace without installing anything, and tells you why it can't load, which of its plugins Claude Desktop would leave out, and which [plugin levels](#set-a-level-for-each-plugin) have no effect.
>
> ![In-app configuration window Plugins section showing the plugin marketplaces card with an open Add marketplace menu offering Blank, GitHub repo, and Git URL, above the organization plugins folder path with two loaded plugins.](https://mintcdn.com/claude-ai/JnLDSb03Rtghdgpj/images/third-party/config-window-plugin-marketplaces.png?fit=max\&auto=format\&n=JnLDSb03Rtghdgpj\&q=85\&s=a9bdd6d5bdbf22716340aedf1cc2d16b)
>
> The Plugins section of the in-app configuration window, with the Add marketplace menu and the organization plugins folder.

The marketplace appears as its own section of the **Plugins** page in Claude Desktop, labeled **Managed by your organization**. It replaces a user-added marketplace that has the same `repo`, `url`, or `name`.

Each entry takes these fields:

| Field | Description |
| - | - |
| `source` | Required. `"github"`, `"git"` for another git host, or `"url"` for a marketplace hosted over HTTPS. |
| `repo` | For `github` sources, the repository as `owner/name` |
| `url` | The HTTPS clone URL, or the address of `marketplace.json`. Leave out credentials, any query string, and any `user@` before the host name. |
| `ref` | For git sources, a branch, a tag, or a full 40-character commit SHA |
| `syncRef` | For a [pinned](#pin-the-marketplace) git source, the branch or tag in which the in-app configuration window of Claude Desktop 20.24353.0 or later looks for a newer commit. It doesn't change which version devices get. |
| `path` | For git sources, the subdirectory that holds `.claude-plugin`, if it isn't the root |
| `manifestSha256` | For `url` sources, the hex SHA-256 of `marketplace.json`. Claude Desktop refuses a file with any other digest. |
| `expectedName` | Claude Desktop rejects the fetch unless the `name` in `marketplace.json` matches exactly, so a renamed marketplace can't silently replace another |
| `credentialKind` | [How Claude Desktop authenticates](#marketplace-credentials) |
| `credentialHelper` | The path of your [helper](#how-a-marketplace-credential-helper-runs). Required, and only valid, when `credentialKind` is `"credentialHelper"`. |
| `installationPreference` | [Whether plugins install automatically](#marketplace-installation-preferences) |
| `plugins` | [A level for each plugin](#set-a-level-for-each-plugin). Valid only when `installationPreference` is `"by_plugin"`. |

## Marketplace installation preferences

Set `installationPreference` to choose how the marketplace's plugins reach users:

| Value | Behavior |
| - | - |
| `"available"` (default) | Users install the plugins that they want |
| `"auto_install"` | Every plugin installs automatically, including plugins that you add later. A plugin that a user uninstalls stays uninstalled. |
| `"required"` | Every plugin installs automatically, and users can't uninstall or disable it |
| `"by_plugin"` | Each plugin has [a level of its own](#set-a-level-for-each-plugin). Requires Claude Desktop 20.3155.0 or later |

With `"auto_install"` or `"required"`, Claude Desktop leaves out any plugin whose archive has no `sha256`.

### Set a level for each plugin

In Claude Desktop 20.3155.0 or later, you can give the plugins of one marketplace different levels. Set the entry's `installationPreference` to `"by_plugin"`, and list the plugins under `plugins`, by their names in `marketplace.json` and in the same letter case:

```json theme={null}
{
  "source": "github",
  "repo": "acme-corp/claude-plugins",
  "ref": "a1b2c3d4e5f6a7b8c9d0e1f2a3b4c5d6e7f8a9b0",
  "credentialKind": "userGit",
  "installationPreference": "by_plugin",
  "plugins": {
    "deploy-guard": "required",
    "expense-policy": "auto_install",
    "old-reports": "not_available",
    "*": "available"
  }
}
```

* **`"available"`, `"auto_install"`, and `"required"`**: these levels do for one plugin what they do for a whole marketplace. `"auto_install"` and `"required"` need the same [pin](#pin-the-marketplace).
* **`"not_available"`**: Claude Desktop hides the plugin, and stops loading it for users who already have it. Claude Desktop also hides a plugin if it can't read the level, for example because the level is misspelled. If you misspell the plugin's name instead, the level has no effect, and the plugin gets the level of `"*"`. To find such names, click **Validate** in the in-app configuration window.
* **`"*"`**: sets the level of every plugin that you don't name. If you leave `"*"` out, users can install those plugins themselves, unless [`marketplace.json` on a trusted origin](#per-plugin-auto-install-from-a-trusted-origin) sets another level.

> [!WARNING]
>
> Update every device before you set `"by_plugin"`. An earlier version of Claude Desktop ignores the whole entry. The earlier version adds no plugins from the marketplace, and a device that already has the marketplace keeps its plugins, including the ones that you set to `"not_available"`. A [Claude apps gateway](https://code.claude.com/docs/en/claude-apps-gateway) doesn't start with `"by_plugin"` in its configuration, so don't use the value there.

### Pin the marketplace

A pin sets exactly which version devices get. To pin a git marketplace, set `ref` to a full commit SHA. To pin a `url` marketplace, set `manifestSha256`. An unpinned git marketplace follows the branch or tag in `ref`, or the default branch if you leave `ref` out.

In Claude Desktop 20.24353.0 or later, the [in-app configuration window](/docs/third-party/claude-desktop/in-app-configuration) can pin a git marketplace for you. When you turn off the marketplace's **Sync automatically** switch, the window sets `ref` to the newest commit. When you turn the switch on again, the window removes the pin. So for a marketplace that needs a pin to install automatically, turning the switch off starts automatic installs, and turning it on stops them.

> [!WARNING]
>
> The plugins of an `"auto_install"` or `"required"` marketplace reach every device without a question to the user, and the plugins' hooks and programs run there. Without a pin, whoever can change the marketplace, or runs its server, decides what runs on every device. To approve each version before devices get it, set a pin.

Some marketplaces need a pin to install automatically, and behave as `"available"` without one:

| Marketplace | Pin |
| - | - |
| Git repository on a [public host](#public-hosts), if the repository is public or the entry has no credential | Required |
| `url` marketplace on a public host | Required |
| Private git repository with a `"userGit"` or `"credentialHelper"` credential | Optional |
| Git repository or `url` marketplace on any other host | Optional |
| [Some of Anthropic's marketplaces](#anthropic-marketplaces), although they're public | Optional |

Claude Desktop treats a public host that isn't [on its list](#public-hosts) as your organization's own server, so pin an entry on any host where people outside your organization can publish.

> [accordion] Public hosts
>
> Claude Desktop treats these hosts and their subdomains as public:
>
> * **Code hosts**: `github.com`, `gitlab.com`, `bitbucket.org`, `dev.azure.com`, `visualstudio.com`, `codeberg.org`, `sr.ht`, `gitea.com`, `gitee.com`, `huggingface.co`
> * **File hosts**: `githubusercontent.com`, `github.io`, `gitlab.io`, `bitbucket.io`, `codeberg.page`, `jsdelivr.net`, `unpkg.com`, `pages.dev`, `workers.dev`, `r2.dev`, `netlify.app`, `vercel.app`, `web.app`, `firebaseapp.com`, `cloudfront.net`, `digitaloceanspaces.com`, `amazonaws.com`, `amazonaws.com.cn`, `googleapis.com`, `core.windows.net`
>
> On the code hosts, Claude Desktop checks at each fetch that an unpinned repository with a credential is private before it installs plugins automatically. [Anthropic's marketplaces that need no pin](#anthropic-marketplaces) skip this check. On any other host, such as your own GitLab or GitHub Enterprise server, Claude Desktop doesn't check, so the plugins install and update even if anyone can read the repository.

> [accordion] Anthropic's marketplaces that need no pin
>
> The pin is optional for a `github` entry whose `repo` is `anthropics/knowledge-work-plugins`, `anthropics/financial-services`, `anthropics/claude-for-legal`, or `anthropics/life-sciences`, if the entry has no `ref`. Every device then follows the newest version that Anthropic publishes. With a branch or tag in `ref`, the entry needs a full commit SHA instead. `anthropics/claude-plugins-official` always needs a full commit SHA.

> [accordion] Unpinned plugins that start to install after an update to 19.9903.0
>
> Before Claude Desktop 19.9903.0, these `"auto_install"` or `"required"` entries behaved as `"available"` until they had a pin: a Git entry with no credential or a `url` entry on your organization's own server, and a `github` entry with no `ref` for one of Anthropic's four marketplaces.
>
> If your configuration holds one of these entries with no pin, its plugins start to install when a device updates. This includes a `url` entry on your inference gateway's or bootstrap server's origin, if that origin isn't on a public host: every plugin in the marketplace installs, not only the plugins that `marketplace.json` marks. To keep the plugins optional, set the entry's `installationPreference` to `"available"` before devices update. To install one version only, set the pin.

### Per-plugin auto-install from a trusted origin

If you serve a `url` marketplace from the origin of your [inference gateway](/docs/third-party/claude-desktop/gateway) or [bootstrap server](/docs/third-party/claude-desktop/bootstrap), you can install individual plugins automatically, without a pin. On any other origin, Claude Desktop ignores the preferences that `marketplace.json` sets for its plugins.

1. Leave the configuration entry's `installationPreference` at `"available"`. With `"auto_install"` or `"required"`, the entry's value applies to every plugin instead. With `"by_plugin"`, a level that [the entry sets for a plugin](#set-a-level-for-each-plugin) replaces the one in `marketplace.json`.
2. In `marketplace.json`, set `installationPreference` beside the plugin's `name` to `"auto_install"` or `"required"`, and give the plugin's archive a `sha256`.

Claude Desktop picks up a newly published version without a configuration change or an app relaunch. A plugin marked `"auto_install"` that the user removes stays removed. Users can't remove or turn off a plugin marked `"required"`, and Claude Desktop installs it again for a user who removed it under an earlier version.

## Marketplace credentials

Claude Desktop fetches the marketplaces in `allowedPluginMarketplaces` on the host operating system, outside the sandbox VM. The credential is used only for this fetch and is never passed into the VM or exposed to the model. Devices must be able to reach the marketplace's host, but the host needs no entry in [`allowedEgressHosts`](/docs/third-party/claude-desktop/configuration#allowedegresshosts).

Set `credentialKind` to match your host:

| Value | When to use it | What Claude Desktop sends |
| - | - | - |
| `"anonymous"` (default) | The host needs no sign-in | No credential |
| `"userGit"` | Each user has read access through their own account | The credential from the user's git credential helper, as HTTP Basic for a `url` source |
| `"credentialHelper"` | You supply a token from a script | [What your helper prints](#how-a-marketplace-credential-helper-runs) |
| `"inferenceCredential"` | Your gateway or bootstrap server hosts a `url` marketplace | That server's existing credential |

With `"inferenceCredential"`, a marketplace on your gateway or bootstrap server is private to signed-in members without a separate credential. With this value, Claude Desktop sends a credential only when the marketplace is on one of these origins:

* **Your gateway**: Claude Desktop sends the same `Authorization` bearer as for inference. An API key sent as `x-api-key` doesn't work.
* **Your bootstrap server**: Claude Desktop sends the bootstrap sign-in token or your `bootstrapHeaders` and `bootstrapHeadersHelper` headers

With no credential to send, Claude Desktop makes no request, and the diagnostic report says why.

### How a marketplace credential helper runs

Claude Desktop runs the executable at `credentialHelper` as the signed-in OS user, at each fetch and update check. The helper must exit with code `0` within 30 seconds, without prompting. A new session waits only 5 seconds for an update check. If a run fails, users keep the version that they have.

Have the helper print one of these forms to stdout:

* **A bare token**: sent as the git password for `x-access-token`, which GitHub, GitLab, and Azure DevOps accept. A `url` source gets `Authorization: Bearer <token>`.
* **`username=<user>` and `password=<token>` lines**: for a host that needs a particular username, such as `x-token-auth` for Bitbucket Data Center or `gitlab+deploy-token-N` for a GitLab deploy token. A `url` source gets HTTP Basic.
* **`authtype=Bearer` and `credential=<token>` lines**: sent as a bearer header
* **A flat JSON object of HTTP headers**: for `url` sources only, such as `{"Authorization": "Bearer …", "X-Tenant": "acme"}`. Claude Desktop sends every header in it on each request to that marketplace. An inference credential helper's `{"token": …}` object doesn't work here.

The helper runs with these limits:

* **Arguments**: the helper gets no arguments and isn't told which marketplace it runs for, so use a separate helper for each credential
* **Path**: each entry takes one `credentialHelper` path. Where device management delivers the configuration, put each operating system's path in that system's profile or registry policy. In the Enterprise Admin Console, give each group of users its own marketplace list with [per-group permission policies](/docs/third-party/claude-desktop/admin-console#per-group-permission-policies). Install the helper in a folder that only administrators can change, such as a folder under `C:\Program Files` on Windows.
* **Proxy**: the executable gets `HTTPS_PROXY` and `HTTP_PROXY` for the marketplace's host. If the server that issues your token needs a different proxy, set it inside the executable.

## Roll out marketplace updates

Publish a new version in the way that matches your marketplace:

* **Git marketplace**: push the change to the branch, or move the tag. If the marketplace is pinned, set `ref` to the new commit SHA and deploy the configuration.
* **`url` marketplace**: publish the new archive, then update its `url` and `sha256` in `marketplace.json`. If the marketplace is pinned, update `manifestSha256` and deploy the configuration. In Claude Desktop 19.39161.0 or later, users can't add plugins from the marketplace while their `manifestSha256` doesn't match the file.

A pinned marketplace syncs when the device receives the new pin. An unpinned marketplace syncs at launch, about every 10 minutes, and when a user opens a new session, **Plugins**, or **Settings**.

An update can replace the folders of all the marketplace's plugins on the device. Changes that a user made to the files there are then lost, and so are files that a plugin saved in its own folder. Have your plugins save their data somewhere else, such as in the user's home folder.

To remove a marketplace, delete its entry; Claude Desktop unregisters it and uninstalls its plugins on the next sync.

In Claude Desktop 19.28495.1 or later, you can also withdraw one plugin by taking it out of `marketplace.json`. Once a device fetches the new file, sessions in the Claude tab stop loading the plugin, and load it again when you list it again. A plugin that you took out earlier stops loading when the device updates to that version.

> [accordion] Server load and update delays for unpinned marketplaces
>
> * **What counts as a change**: a new commit, or any changed byte in a hosted `marketplace.json`, so keep timestamps out of that file. A new zip at the same URL goes unseen until `marketplace.json` changes.
> * **What your server gets**: each device asks a git server for the latest commit, or requests `marketplace.json`, at most once every 10 seconds per marketplace. After any change, each device clones the repository again, or downloads the archives that it needs for the plugins that it uses. Before Claude Desktop 19.39161.0, each device downloads every archive that `marketplace.json` lists
> * **When a user opens a plugin's page**: in Claude Desktop 20.10192.0 or later, if the user hasn't added the plugin, and the plugin's files are in an archive or another repository, the device fetches the marketplace again and downloads that plugin to show what it contains. Claude Desktop doesn't install the plugin, and deletes the download afterward.
> * **If the server is slow or an update fails**: a session waits up to 5 seconds for the marketplace's answer and up to 30 seconds in all, then starts with the copy it has. After a check that fails or gets no answer, or a new version that doesn't install, new sessions don't ask that marketplace again for five minutes. In Claude Desktop 19.28495.1 or later, once a marketplace's checks have failed for a day, the **Plugins** page shows "Couldn’t update this marketplace for over a day" under it, with the reason.
> * **With `userGit` or `credentialHelper`**: when a user opens or returns to a new session, or opens Plugins or Settings, Claude Desktop checks at most once every five minutes. A new skill can be missing from the `/` list until the user sends the first message

## Move a marketplace to a new source

If you change an entry's `repo`, `url`, or `path`, Claude Desktop treats the entry as a new marketplace and uninstalls the old marketplace's plugins. When the new source contains the same marketplace, follow these steps to keep users' plugins:

1. Update every device to Claude Desktop 3.6556.1 or later.
2. In the new source's `marketplace.json`, keep the marketplace `name` and the plugin names the same as in the old source.
3. In one configuration change, delete the old entry and add the new entry with `expectedName` set to that `name`, in the same letter case.
4. Leave `expectedName` set. Without `expectedName`, a device that hasn't yet loaded the new source removes the old marketplace and uninstalls its plugins.

On the next sync, users' plugins stay installed and run whatever the new source lists under the same names. The new entry's `installationPreference` applies.

* **If a device can't fetch the new source or rejects it**: the plugins from that marketplace stop loading on that device, and the **Plugins** page shows the reason in a banner. They load again once the device fetches the new source. Users may have to reinstall a plugin that a version before 1.44121.0 installed.
* **If Claude Desktop drops an entry in `allowedPluginMarketplaces` as invalid**: the move waits, and the plugins already installed from the old source keep loading, until you fix the entry.

## Troubleshoot a git marketplace that fails to load

When a marketplace fails to load, Claude Desktop shows the reason in a banner on the **Plugins** page. After you fix the cause on the device, click **Retry** in the banner. The marketplace's plugins then appear on the **Plugins** page without an app restart.

> [accordion] Git works in a terminal but fails in Claude Desktop
>
> The clone reads git's system-level configuration and skips settings made with `git config --global`. The separate lookup of a `"userGit"` credential reads both.
>
> Put the settings the clone needs, such as `http.sslBackend`, in the system-level file on each device. On Windows, write each setting with `git config --system <key> <value>` in a terminal opened as an administrator.
>
> * **More than one git on a Windows device**: Claude Desktop runs the first `git` on the user's `PATH`, and each git installation reads its own system-level file. In the user's terminal on the device, `git config --system --show-origin --list` lists the system-level settings of that first `git`, each with the path of the file that holds the setting.
> * **Certificate verification**: setting `http.sslVerify` to `false`, for every address or for the marketplace's address, doesn't turn off certificate verification for the clone.

> [accordion] CRYPT_E_NO_REVOCATION_CHECK (0x80092012)
>
> On Windows, git couldn't check whether a certificate has been revoked, for example because a TLS-inspecting proxy issued the server's certificate without a certificate revocation list (CRL) address. Either have the proxy issue certificates with a CRL address that devices can reach, or run these commands on each device in a terminal opened as an administrator:
>
> ```powershell theme={null}
> git config --system http.https://github.com/.sslBackend schannel
> git config --system http.https://github.com/.schannelCheckRevoke best-effort
> ```
>
> For a `"source": "git"` entry, replace `https://github.com/` in both commands with `https://`, the host name and any port from the entry's `url`, and a closing slash, such as `https://git.example.com:8443/`. If the error stays after **Retry**, check the address, because git gives no warning when it doesn't match.
>
> With these settings, git clones from that server instead of stopping at this error, and still refuses a certificate that Windows finds revoked. Git's connections to other servers don't change.

> [accordion] host git credential helper returned no credential
>
> The entry uses `"userGit"`, and the user's git credential helper returned no credential for the repository's host. Have the user run `git ls-remote <repository URL>` in their own terminal and complete the sign-in, so that their credential helper stores the credential. Then have the user click **Retry** in the banner.

> [accordion] The host's certificate authority is distrusted
>
> Where the system-level configuration names a certificate file in `http.sslCAInfo`, Claude Desktop gives git a copy of that file without the certificate authorities that Claude Desktop distrusts. With Apple's git on macOS, Claude Desktop does the same with git's default certificate file, and git still accepts a certificate that macOS itself trusts. In other cases, such as where git uses the certificate store of Windows or Linux, Claude Desktop doesn't change what git trusts.
>
> Where git uses the copy, a marketplace can stop syncing if its host's certificate leads only to one of these authorities, and the plugins that are already installed stay. To fix the sync, give the host a certificate from another authority. To keep the host's certificate, set `http.<url>.sslCAInfo` in the system-level configuration to a certificate file that lists the authority.

## Troubleshoot missing plugins

If a marketplace loads but a plugin is missing, doesn't install, or doesn't work, find the symptom:

> [accordion] Plugins don't install or update automatically
>
> Check that the entry has a valid [pin](#pin-the-marketplace) if it needs one. A shortened commit SHA, `manifestSha256` on a git source, or `ref` on a `url` source can make an entry behave as `"available"`.
>
> Claude Desktop also installs and updates nothing automatically from an unpinned git marketplace when `main.log` has one of these messages:
>
> * **"anyone can read its repository"**: the entry has a credential, but the repository is public
> * **"couldn't check its repository"**: the host gave no clear answer on whether the repository is private
> * **"its address leads to a public host"**: the entry has no credential, and its server redirects git to a public host
>
> An unpinned entry with no credential also installs and updates nothing automatically if its server gives no answer.
>
> With either message about the repository, users keep the plugins that they have, and can still install and update plugins themselves.

> [accordion] A plugin is missing from the Plugins page
>
> * **The plugin's folder is a git submodule**: the **Plugins** page shows "Some plugin files couldn’t load", and can also show "1 configured marketplace couldn’t load". Replace the submodule with the plugin's files, and update `ref` if it pins a commit.
> * **The plugin's `plugin.json` is in Git LFS**: see [A plugin with files in Git LFS doesn't work](#git-lfs)
> * **`main.log` says `archive has no sha256`**: add the archive's digest to `marketplace.json`
> * **The plugin's archive is on another origin**: serve the archive from the same origin as `marketplace.json`
> * **`marketplace.json` sets `metadata.pluginRoot`**: Claude Desktop doesn't add `pluginRoot` to a plugin's path. Write each `source` as `./` followed by the full path from the repository's root, with forward slashes.

> [accordion] A plugin with files in Git LFS doesn't work
>
> If a repository stores a plugin's file in Git Large File Storage (LFS), Claude Desktop installs a placeholder instead of the file. The **Plugins** page can then show a "Some plugin files couldn’t load" warning. A hook that needs the file stops working, which can let Claude take actions that the hook is meant to block.
>
> A device that fetched the marketplace with Claude Desktop 20.12914.0 or earlier can still have the full file, so the plugin can work for you and fail for other users.
>
> To restore the files:
>
> 1. On the git host's website, open the branch or commit that you use, and look for `filter=lfs` in the `.gitattributes` files.
> 2. Have the repository's owner remove the `filter=lfs` lines, run `git add --renormalize .` in a clone that has the full files, and commit. Without that command, the placeholders stay in the repository.
> 3. After the owner pushes that commit, update any [pinned commit](#pin-the-marketplace), including the plugin's `sha` in `marketplace.json`.