# Manage remote MCP servers in plugins
Source: https://claude.com/docs/third-party/claude-desktop/plugin-mcp-servers

Set up sign-in and tool permissions for the remote MCP servers that plugins bring to Claude Desktop on 3P, and limit or replace those servers.

A plugin can declare remote MCP servers in its `.mcp.json` file, and Claude Desktop shows each one as a connector. For a plugin from one of your [marketplaces](/docs/third-party/claude-desktop/plugin-marketplaces), or a plugin that a user added, Claude can use these servers in the tasks, chats, and Code sessions that load the plugin.

> [!NOTE]
>
> To declare a server for a plugin in the `org-plugins/` directory, see [MCP servers in a directory plugin](/docs/third-party/claude-desktop/organization-plugins#mcp-servers-in-a-directory-plugin).

## Add a server to a plugin

1. Add the server to the plugin's `.mcp.json`, in [Claude Code's format](https://code.claude.com/docs/en/mcp#authenticate-with-remote-mcp-servers). The entry needs no `oauth` field, even if the server requires sign-in. Claude Code skips a server whose entry says `"oauth": true`.
2. In your terminal, run [`claude plugin validate <plugin-folder>`](https://code.claude.com/docs/en/plugins/cli-reference#plugin-validate) on the plugin's own folder.
3. Test the server in Claude Desktop too. The app runs its own version of Claude Code, which can skip an entry that your terminal's version accepts. A skipped server still shows as a connector, but Claude can't use it.

## Sign in to a plugin server

If a server requires OAuth, each user signs in once for **Code** and once for the rest of Claude Desktop. In both places, the user goes to **Plugins**, selects the plugin, and finds the server's row under **Connectors**:

* **Outside Code**: the user clicks the row's button, such as **Check status**, and then clicks **Connect**. The sign-in covers tasks, chats, and scheduled tasks in the Claude tab on that device, and works where Code is turned off. A scheduled task's run asks for approval of the server's tools as it does for other MCP tools that have no `toolPolicy` entry, as described under [Tool approvals on scheduled tasks](/docs/third-party/claude-desktop/configuration#tool-approvals-on-scheduled-tasks).
* **In Code**: the user clicks **Connect**, which is available only while a local Code session that loads the plugin is running. The sign-in covers local Code sessions.

To end a sign-in made outside **Code**, the user opens the server's page in the same way and clicks **Disconnect**. Claude Desktop removes the sign-in from the device and revokes it at the authorization server, if that server supports revocation.

On Windows and Linux, sign-ins to plugin servers are stored in a file that isn't encrypted. See [Credentials](/docs/third-party/claude-desktop/data-storage#credentials).

### Requirements for plugin server sign-in outside Code

A sign-in outside **Code** has these main requirements. If a server can't meet them, [replace it with a managed server](#replace-a-plugin-server-with-a-managed-mcp-server).

* **Device**: leave [`disableDeepLinkRegistration`](/docs/third-party/claude-desktop/configuration#disabledeeplinkregistration) unset or `false`, and let users' browsers open `claude://` links
* **Server entry**: leave `oauth.clientId` and `headersHelper` out of `.mcp.json`, and use no `${…}` placeholder in `url` or `headers`
* **Authorization server**: it must support dynamic client registration and accept the redirect URI `claude://claude.ai/mcp-auth-callback/sdk`

If the authorization server restricts client names, allow `Claude Code (plugin:<plugin-name>:<server-name>)`, with the names from `plugin.json` and `.mcp.json`. Each user's first sign-in on a device registers a client, and so does a sign-in after **Disconnect**. Check any limit on registrations, such as an hourly limit per network address.

## Set tool permissions for a plugin server

Set permissions in either key, with the server's name exactly as `.mcp.json` declares it:

* **[`orgPluginSettings`](/docs/third-party/claude-desktop/configuration#orgpluginsettings)**: add the server by name
* **[`managedMcpServers`](/docs/third-party/claude-desktop/configuration#managedmcpservers)**: add an entry with `"transport": "policy-only"`, the server's `name`, and a `toolPolicy`. This entry connects to nothing, and Claude Desktop then ignores `orgPluginSettings` for that server.

`"ask"` and `"blocked"` apply to every plugin's server of that name. A regular `managedMcpServers` entry that matches a plugin's server by URL or name can set them too.

For a plugin from a marketplace, `"allow"` removes the approval prompt only when all of these are true:

* The marketplace is in [`allowedPluginMarketplaces`](/docs/third-party/claude-desktop/configuration#allowedpluginmarketplaces).
* The session is in the Claude tab. That includes a scheduled run, with nobody at the computer.
* The session is in **Manual**. In **Auto**, the safety classifier still reviews each call.
* No `"ask"` or `"blocked"` value covers the tool. On these servers, a wildcard `"ask"` or `"blocked"` outranks an exact `"allow"`.
* The device's own Claude Code managed settings don't replace your [plugin server lists](#limit-plugin-servers-and-end-sign-ins).

> [!WARNING]
>
> An `"allow"` matches the server's name, not its address, so it covers a server of that name in every plugin from your marketplaces. To limit the addresses that plugin servers can use, set [`allowedPluginMcpServers`](/docs/third-party/claude-desktop/configuration#allowedpluginmcpservers).

### Approvals that users keep for a plugin server

In the Claude tab, a user can click **Allow for all tasks** for a remote server's tool in any plugin, including one that you didn't provide. Claude then uses the tool without asking in later sessions and conversations that are in **Manual**. In **Auto**, the safety classifier still reviews each call.

The approval is saved on the device, and covers that tool of that plugin's server at that address. Users remove their approvals under **Plugins**, on the plugin's page.

Your settings take precedence:

* **`"ask"` or `"blocked"` on the tool**: Claude doesn't use the approval.
* **[`mcpPersistentAlwaysAllowEnabled`](/docs/third-party/claude-desktop/configuration#mcppersistentalwaysallowenabled) set to `false`**: the prompt doesn't offer **Allow for all tasks**, and Claude doesn't use saved approvals.
* **[`mcpWriteToolsAlwaysAllowEnabled`](/docs/third-party/claude-desktop/configuration#mcpwritetoolsalwaysallowenabled) set to `false`**: for a tool that the server doesn't mark as read-only, the prompt doesn't offer **Allow for all tasks**, and Claude doesn't use saved approvals. Scheduled runs still use them.
* **[`mcpScheduledTaskApprovalLifetimeDays`](/docs/third-party/claude-desktop/configuration#mcpscheduledtaskapprovallifetimedays) set to any value**: scheduled runs don't use these approvals. While the key is unset, an approval also covers scheduled runs with nobody at the computer, and the prompt says so.

Your settings don't delete saved approvals. Claude uses each saved approval again once you lift the setting. After you change a tool's policy or the plugin server lists from the Enterprise Admin Console or a bootstrap server, users can see the prompt again until the app restarts, even for a tool set to `"allow"`.

## Limit plugin servers and end sign-ins

To choose which plugin servers sessions connect to, set [`allowedPluginMcpServers`](/docs/third-party/claude-desktop/configuration#allowedpluginmcpservers) or [`deniedPluginMcpServers`](/docs/third-party/claude-desktop/configuration#deniedpluginmcpservers). Users can't sign in to a server that these lists keep out.

* **An entry with no path covers the whole host**: on a gateway that many servers share, enter each server's whole address.
* **OAuth hosts aren't checked**: both lists match the server's own `url`. They don't check the hosts that sign-in, registration, and token requests go to. The server's OAuth metadata or the plugin's `.mcp.json` file can point those requests at other hosts.
* **Blocking doesn't revoke**: after you block a server or remove its plugin, new sessions don't connect to it. Sign-ins that users already made stay on their devices and aren't revoked. To end them, revoke them at the server's authorization server.

## Replace a plugin server with a managed MCP server

If a [`managedMcpServers`](/docs/third-party/claude-desktop/managed-mcp-servers) entry has the same `url` or the same name as a plugin's remote server, Claude Desktop uses your entry in place of the plugin server. Give the entry a `transport`, the plugin server's `url`, and one of these:

* **[`oauth`](/docs/third-party/claude-desktop/mcp-sign-in)**: each user opens **Plugins**, clicks **Add** next to your entry's name under **From your organization**, and signs in once for tasks, chats, and Code sessions
* **[`headersHelper`](/docs/third-party/claude-desktop/managed-mcp-servers#short-lived-credentials-with-a-headers-helper)**: use this field, rather than the plugin's `.mcp.json`, for a server that takes its token from a script

## Troubleshoot a plugin server

Find the message that the user sees. If it asks you to "add the connector for your organization" or "set it up as a managed connector", you can [replace the plugin server](#replace-a-plugin-server-with-a-managed-mcp-server).

| Message | What to check |
| - | - |
| "Claude can't access `<server-name>`." | Check that the user has [signed in](#sign-in-to-a-plugin-server) |
| "Open a Code session that loads this connector, then try again" | Start a local Code session that loads the plugin |
| "Claude can't sign you in to `<server-name>` through this plugin." | Check that `disableDeepLinkRegistration` isn't `true`, that `claude://` links open Claude Desktop, and that the entry is [valid](#add-a-server-to-a-plugin) and has no `oauth.clientId` |
| "This connector is provided by a plugin, and you can't sign in to it here." ("cannot" before Claude Desktop 19.28495.1) | The entry uses a placeholder or `headersHelper`. If Claude can't use the server, [replace it](#replace-a-plugin-server-with-a-managed-mcp-server). |
| "Claude couldn't sign you in to `<server-name>` through this plugin." | Check that the authorization server has a registration endpoint and accepts the [redirect URI](#requirements-for-plugin-server-sign-in-outside-code) |
| "Your organization’s policy may not allow `<server-name>` to run." | Check that your [plugin server lists](#limit-plugin-servers-and-end-sign-ins) allow the server, and that the entry is [valid](#add-a-server-to-a-plugin) |
| "Disabled by your organization" or "Your organization’s policy doesn’t allow `<server-name>` to run." | Check whether `allowedPluginMcpServers` is an empty list |
| "Sign-in for `<server-name>` timed out." | Check for a [blocked `claude://` link](#sign-in-times-out) |

### Sign-in times out

A sign-in times out when the `claude://` link doesn't reach Claude Desktop within five minutes. Check for causes such as these:

* **The browser doesn't open the link**: a browser policy blocks `claude://` links, or the user doesn't let the browser open Claude Desktop. In Microsoft Edge, for example, a `URLBlocklist` entry such as `claude://*` blocks the link, and an `AutoLaunchProtocolsFromOrigins` entry with the protocol `claude` and the authorization server's origin opens it without asking the user.
* **The authorization server's consent page blocks the link**: the authorization server, or a proxy in front of it, sends a `Content-Security-Policy` header whose `form-action` directive doesn't allow `claude:`. The browser can block the link without showing an error.