# Scheduled tasks in Claude Desktop on 3P
Source: https://claude.com/docs/third-party/claude-desktop/scheduled-tasks

What scheduled tasks in Claude Desktop on 3P need in order to run, what users are told when a run is late or fails, and the keys that control them

A scheduled task is a prompt that a user saves with a schedule, such as every weekday at 8:00 AM, on the **Scheduled** page in the Claude tab or the Code tab. Claude Desktop on third-party (3P) runs the prompt in a new session at each scheduled time, even when the user is away. A recurring task starts up to ten minutes after its scheduled time, unless the user turns on **Run at the exact time** for the task on the Claude tab's **Scheduled** page.

Scheduled tasks run locally, in Claude Desktop on the user's device, which must be awake with the app open. The exception is a deployment that runs every session on a server and none on the device: that server keeps and runs the tasks, and this page doesn't describe them.

## What a scheduled task needs to run

A run needs each of the following:

* **The device is awake and Claude Desktop is open**: a task that misses its scheduled time runs once after the device wakes or the app opens. If the task missed several scheduled times, it runs for the latest one only, and the task's **History** shows the earlier ones as one **Skipped** entry. A recurring task doesn't run for a missed time that is more than seven days old, and that time isn't listed.
* **The device can reach your inference provider**: while the device has no network connection, the run waits. If your provider or gateway doesn't answer, or returns a server error such as 500, 503, or 529, before Claude starts to respond, Claude Desktop starts the run again up to eight times over three to four hours, stopping at the task's next scheduled time. The user is notified of the first failure and of the final outcome. Claude Desktop doesn't retry a 401 or 403 response, or a failure after Claude starts to respond. In Claude Desktop 20.24353.0 or later, it retries a 429 response up to three times, unless the error names a cause that lasts longer, such as a spend limit or a daily quota. Earlier versions don't retry a 429 response. In Claude Desktop 20.10192.0 or later, while the task's model is overloaded, the run first tries [other models on your list](/docs/third-party/claude-desktop/models#when-a-model-is-overloaded).
* **The user is signed in**: where users sign in to your gateway, inference provider, or bootstrap server, runs wait while the sign-in has expired. Claude Desktop notifies the user to sign in again, and the runs start after that.
* **The task's connectors are signed in**: otherwise the run continues without the connector, and its notification reads **Reconnect** or **Couldn’t use**, followed by the connector's name
* **The task's project isn't paused**: in Claude Desktop 20.3155.0 or later, a user can pause a project that has a [project chat](/docs/third-party/claude-desktop/data-storage#project-chats). The project's scheduled tasks then don't run until the user resumes the project, and the task's **History** says that the project was paused. When the user resumes the project, a one-time task that was due more than a day earlier is turned off and doesn't run.
* **Each step that asks for approval gets an answer**: otherwise the run waits at the prompt, and Claude Desktop notifies the user.
  * **In the Claude tab**: Claude Desktop declines a prompt that goes unanswered for two hours, and then declines every later prompt in that run at once. The run goes on without those steps and reports **Scheduled task skipped a step**. While the prompt waits, it delays the task's next scheduled run.
  * **In Code**: Claude Desktop denies a prompt that goes unanswered for about 48 minutes, and the run stops. If the prompt is for a connector tool that the user set to always need approval, Claude Desktop denies it after 45 minutes instead, and the run goes on without that step.

### Runs that a quit or an update interrupts

In Claude Desktop 19.39161.0 or later, a run that a quit or an update interrupted in the last 24 hours can continue when the app next starts, even with nobody at the device. Tasks that a user starts in the Claude tab, and local Code sessions, can continue in the same way. To keep a run, task, or session from continuing, the user clicks **Stop** in it before quitting.

### Keep the device awake and the app open

The user goes to **Settings > Desktop app** and turns on two toggles:

* **Keep computer awake**: while Claude Desktop is open, the device doesn't go to sleep when idle. Closing a laptop's lid still puts it to sleep.
* **Run on startup**: Claude Desktop opens when the user logs in to the device

## Approvals that last across runs

Each run is a new session, so an approval for that run alone ends with it. The built-in browser has [separate rules for sites on your private network](/docs/third-party/claude-desktop/browser#flagged-sites-and-private-networks). For a task to finish unattended, the user answers each prompt once with the option that lasts:

* **Connector tools**: the user chooses **Allow for all scheduled runs** in the Claude tab or **Always allow** in the Code tab, or **Allow for 7 days**, for example, under your [time limit](/docs/third-party/claude-desktop/configuration#tool-approvals-on-scheduled-tasks).
  * A tool that your [`toolPolicy`](/docs/third-party/claude-desktop/configuration#tool-permissions-for-managed-mcp-servers) sets to `"ask"` has no such option, so each run in which Claude calls the tool waits for the user.
  * By default, a [built-in connector's write tools](/docs/third-party/claude-desktop/built-in-connectors#how-built-in-servers-behave) also make the run wait, except in a task in the Claude tab that runs in **Auto**. In **Auto**, the safety classifier decides on most of these calls without asking the user. In Claude Desktop 20.12914.0 or later, most Microsoft 365 write tools also don't make the run wait in the Code tab in **Auto** or in bypass permissions mode, even if you set [`mcpScheduledTaskApprovalLifetimeDays`](/docs/third-party/claude-desktop/configuration#mcpscheduledtaskapprovallifetimedays). In the Claude tab, a user's [**Allow for all tasks**](/docs/third-party/claude-desktop/connectors-m365-local-permissions#approvals-that-last-for-write-tools) for one of these tools also covers scheduled runs, unless you set that key or set `mcpPersistentAlwaysAllowEnabled` to `false`. To keep the prompt, [set the tool to `"ask"`](/docs/third-party/claude-desktop/built-in-connectors#write-tools-in-auto-mode).
* **Built-in tools**: a lasting approval can also cover a shell command, a file path, or a website. It has no time limit.
* **File deletion in the Claude tab**: the prompt that asks before Claude deletes files in a folder offers **Allow for 30 days**, or for the number of days in your time limit. The approval covers that folder and its subfolders until the date shown. It's offered only for a folder chosen on the task itself, and not when the task's permission mode is [**Auto**](/docs/third-party/claude-desktop/configuration#automodeenabled).

The task's page lists these approvals under **Always allowed**, where the user can remove them. An **Allow for all tasks** approval for a [plugin's own server](/docs/third-party/claude-desktop/plugin-mcp-servers#approvals-that-users-keep-for-a-plugin-server) can also answer a run. The plugin's page lists it, not the task's page.

In Claude Desktop 19.56994.0 or later, a scheduled task also needs an [approval to exchange files with a managed MCP server](/docs/third-party/claude-desktop/managed-mcp-servers#let-a-scheduled-task-exchange-files). The task's page doesn't list that approval.

In Claude Desktop 19.28495.1 or later, an unattended run of a recurring task in the Code tab can pause its own task without asking, in every permission mode. Claude Desktop notifies the user, and the task's page shows **Paused** with **By Claude**. A deny or ask rule for `mcp__scheduled-tasks__update_scheduled_task` still applies. In Claude Desktop 20.12914.0 or later, a run in the Claude tab in **Auto** on macOS and Linux can also pause its own task without asking, if the safety classifier allows it.

### Permission mode of a scheduled task in the Claude tab

In Claude Desktop 19.56994.0 or later, the mode in which a new scheduled task in the Claude tab starts depends on [`autoModeEnabled`](/docs/third-party/claude-desktop/configuration#automodeenabled):

* **`true`**: the task starts in **Auto**, whether Claude creates the task or the user creates it on the **Scheduled** page. A task that Claude creates in a [project chat's thread](/docs/third-party/claude-desktop/data-storage#project-chats) starts in **Manual**.
* **`false` or unset**: the task starts in **Manual**

Before that release, every new scheduled task in the Claude tab starts in **Manual**. An update doesn't change the mode of a task that already exists. A new task doesn't take the mode that the user last picked for a session.

Where `autoModeEnabled` is `true`, the user can choose **Auto** or **Manual** under **Permissions** when creating or editing the task. **Auto** needs a [model that supports it](https://code.claude.com/docs/en/permission-modes#eliminate-prompts-with-auto-mode).

In Claude Desktop 20.3155.0 or later, the user can also choose **Skip all approvals** there if you set `skipApprovalsEnabled` to `true`. Then scheduled runs act without most approvals, also when nobody is at the device. See [Tasks that skip all approvals](/docs/third-party/claude-desktop/configuration#tasks-that-skip-all-approvals).

## Reminders that Claude sets in a task

In Claude Desktop 20.12914.0 or later, a user can ask Claude in a task in the Claude tab to remind them of something or to check on something later. Claude can also set a reminder for itself, for example to look again at work that's under way. At the set time, Claude Desktop sends the reminder into the same task, and Claude goes on working there, even when the user is away. In Claude Desktop 20.24353.0 or later, Claude can also set reminders in chats and in a scheduled task's run.

* **Approval**: Claude sets a reminder without asking the user. The work that follows runs in the task's permission mode, and its prompts wait for the user.
* **While the app is closed**: a reminder that came due is sent the next time that the app opens
* **Limit**: after 100 reminders in a row with no message from the user, Claude can't set another one in that task
* **Turn reminders off**: set [`scheduledTasksEnabled`](/docs/third-party/claude-desktop/configuration#scheduledtasksenabled) to `false`. Claude then can't set reminders, and those that are waiting aren't sent.

## Where users see what ran

Users can see how each task's latest run went without opening the run:

* **Sidebar**: each scheduled task in the Claude tab that is turned on has its own row, marked when its latest run failed, is waiting for the user, is unread, or is running
* **Scheduled pages in the Claude and Code tabs, and each task's page**: the status of the latest run, such as **Last run failed, will try again**, **Needs input**, **Waiting for you to sign in**, or **Didn’t run**. Code's **Scheduled** page leaves out a one-time task that has finished, until the user opens the page's sort menu and selects **Include completed**
* **Notifications**: unless the user has turned them off, Claude Desktop sends a desktop notification when a run finishes, fails, waits for the user, or can't start. In Claude Desktop 20.10192.0 or later, users can turn off these notifications alone with the **Scheduled tasks** switch under **Notifications** in **Settings**, and the notification about a finished run can show a line in which Claude says what it found. When a recurring task's run finds nothing new, Claude can end the run without a notification

For a support request, the [diagnostic report](/docs/third-party/claude-desktop/installation-troubleshooting#generate-a-diagnostic-report) has a **Scheduled tasks** section.

## Configuration keys for scheduled tasks

These keys control scheduled tasks for your organization:

* [`scheduledTasksEnabled`](/docs/third-party/claude-desktop/configuration#scheduledtasksenabled): turns scheduled tasks on or off in the Claude and Code tabs
* [`keepAwakeEnabled`](/docs/third-party/claude-desktop/configuration#keepawakeenabled): allows keep-awake, or blocks it and hides its toggles
* [`mcpScheduledTaskApprovalLifetimeDays`](/docs/third-party/claude-desktop/configuration#mcpscheduledtaskapprovallifetimedays): sets how many days a task's approvals of connector tools and file deletion last. For its values and the approvals that it doesn't cover, see [Tool approvals on scheduled tasks](/docs/third-party/claude-desktop/configuration#tool-approvals-on-scheduled-tasks).