# Recommended security profiles
Source: https://claude.com/docs/third-party/claude-desktop/security-profiles

Start your Claude Desktop on 3P configuration from a Standard, Restricted, or Locked down example, and see which connections remain when locked down.

A security profile is a set of [configuration keys](/docs/third-party/claude-desktop/configuration) that an administrator can start from for Claude Desktop on third-party (3P). These profiles are examples, not built-in presets. Adjust them for your environment, and add the inference-provider keys for your cloud to the profile you choose.

On a Claude apps gateway, and before Claude Desktop 19.28495.0, write `allowedEgressHosts` under its [earlier name](/docs/third-party/claude-desktop/configuration#earlier-names-of-six-keys), `coworkEgressAllowedHosts`.

The Restricted and Locked down profiles allow `~/Claude/Projects`, where Claude Desktop [by default keeps project files](/docs/third-party/claude-desktop/data-storage#data-shared-with-standard-claude-desktop). If your `allowedWorkspaceFolders` list has only `~/Documents/Claude`, add `~/Claude/Projects`. Otherwise, Claude Desktop 20.24353.0 or later keeps project files in the Documents folder, which a personal iCloud or OneDrive account can sync. Projects that already have files in Documents keep using that folder, and so do new projects if the user's **Storage folder** is `~/Documents/Claude`.

## Standard profile

Recommended for most enterprise deployments. Telemetry and auto-updates stay on so Anthropic can diagnose issues and ship fixes; users can extend Claude Desktop with their own connectors.

| Key | Value |
| - | - |
| [`deploymentOrganizationUuid`](/docs/third-party/claude-desktop/configuration#deploymentorganizationuuid) | `<your-org-uuid>` |
| [`autoUpdaterEnforcementHours`](/docs/third-party/claude-desktop/configuration#autoupdaterenforcementhours) | `24` |
| [`isDesktopExtensionSignatureRequired`](/docs/third-party/claude-desktop/configuration#isdesktopextensionsignaturerequired) | `true` |
| [`otlpEndpoint`](/docs/third-party/claude-desktop/configuration#otlpendpoint) | `<your-collector>` |

## Restricted profile

For regulated environments that need to control what users can connect Claude Desktop to, while keeping Anthropic supportability.

| Key | Value |
| - | - |
| [`deploymentOrganizationUuid`](/docs/third-party/claude-desktop/configuration#deploymentorganizationuuid) | `<your-org-uuid>` |
| [`deploymentMode`](/docs/third-party/claude-desktop/configuration#deploymentmode) | `3p` |
| [`disableDeploymentModeChooser`](/docs/third-party/claude-desktop/configuration#disabledeploymentmodechooser) | `true` |
| [`disableNonessentialTelemetry`](/docs/third-party/claude-desktop/configuration#disablenonessentialtelemetry) | `true` |
| [`disableNonessentialServices`](/docs/third-party/claude-desktop/configuration#disablenonessentialservices) | `true` |
| [`isLocalDevMcpEnabled`](/docs/third-party/claude-desktop/configuration#islocaldevmcpenabled) | `false` |
| [`isDesktopExtensionEnabled`](/docs/third-party/claude-desktop/configuration#isdesktopextensionenabled) | `false` |
| [`allowedWorkspaceFolders`](/docs/third-party/claude-desktop/configuration#allowedworkspacefolders) | `[{"path":"~/Documents/Claude"},{"path":"~/Claude/Projects"}]` |
| [`allowedEgressHosts`](/docs/third-party/claude-desktop/configuration#coworkegressallowedhosts) | `["*.example.corp"]` |
| [`otlpEndpoint`](/docs/third-party/claude-desktop/configuration#otlpendpoint) | `<your-collector>` |

## Locked down profile

For air-gapped or maximally restricted environments. **The app's own traffic goes only to your inference endpoint and OTLP collector**, plus `downloads.claude.ai` for the VM bundle and Claude CLI binary at session start unless you deploy the [offline installer](/docs/third-party/claude-desktop/offline-installation), plus GitHub and a repository's `origin` for Code sessions.

* **Code sessions**: the app reads pull request status from GitHub with the user's own `gh` sign-in, and fetches from `origin`.
* **Virtual machine**: Claude's virtual machine still [checks for its own updates](/docs/third-party/claude-desktop/firewall#updates-inside-the-virtual-machine) directly.
* **Certificate checks**: on Windows, the app has Windows [ask DigiCert whether the certificates that signed the app are revoked](/docs/third-party/claude-desktop/firewall#certificate-checks-on-windows). If you block these requests, have your firewall reject them immediately. The app then runs without the check.
* **Windows Error Reporting**: if the app stops responding or crashes on a device where Windows sends optional diagnostic data, Windows can send Microsoft a dump of the app's memory. The dump can hold conversation text or a credential. To prevent the upload, [exclude the app from Windows Error Reporting](/docs/third-party/claude-desktop/data-storage#windows-error-reporting).
* **Shell commands**: Code sessions on Windows, and on Linux without Claude Code's sandbox dependencies, [run shell commands unsandboxed](/docs/third-party/claude-desktop/code-sandbox#where-the-sandbox-runs), so those commands can reach any host your network allows. To prevent that, [turn off Code](/docs/third-party/claude-desktop/code#turn-off-code) on those devices.
* **Logs and updates**: with this profile, Anthropic receives no telemetry or logs from the app and does not deliver updates, so your team owns log collection and update distribution.
* **Conversation content**: on Microsoft Foundry, the Claude models behind your inference endpoint run in an Anthropic-operated service, so conversation content still reaches Anthropic-operated infrastructure under this profile, as described under [Data handling by provider](/docs/third-party/claude-desktop/overview#data-handling-by-provider). The same is true on the Claude API, Claude Platform on AWS, and Claude Models on Google Cloud (Anthropic managed).

| Key | Value |
| - | - |
| [`deploymentMode`](/docs/third-party/claude-desktop/configuration#deploymentmode) | `3p` |
| [`disableDeploymentModeChooser`](/docs/third-party/claude-desktop/configuration#disabledeploymentmodechooser) | `true` |
| [`disableEssentialTelemetry`](/docs/third-party/claude-desktop/configuration#disableessentialtelemetry) | `true` |
| [`disableNonessentialTelemetry`](/docs/third-party/claude-desktop/configuration#disablenonessentialtelemetry) | `true` |
| [`disableNonessentialServices`](/docs/third-party/claude-desktop/configuration#disablenonessentialservices) | `true` |
| [`disableAutoUpdates`](/docs/third-party/claude-desktop/configuration#disableautoupdates) | `true` |
| [`modelCatalogEnabled`](/docs/third-party/claude-desktop/configuration#modelcatalogenabled) | `false` |
| [`isLocalDevMcpEnabled`](/docs/third-party/claude-desktop/configuration#islocaldevmcpenabled) | `false` |
| [`isDesktopExtensionEnabled`](/docs/third-party/claude-desktop/configuration#isdesktopextensionenabled) | `false` |
| [`skillCreationEnabled`](/docs/third-party/claude-desktop/configuration#skillcreationenabled) | `false` |
| [`userPluginMarketplacesEnabled`](/docs/third-party/claude-desktop/configuration#userpluginmarketplacesenabled) | `false` |
| [`userPluginUploadsEnabled`](/docs/third-party/claude-desktop/configuration#userpluginuploadsenabled) | `false` |
| [`scheduledTasksEnabled`](/docs/third-party/claude-desktop/configuration#scheduledtasksenabled) | `false` |
| [`disabledBuiltinTools`](/docs/third-party/claude-desktop/configuration#disabledbuiltintools) | `["WebSearch","WebFetch"]` |
| [`allowedEgressHosts`](/docs/third-party/claude-desktop/configuration#coworkegressallowedhosts) | `[]` |
| [`allowedWorkspaceFolders`](/docs/third-party/claude-desktop/configuration#allowedworkspacefolders) | `[{"path":"~/Documents/Claude"},{"path":"~/Claude/Projects"}]` |
| [`otlpEndpoint`](/docs/third-party/claude-desktop/configuration#otlpendpoint) | `<your-collector>` |