# Control SSH connections and file downloads
Source: https://claude.com/docs/third-party/claude-desktop/ssh-access

Pre-configure SSH connections, allow jump hosts, turn off local Code sessions, and limit which files users download from a host

After you turn on [SSH remote sessions](/docs/third-party/claude-desktop/ssh-remote-sessions), you can give users ready-made connections, control where their Code sessions run, and limit the files that they download.

## Pre-configure SSH connections for users

To put named SSH connections in each user's environment picker, add [`sshConfigs`](/docs/third-party/claude-desktop/configuration#sshconfigs) to the Claude Desktop configuration that you deliver to devices. If users applied the configuration locally, [use Claude Code's managed settings](#connections-in-claude-code-managed-settings) instead.

For example, these keys in [Claude Desktop's Linux configuration file](/docs/third-party/claude-desktop/configuration-format#the-linux-configuration-file), alongside your other settings, allow one domain and add one connection:

```json /etc/claude-desktop/managed-settings.json theme={null}
{
  "sshHostAllowlist": ["*.dev.example.com"],
  "sshConfigs": [
    {
      "id": "build01",
      "name": "Build server",
      "sshHost": "build01.dev.example.com"
    }
  ]
}
```

**Build server** appears under **Other machines** in the environment picker after the user quits and reopens Claude Desktop. Before Claude Desktop 19.28495.1, it appears under **SSH**.

* **Other formats**: in a `.mobileconfig` or registry policy, write the array as a [JSON string](/docs/third-party/claude-desktop/configuration-format#value-types). In a bootstrap response, the key goes inside the `codeSurface` object and is one of the [keys that require user consent](/docs/third-party/claude-desktop/bootstrap#keys-that-require-user-consent).
* **Allowed hosts**: `sshConfigs` doesn't turn SSH remote sessions on. A connection whose resolved hostname matches no `sshHostAllowlist` entry still appears, but Claude Desktop [refuses to connect to it](/docs/third-party/claude-desktop/ssh-troubleshooting#your-organization-doesn%E2%80%99t-allow-this-ssh-connection).
* **Invalid entries**: Claude Desktop ignores an entry with a missing or invalid field, such as `sshPort` in quotes, and keeps the other entries.
* **Default folder**: in Claude Desktop 20.12914.0 or later, add `startDirectory` to an entry to name the folder on the host where new sessions start. Its value begins with `/` or `~/`, such as `~/projects`. Users still confirm that they trust the folder.
* **What users can change**: in the app, users can add their own connections but can't edit or delete a managed one. A connection with the same `id` in the user's own Claude Code settings replaces the managed one.

### Connections in Claude Code managed settings

On devices where users applied the configuration locally, [add `sshConfigs` to Claude Code's managed settings](/docs/third-party/claude-desktop/code-managed-settings). If you put the key in Claude Desktop's own profile, registry policy, or Linux file, the app [stops reading the configuration that users applied](/docs/third-party/claude-desktop/mdm#update-keys-and-managed-precedence).

* **Connections from both sources**: the environment picker shows Claude Code's connections and those in your Claude Desktop configuration. Where two have the same `id`, it shows the Claude Desktop one.
* **Invalid entries**: one invalid entry makes Claude Code drop the whole [`sshConfigs`](https://code.claude.com/docs/en/settings-reference#sshconfigs) key from that file or policy, and the app shows no message. The other keys, including `disableDesktopLocalSessions`, still apply.

## Turn off local Code sessions

To turn off Code sessions that run on the device:

1. Make sure that the [`sshHostAllowlist` that applies on the device](#interaction-with-claude-code-managed-settings-on-the-device) allows the hosts that users need. If SSH remote sessions are off too, users can start neither a local session nor an SSH one.
2. If you pre-configure connections, make the first `sshConfigs` entry an allowed host that all of these users can use. Claude Desktop selects it for a user who hasn't selected a connection or added one in the app. Claude Code's entries come before those in your Claude Desktop configuration.
3. Set [`disableDesktopLocalSessions`](/docs/third-party/claude-desktop/configuration#disabledesktoplocalsessions) to `true`. Choose the place by how devices get their configuration:
   * **Device management**: set the key alongside your other Claude Desktop settings.
   * **A bootstrap server or the Enterprise Admin Console**: set the key in the server's response or in the console. That configuration replaces the value from device management, even where it leaves the key out.
   * **Applied locally by users**: add [Claude Code's key of the same name](https://code.claude.com/docs/en/settings-reference#disabledesktoplocalsessions) to [Claude Code's managed settings](/docs/third-party/claude-desktop/code-managed-settings).

If you set the key in both Claude Desktop's configuration and Claude Code's managed settings, `true` in either one turns local Code sessions off.

New Claude Code managed settings can replace Claude Desktop's policy, including the sandbox. To put a key in those settings, follow [Add a key to Claude Code managed settings](/docs/third-party/claude-desktop/code-managed-settings).

## Turn off scripts in HTML previews

In Claude Desktop 19.56994.0 or later, most HTML files open as a preview by default, so a page's scripts run as soon as the user opens the file. To keep HTML previews in SSH remote sessions from running the scripts in the previewed file, set [`disableRemotePreviewScripts`](https://code.claude.com/docs/en/desktop#turn-off-scripts-in-ssh-and-wsl-previews-for-your-organization) to `true` on the device. Follow [Add a key to Claude Code managed settings](/docs/third-party/claude-desktop/code-managed-settings).

## Change the allowlist

Plan for users' sessions before you change [`sshHostAllowlist`](/docs/third-party/claude-desktop/ssh-remote-sessions#allowlist-values):

* **Remove a host**: once a device applies an allowlist that no longer allows the host, Claude Desktop refuses new sessions on that host and new connections to it. Within minutes, it also ends the sessions and terminals that are running there and discards messages that aren't sent yet. Allowing the host again doesn't bring them back. An empty list (`[]`) ends them on every host.

  Claude Desktop ends nothing where it can't be sure of your list: for example, if you delete the whole key, if the list comes from a per-user Windows policy or from a configuration that the user applied locally, or if a Linux configuration file has a key that the release doesn't know. Removing only a jump host ends nothing either.

  If a device isn't connected to the host when it applies the list, Claude Code on the host goes on as it does [through any dropped connection](/docs/third-party/claude-desktop/ssh-disconnects#what-happens-when-claude-desktop-disconnects). To be sure that work has ended, stop its processes on the host. Before Claude Desktop 19.28495.1, Claude Desktop doesn't stop a session that is already running on the host.

* **Replace an entry**: if a [bootstrap server](/docs/third-party/claude-desktop/bootstrap#availability) or the [admin console](/docs/third-party/claude-desktop/admin-console#configuration-updates) delivers the allowlist, add the new entry first. Remove the old entry after Claude Desktop has restarted on users' devices.

  In Claude Desktop 20.24353.0 or later, you can replace the entry in one change, which an open app applies without a restart. Make no other change that needs a restart at the same time, because the app then removes the old entry at once and adds the new entry only at that restart.

### Jump hosts and the allowlist

Claude Desktop 3.1623.0 or later checks jump hosts (bastions) against `sshHostAllowlist`, so add the jump hosts before [devices update](/docs/third-party/claude-desktop/telemetry#auto-updates). Claude Desktop checks those in the `ProxyJump` that the device's `~/.ssh/config` sets for the session's host, or in a `ProxyCommand` written as `ssh -W %h:%p <host>`. Connecting or reconnecting fails if one of those isn't listed (see [Your organization doesn't allow this SSH connection](/docs/third-party/claude-desktop/ssh-troubleshooting#your-organization-doesn%E2%80%99t-allow-this-ssh-connection)).

> [!WARNING]
>
> List only jump hosts that you'd also let users run sessions on. Users can start a session on any host that you list, and that session receives your [inference credential](/docs/third-party/claude-desktop/ssh-remote-sessions#inference-credentials-on-the-remote-host), where Claude Desktop passes one.

To find and add the jump hosts, open a terminal on a user's device:

1. Run `ssh -G` with a host that users connect to, for example `ssh -G build01`. Look for a `proxyjump` line, or a `proxycommand` line written as `ssh -W %h:%p <host>`.
2. Run `ssh -G` with each jump host on that line, without any `:port`, and note the `hostname` that it prints.
3. If the output for the first jump host has either kind of line, repeat step 2 for the new line. Ignore such lines for later jump hosts.
4. Add each hostname, or a wildcard that covers it, to the [`sshHostAllowlist` that applies on the device](#interaction-with-claude-code-managed-settings-on-the-device).
5. Have users quit and reopen Claude Desktop.

> [accordion] Other proxy commands and the built-in SSH client
>
> * **Extra options**: a `proxycommand` line still counts with any of `-l`, `-p`, `-J`, `-q`, `-v`, `-N`, `-T`, `-x`, or `-a`. The hosts after `-J` are jump hosts too.
> * **Other programs**: if a `proxycommand` line runs a program other than `ssh`, add nothing for it.
> * **The built-in client**: skip `proxyjump` lines only on devices where the built-in client makes every connection, for example with `sshTransport` set to `builtin`. That client [refuses every `ProxyJump`](/docs/third-party/claude-desktop/ssh-clients#ssh-configuration-on-the-device), even a listed one.

### Interaction with Claude Code managed settings on the device

Claude Code has its own `sshHostAllowlist` setting. On devices where users applied the configuration locally, deploy the allowlist in a [Claude Code managed-settings file](https://code.claude.com/docs/en/settings#settings-files) or OS policy. To turn SSH off there, write an empty list, `[]`. In Claude Desktop 20.10192.0 or later, a word in place of the list, such as `"none"`, counts as the name of a host.

Claude Desktop looks for `sshHostAllowlist` in this order, and SSH remote sessions are off if it finds none:

1. A Claude Desktop configuration that an administrator delivers through one of these:
   * Machine-scoped device management (`HKLM` policy on Windows, a configuration profile on macOS, `/etc/claude-desktop` on Linux)
   * The [Enterprise Admin Console](/docs/third-party/claude-desktop/admin-console)
   * A [bootstrap server that the app trusts](/docs/third-party/claude-desktop/bootstrap#keys-that-require-user-consent) (a `bootstrapUrl` set through device management or covered by `trustBootstrapDelivery`)
2. Claude Code's managed settings on the device.
3. A Claude Desktop configuration that the user applied locally in the [in-app configuration window](/docs/third-party/claude-desktop/in-app-configuration#apply-locally-or-export-for-a-fleet). User-scope registry policy (`HKCU`) counts as applied locally.

Until a Claude Desktop managed profile governs the device's configuration, the user chooses which configuration the app uses. A list from another organization's admin console, or from a bootstrap server that your organization doesn't run, can then take priority over the list in Claude Code's managed settings.

To control which configuration the app uses, first read [Keep a device on its managed profile](/docs/third-party/claude-desktop/admin-console-sign-in#keep-a-device-on-its-managed-profile). Then deploy a machine-scoped Claude Desktop profile:

1. In the profile, set [`forceLoginOrgUUID`](/docs/cowork/hipaa-setup#what-each-claude-desktop-key-does) to your Claude organization's ID, so that users can't move the device to another organization's admin console configuration by signing in.
2. Put your inference provider keys or bootstrap keys in the same profile, or configure your inference provider in the admin console.

With this profile, the app stops reading the configuration that users applied, including its inference provider and its other settings.

### Devices that move to an admin console organization

A device with a managed profile or registry policy [moves to the Enterprise Admin Console's configuration](/docs/third-party/claude-desktop/admin-console-migration#devices-with-a-managed-profile) when its user signs in to an organization that uses the console and chooses that organization.

After the move, these keys from the profile or its bootstrap server don't apply, even where the console leaves them unset:

| Key | What applies after the move | At a launch, until the app downloads the console's configuration |
| - | - | - |
| `sshHostAllowlist` | The console's list or, if that is unset (**Not set**), the list in Claude Code's managed settings on the device | The list in Claude Code's managed settings on the device applies |
| `sshConfigs` | The console's connections, together with those in Claude Code's managed settings on the device | The console's connections are missing |
| `disableDesktopLocalSessions` | The console's value, together with the value in Claude Code's managed settings on the device | Local Code sessions stay off if the last download turned them off |
| `sshTransport`, `sshClientPath` | The console's values, or the [default](/docs/third-party/claude-desktop/ssh-clients#choose-the-ssh-client) for a key that it leaves unset | No client is pinned. Windows devices use the built-in client, and macOS and Linux devices use their OpenSSH client, whatever the console sets |

`sshHostSandboxUnavailable` from the profile or its bootstrap server also stops applying, even where the console leaves it unset.

To prevent the move, or to allow it only to your organization, follow [Keep a device on its managed profile](/docs/third-party/claude-desktop/admin-console-sign-in#keep-a-device-on-its-managed-profile). If you allow the move, set the SSH settings that you rely on in the console too.

> [accordion] Devices that used the admin console before their profile arrived
>
> If its user hasn't signed out of the app since, such a device moves back to the console at its first launch on Claude Desktop 2.37337.0 or later. It moves with no new sign-in and without asking the user, even if the stored sign-in has expired.
>
> To prevent that, add `disableDeploymentModeChooser` to the profile before devices update. `forceLoginOrgUUID` prevents it only for organizations that the key leaves out.

> [accordion] Windows devices that get sshClientPath from the console
>
> On a Windows device, a client that the console's `sshClientPath` names makes the connection only if it is Microsoft's OpenSSH. With `sshTransport` set to `system-openssh`, SSH connections fail under any other client.

## File downloads from the remote host

Users can download files from a remote session's folders to their device. Set [`remoteFileDownloads`](/docs/third-party/claude-desktop/configuration#remotefiledownloads) to choose which files they can download from an SSH host and from a Code session in WSL. The key requires Claude Desktop 5.1231.0 or later. Earlier versions don't read the value and offer at most what `limited` allows.

| Value | Files that users can download |
| - | - |
| `limited` | `.pdf`, `.docx`, `.xlsx`, and `.pptx` files up to 25 MiB, images up to 10 MiB, and text files up to 1 MiB |
| `all` | Files of any size, of any type that Claude Desktop doesn't refuse |
| `none` | No files |
| Unset or empty | The same as `limited` or `all`, [depending on the device](#downloads-when-remotefiledownloads-is-unset) |

Under `limited` and `all`, Claude Desktop refuses a fixed list of file types that an operating system can run or act on when opened, such as `.exe` and `.jar`. Claude Desktop decides by the file's extension. Scripts such as `.py` and `.sh` aren't on the list. Users can download scripts such as `.js`, `.ps1`, and `.bat` only under `all`, and only in Claude Desktop 19.28495.1 or later.

> [!WARNING]
>
> Where Claude Desktop is the only program on a device that can reach the host, `all` gives users a way to take files off the host in bulk. On such devices, set the key to `limited` [where users can't change it](#deploy-remotefiledownloads-through-device-management).
>
> Claude Desktop's logs and telemetry keep no list of the files that were downloaded. `ssh.log` in the device's [logs directory](/docs/third-party/claude-desktop/data-storage#where-data-lives) names the hosts that Claude Desktop connects to and, under `all`, records each copy's size and duration.

`none` isn't a security boundary. In Claude Desktop, users can still open the files that they can't download, and Claude can still read them. To limit which files a user can reach, review the [SSH user's rights on the host](/docs/third-party/claude-desktop/ssh-remote-sessions#account-that-a-remote-session-runs-under).

### Downloads when remoteFileDownloads is unset

With the key unset, Claude Desktop applies `limited` on a device where it finds one of these signs of an administrator, or can't check for them:

* A Claude Desktop profile or policy in a [managed location](/docs/third-party/claude-desktop/configuration-format#where-claude-desktop-reads-configuration-on-a-device), even a per-user one, whichever keys it holds.
* Configuration from a [bootstrap server](/docs/third-party/claude-desktop/bootstrap) or the [Enterprise Admin Console](/docs/third-party/claude-desktop/admin-console).
* A file, profile, or policy in one of [Claude Code's policy locations](https://code.claude.com/docs/en/managed-settings#where-each-mechanism-stores-the-policy) on the device. [Server-managed settings](https://code.claude.com/docs/en/server-managed-settings) don't count, and neither do managed settings on the SSH host or in the WSL distribution.
* A `SOFTWARE\Policies\Claude` or `SOFTWARE\Policies\ClaudeCode` registry key in `HKLM` or `HKCU`, or the directory for Claude Code's `managed-settings.json`, even if the key or directory is empty.

> [!WARNING]
>
> On a device with none of these signs, an unset key means `all` (`limited` before Claude Desktop 6.6395.0), even if your organization manages the device. Examples are a device where users applied the configuration locally, and one to which a script copied the local configuration file. Enrolling a device in MDM isn't a sign by itself.
>
> To limit downloads on such a device, [set the key](#set-remotefiledownloads) to `limited`.

With the key unset, an open app goes from `all` to `limited` at the next download after a profile, a policy, or Claude Code's managed settings appear on the device. After you remove every sign of an administrator from the device, the app keeps `limited` until its next launch.

### Set remoteFileDownloads

You can set the key in these places:

* **Device management**: users can't edit a machine-scoped profile or policy. Read [Deploy remoteFileDownloads through device management](#deploy-remotefiledownloads-through-device-management) first.
* **Enterprise Admin Console**: the console's value applies unless the device has a profile or policy of only [app-behavior keys](/docs/third-party/claude-desktop/mdm#update-keys-and-managed-precedence) that holds this key. On a Windows device with no [machine policy](#deploy-remotefiledownloads-through-device-management) (`HKLM`), a per-user policy (`HKCU`) counts as such a policy. Whoever can write to `HKCU` can then set `all` over the console's `none`.
* **Bootstrap response**: put the key inside the `codeSurface` object.
* **[In-app configuration window](/docs/third-party/claude-desktop/in-app-configuration)**: in Claude Desktop 5.11492.0 or later, the key appears under **Code surface** while Code is enabled. The user can change the value there.

A new value from device management, the console, or a bootstrap server applies without a relaunch.

Claude Desktop ignores letter case and treats a mistyped value as `none`. On Windows, a mistyped value in a machine policy also makes Claude Desktop refuse WSL sessions, even where machine policy sets [`disableWslSessions`](/docs/third-party/claude-desktop/configuration#disablewslsessions) to `false`.

### Deploy remoteFileDownloads through device management

A profile or policy, even one that holds only `remoteFileDownloads`, also [changes how WSL sessions and shell commands in Code sessions work](/docs/third-party/claude-desktop/mdm#what-a-profile-or-policy-changes-on-a-device) on the device.

1. Update all devices to Claude Desktop 5.1231.0 or later. On earlier versions for Windows and Linux, a profile or policy with this key [can turn off other settings](/docs/third-party/claude-desktop/mdm#keys-that-an-earlier-version-does-not-recognize), including your inference provider or bootstrap keys.
2. If you deploy the key as Windows machine policy (`HKLM`), move everything in the per-user policy (`HKCU`) into the machine policy. While machine policy holds this key, Claude Desktop applies nothing from a per-user policy.
3. Set the key. If a profile or policy holds your inference provider or bootstrap keys, use that same one.

The profile's other keys decide which value applies:

* **Only [app-behavior keys](/docs/third-party/claude-desktop/mdm#update-keys-and-managed-precedence)**: the profile's value takes precedence over the value from the Enterprise Admin Console, a bootstrap server, or the in-app configuration window. The user's or the console's configuration stays in place.
* **Any other key, such as an inference provider or bootstrap key**: set the same value in the bootstrap response or the console too. A bootstrap server or console that leaves `remoteFileDownloads` out overrides the profile's value, and the key then counts as unset.