# SSH remote sessions on Amazon Bedrock
Source: https://claude.com/docs/third-party/claude-desktop/ssh-bedrock

Sign in to Amazon Bedrock with an AWS profile on the SSH host, and let users resume Claude Code sessions that are saved on the host

On Amazon Bedrock, the [Claude Code engine](/docs/third-party/claude-desktop/ssh-remote-sessions#how-a-remote-session-works) in an [SSH remote session](/docs/third-party/claude-desktop/ssh-remote-sessions) can sign in with an AWS profile on the host. Users can also [resume a Claude Code session that is saved on the host](#resume-a-session-that-is-saved-on-the-host).

## Amazon Bedrock with a named profile

With a [named profile](/docs/third-party/claude-desktop/bedrock#named-profile), the device's AWS credentials stay on the device. Claude Desktop sends the host the profile's name and the folder that holds the AWS files, and nothing else from the profile. The engine signs in to AWS with the profile of that name on the host, in the AWS Region that your Claude Desktop configuration sets.

Your `inferenceCustomHeaders` and your telemetry collector's endpoint and headers still go to the host. Session titles, tasks, and the connection test still use the profile on the device.

> [!NOTE]
>
> Signing in with the host's profile requires Claude Desktop 7.37095.0 or later, and a Linux or macOS host.

In Claude Desktop 20.12914.0 or later, the steps below also apply to an AWS profile on [Claude Platform on AWS](/docs/third-party/claude-desktop/claude-platform-on-aws#use-an-aws-profile), with that provider's permissions in place of those for Amazon Bedrock. With in-app AWS sign-in (IAM Identity Center) on either provider, users [sign in on the host](/docs/third-party/claude-desktop/ssh-remote-sessions#sign-in-on-the-host-with-aws-or-google) instead.

### Set up the profile on each host

First set [`inferenceBedrockProfile`](/docs/third-party/claude-desktop/configuration#inferencebedrockprofile) to the profile's name. With no name, and `~/.aws` as the folder, SSH sessions are refused unless a [launcher](#named-profiles-and-corporate-launchers) starts Claude Code. Then take these steps on each host, for each user who connects to it.

**1. Add the profile**

Create a profile with that name in a `config` file, a `credentials` file, or both, in `~/.aws` or [the folder that `inferenceBedrockAwsDir` names](#use-another-folder-for-the-aws-files). The engine signs in only through this profile, so the profile must name its own source of credentials. An instance role on the host isn't enough by itself.

Claude Code runs as the user and must be able to read the files. If security software keeps it out of `~/.aws`, agree on an exception or another folder with your security team.

**2. Limit the profile's permissions**

Give the profile access to Amazon Bedrock only. The `aws` commands that Claude runs on the host use the same profile. Then [protect the AWS files](#protect-the-aws-files-on-the-host).

**3. Check network access**

Make sure that the host can reach the [AWS hosts that the profile signs in through](/docs/third-party/claude-desktop/firewall#inference-provider). On a host that reaches AWS only through a proxy, a profile that assumes a role doesn't sign in, even if it works in a terminal on that host.

**4. Sign in, if the profile needs it**

Have the user sign in to AWS from a terminal on the host. Single sign-on needs version 2 of the AWS CLI on the host. Claude Desktop can't sign in on the host or renew that sign-in, so when it expires, turns fail until the user signs in there again.

### Protect the AWS files on the host

The files on the host decide which AWS account receives the engine's requests and which `credential_process` program runs, outside the sandbox.

* Use regular files, not links, in a folder of their own directly under the home directory, such as `~/.aws`. Keep project files out of that folder.
* Let only the user who signs in read or write the files and their folder.
* Keep sessions from starting in the home directory itself with [`allowedWorkspaceFolders`](/docs/third-party/claude-desktop/ssh-policy#managed-configuration-on-the-remote-host).
* Prefer credentials that expire.

If the profile names a `credential_process` program, the safest place for the program is one that the user can't write to, because Claude Code runs the program outside the sandbox. At the least, keep the program where no other user can change it, and outside the folder the session was opened in, every folder in `allowedWorkspaceFolders`, and the [other places](https://code.claude.com/docs/en/sandbox-reference#filesystem-isolation) where the sandbox lets commands write.

Claude Code blocks some writes to the AWS files. The block is Claude Code's own check, not a file permission. Claude can read the files, and other programs that run as the user can change them.

* **File tools**: Claude's file-editing tools are blocked for everything under the files' folder, but not for the folders above it.
* **Shell commands**: where [Claude Code's sandbox](/docs/third-party/claude-desktop/ssh-policy#sandbox-status-on-the-remote-host) runs, it keeps sandboxed shell commands from writing to the `config` and `credentials` files. Don't rely on that in a session that can write to their folder, such as one opened in the home directory.

### Use another folder for the AWS files

Set [`inferenceBedrockAwsDir`](/docs/third-party/claude-desktop/configuration#inferencebedrockawsdir) to a folder under the user's home directory, such as `~/corp-aws`, and not to the home directory itself. The key applies to both the host and the device, so the device's files must be in that folder too. With another folder and no `inferenceBedrockProfile`, the engine uses the profile `default`.

Keep a single sign-on profile in `~/.aws`, on the host and on the device, because `aws sso login` saves its token in `~/.aws/sso/cache` whichever folder holds the profile. With that profile in another folder, the engine doesn't sign in on a host that reaches AWS only through a proxy.

Whichever folder you use, each folder name in its path on the host, including the home directory's, can hold only letters, digits, and `. _ @ + = : ~ -`. Otherwise, the session is refused with `Couldn't start Claude Code on <host>`.

### Keep sessions from using the profile on a host

Check existing hosts before you update Claude Desktop, because a profile with the configured name that is already on a host is used as it is. Signing in with the host's profile has no configuration key of its own, and applies to every Linux or macOS host that `sshHostAllowlist` allows.

To keep new sessions from using the host's profile, use one of these options:

* **On one host**: keep the host's name off [`sshHostAllowlist`](/docs/third-party/claude-desktop/ssh-remote-sessions#enable-ssh-remote-sessions) and outside its wildcards. New SSH sessions and connections under that name are then refused.
* **On a host that names a launcher**: turn on `claudeCodeProcessWrapperEnabled`, so that the launcher starts Claude Code.
* **For the whole deployment**: set `inferenceBedrockAwsDir` to a folder outside the user's home directory, and move the device's AWS files there. SSH sessions are then refused unless a launcher on the host starts Claude Code. This option doesn't suit a single sign-on profile, which must stay in `~/.aws`.

Deliver these keys where users can't change them. Don't count on these options to end an engine that is already running. Stop its processes on the host, and revoke its credentials in AWS.

### Named profiles and corporate launchers

With `claudeCodeProcessWrapperEnabled` on, a [launcher](/docs/third-party/claude-desktop/code-launcher) that the host names starts Claude Code. If the key is off or unset, or Claude Desktop finds no launcher on the host, a new session signs in with the host's profile. To keep sessions on a launcher:

1. Name the launcher on every host that `sshHostAllowlist` allows.
2. Turn on `claudeCodeProcessWrapperEnabled` in the device's [managed profile](/docs/third-party/claude-desktop/admin-console-migration#devices-with-a-managed-profile), so that users can't turn it off.
3. To refuse sessions where no launcher is found, also [set `inferenceBedrockAwsDir` to a folder outside the user's home directory](#keep-sessions-from-using-the-profile-on-a-host).

Use your own controls on the host to keep Claude Code from running without your launcher. Claude Desktop learns about the launcher from the host itself, as the account that signed in, so it can't make sure that a host that reports no launcher has none, or that the launcher is your organization's.

## Resume a session that is saved on the host

On Amazon Bedrock, users can pick up a Claude Code session that is saved on a Linux or macOS host and continue it in Claude Desktop. Requires Claude Desktop 6.28899.6 or later. Have the user take these steps:

1. In **Code**, start a new session on the SSH host, in the folder that the earlier session ran in.
2. Before sending anything, type `/resume` in the message box. Select **Trust workspace** if Claude Desktop asks.
3. Select a session and send a message.

The session resumes with the model and effort level that were selected when the user typed `/resume`. For errors, see [Resume is missing or fails on an SSH host](/docs/third-party/claude-desktop/ssh-troubleshooting#resume-is-missing-or-fails-on-an-ssh-host).

### Where resuming a saved session is available

The device, the host, and the saved session must all use Amazon Bedrock. Check these conditions:

* **The device sends requests straight to Amazon Bedrock.** [`inferenceProvider`](/docs/third-party/claude-desktop/configuration#inferenceprovider) is `bedrock` or `mantle`, and [`inferenceBedrockBaseUrl`](/docs/third-party/claude-desktop/configuration#inferencebedrockbaseurl) is unset or names Amazon's own Bedrock endpoint.
  * A VPC endpoint for `bedrock-runtime` counts. With Claude Desktop 7.37095.0 or later, so does one for `bedrock-runtime-fips` or `bedrock-mantle`.
  * A proxy or gateway address doesn't count, and hides `/resume`. Identity provider sign-in needs a proxy address, so it doesn't qualify.
* **The device doesn't use preinstalled programs.** [`sshHostProgramsPreinstalled`](/docs/third-party/claude-desktop/ssh-hosts#preinstall-the-remote-server-and-claude-code-on-ssh-hosts) is unset or `false`.
* **The engine has a credential on the host.** The credential kind [works on a remote host](/docs/third-party/claude-desktop/ssh-remote-sessions#inference-credentials-on-the-remote-host), or a [launcher that the host's managed settings name](#resume-through-a-corporate-launcher) starts Claude Code and supplies the credential.
* **The host's Claude Code managed settings, if it has any, hold the session to Amazon Bedrock.** They must contain an [`allowedProviders`](https://code.claude.com/docs/en/settings-reference#allowedproviders) list with only `bedrock` and `mantle`, or contain no such list and set `"parentSettingsBehavior": "merge"`.
* **The whole session ran on Amazon Bedrock.** Claude Desktop leaves out a session that holds a reply from another provider, or that was ever opened under a Claude sign-in.

Users can't list or select sessions on a host that [`sshHostAllowlist`](/docs/third-party/claude-desktop/configuration#sshhostallowlist) doesn't allow. If you set [`allowedWorkspaceFolders`](/docs/third-party/claude-desktop/configuration#allowedworkspacefolders), the same goes for a folder whose real location on the host is outside that list, and for every folder if the list is empty.

### Resume through a corporate launcher

To use `/resume` with a [launcher](/docs/third-party/claude-desktop/code-launcher), name the launcher in the host's Claude Code managed settings, and set [`claudeCodeProcessWrapperEnabled`](/docs/third-party/claude-desktop/configuration#claudecodeprocesswrapperenabled) to `true` on the device. On Amazon Bedrock, `/resume` isn't available with a launcher that isn't named in those settings and locates Claude Code itself.

The launcher must do the following:

* **Answer `auth status --json` within 33 seconds** (15 seconds before Claude Desktop 7.37095.0), by passing those arguments on and printing no `{` or `}` of its own to standard output. Claude Desktop checks the provider this way before it lists sessions, when the user selects one, and at the first message.
* **Pass on every option and environment variable that it receives**, apart from the credential that it sets. Some of them hold the session to Amazon Bedrock, and keep the engine from using a system prompt or tool definitions that the session file records. Claude Desktop can't always tell if a launcher drops them.
* **Send requests straight to Amazon Bedrock.** A resumed session doesn't start if the launcher points them at a proxy or gateway, for example in `ANTHROPIC_BEDROCK_BASE_URL`.

### What Claude Desktop copies from the host

Resuming a session brings its conversation from the host to the user's device:

* **When the user lists sessions**: Claude Desktop fetches the first and the last 64 KiB of each session file that passes its Amazon Bedrock check. For the folder's other session files, only the name, the project folder's name, the size, and the time reach the device.
* **When the user selects a session**: before the user sends anything, Claude Desktop copies the whole conversation, with the conversation's subagent files and every `agent-*.jsonl` file in the same project folder, which it doesn't check. The copy goes to [Claude Code's store on the device](/docs/third-party/claude-desktop/data-storage#removing-data), as for every SSH session.
* **Afterward**: the copy follows the host's file. What someone later adds to that conversation in a terminal reaches the device too, unchecked.
* **From the first message**: the engine sends the earlier conversation to Amazon Bedrock, including tool results.

Other Claude Code sessions on the device, in Claude Desktop or in a terminal, can read the copy under whatever provider or sign-in they use. The conversation can leave Amazon Bedrock that way.

`allowedWorkspaceFolders` applies to the folder that the user picks. A terminal session isn't bound by that list, so file contents from elsewhere on the host can be in a conversation that reaches the device.

To stop the copying, have the user delete the session in Claude Desktop. That removes the copy from the device and leaves the host's file, with the turns that Claude Desktop added. [Automatic deletion](/docs/third-party/claude-desktop/data-storage#delete-idle-ssh-and-wsl-sessions) with `codeSessionRetentionDays` leaves the session and the copy in place, unless you also set `codeSessionRetentionIncludeSshAndWsl` to `true`.

> [accordion] How many session files Claude Desktop reads for a list
>
> Claude Desktop first runs `claude auth status` on the host, which opens no session. Claude Desktop 7.37095.0 or later then skips the sessions that it already has for this host, and checks up to 60 of the folder's other session files, from the newest.
>
> Names, sizes, and times reach the device for up to the folder's 200 newest session files (more if the folder's path on the host is over 200 characters long), and up to 20 for each of the folder's worktrees.

### Security limits of a resumed session

`/resume` has no configuration key of its own. Users get it when Claude Desktop updates, [wherever its conditions hold](#where-resuming-a-saved-session-is-available). Review these limits:

* **The Amazon Bedrock check can be trusted only as far as the session file that it reads.** The check can't tell one AWS account or region from another, so a session from an account with its own retention rules can continue in another account.
* **The engine treats a resumed conversation as its own earlier turns.** Like `claude --resume`, it also acts on what the file records without asking the user. For example, it sets up the session's scheduled prompts again, so they run when they are due.
* **Claude Desktop doesn't vouch for what a session file holds.** A user can select, by its title alone, a conversation that they have never seen.
* **The first message can run in Auto mode on a conversation that the user hasn't read**, and Auto mode is no guard against what the file holds. A resumed session starts in the mode that the new session would have started in, except that Bypass permissions becomes Accept edits. The user can change the mode afterward.

Take these precautions:

* **Give each person their own SSH user.** People who share one see each other's sessions. If a user selects a colleague's session, Claude Desktop copies it to that user's device and then writes in the colleague's file.

* **Keep `~/.claude` on the host writable by the SSH user alone.** Claude Desktop checks a session file's owner and mode, nothing finer, and only where the host can tell who owns a file. On such a host, it refuses a file that another user owns, or that the file's group or everyone can write, at the selection and again at the first message.

* **Have users end a session where it ran before they resume it**, with `/exit` in a terminal. The session continues in the same file, so messages can drop out of a conversation that is open in two places. Claude Desktop warns `This session may be open somewhere else` when it sees another process on the host, but it doesn't always see one.

* **Keep the host's conditions in place after a session is resumed.** Keep [what holds the session to Amazon Bedrock](#where-resuming-a-saved-session-is-available) in any managed settings that the host has or gets, and keep the launcher passing on every option and variable. Otherwise, a resumed conversation is no longer held to Amazon Bedrock, and no message says so.

  Claude Desktop checks which provider the host uses up to the first message, and again only if the host's address is edited.

* **Don't move a device back to an earlier release once its user has resumed a session this way.** An earlier release starts a resumed session without these checks.