# Configure the SSH client on users' devices
Source: https://claude.com/docs/third-party/claude-desktop/ssh-clients

Choose or pin the SSH client that Claude Desktop uses for remote sessions, and see how it applies SSH configuration and host keys

Claude Desktop connects to the host of an [SSH remote session](/docs/third-party/claude-desktop/ssh-remote-sessions) through the device's OpenSSH client or the app's built-in SSH client.

> [!NOTE]
>
> For Windows devices, also see [Prepare Windows devices for SSH remote sessions](/docs/third-party/claude-desktop/ssh-windows).

## Device requirements

Each device needs the OpenSSH client (`ssh` and `ssh-keygen`). To make the connection, the client must be OpenSSH 7.6 or later, and Windows devices need [a newer version](/docs/third-party/claude-desktop/ssh-windows#check-the-client-version).

Unless you [pin an installation](#pin-an-openssh-installation), Claude Desktop runs the first `ssh` on the user's `PATH`. On macOS and Linux, [it can also run `/usr/bin/ssh`](#when-claude-desktop-runs-the-system-ssh).

### Allow the sign-in helper

With Claude Desktop 4.16336.0 or later on macOS and Linux, `ssh` shows its prompts through a helper program in the app. If you use an application allowlist, let Claude Desktop and `ssh` start the helper:

* **macOS**: allow `Claude.app/Contents/Helpers/claude-ssh-askpass`.
* **Linux**: allow `claude-ssh-askpass` in the `resources` folder of the app's installation.

Without the helper, the app can't ask the user to trust a host key that isn't on record, and `ssh` refuses that host.

### Wrapper scripts for ssh

If you put a wrapper script first on the `PATH` or name one in `sshClientPath`, check the rule for your platform:

* **macOS and Linux**: with Claude Desktop 4.16336.0 or later, the script must leave `ssh`'s standard error untouched, or [sign-ins that need a prompt fail](/docs/third-party/claude-desktop/ssh-troubleshooting#claude%E2%80%99s-ssh-sign-in-helper-isn%E2%80%99t-working-on-this-computer).
* **Windows**: the program must be an `.exe` file. Claude Desktop doesn't run a `.bat`, `.cmd`, or `.ps1` wrapper.

## Choose the SSH client

On macOS and Linux, the device's OpenSSH client is the default, so authentication uses the Kerberos (GSSAPI), certificate, and `ssh_config` support of your own OpenSSH build. On Windows, [the default depends on the host](/docs/third-party/claude-desktop/ssh-windows#prepare-windows-devices-for-the-openssh-client).

To use one client for every host, set [`sshTransport`](/docs/third-party/claude-desktop/configuration#sshtransport) (Claude Desktop 1.52386.0 or later). A change applies to new connections, and connected sessions keep their client.

| Value | Client that makes the connection |
| - | - |
| Unset or `auto` | The platform's default |
| `system-openssh` | The device's OpenSSH client |
| `builtin` | The built-in client, which the app also calls the built-in library |
| Any other value, such as a misspelling | The built-in client |

With `builtin`, the app still runs the device's OpenSSH tools to evaluate the user's SSH configuration, look up host keys, and run the session's terminal.

The app also uses the built-in client in these cases, and in [further cases on Windows](/docs/third-party/claude-desktop/ssh-windows#when-windows-devices-use-the-built-in-client):

* **The device can't start the OpenSSH client**: if `sshTransport` is unset or `auto` and `sshClientPath` is unset, the built-in client makes every connection until Claude Desktop restarts.
* **Claude Desktop is installed from the Microsoft Store**: the built-in client connects unless `sshTransport` is `system-openssh`.

> [accordion] Use the OpenSSH client with the Microsoft Store app
>
> With `system-openssh`, the Microsoft Store app can't ask for a password, a one-time code, or a key passphrase. Use a sign-in method that needs no prompt, such as a key held by the SSH agent.
>
> The app also can't ask about a host key that isn't on record, so have users connect to each host once from a terminal before they add it in the app.

### Pin an OpenSSH installation

Set [`sshClientPath`](/docs/third-party/claude-desktop/configuration#sshclientpath) (Claude Desktop 1.46388.1 or later) to the absolute path of the `ssh` program. For Windows, first [check which clients you can name](/docs/third-party/claude-desktop/ssh-windows#check-the-client-version).

Set the key everywhere you manage settings. A bootstrap server or the Enterprise Admin Console that leaves the key out cancels the value from device management. From a bootstrap server, return each platform's path only to devices of that platform.

* **A program that can't be used**: if the pinned program is missing, or on macOS and Linux can't be run, SSH connections fail. Claude Desktop never runs another `ssh` program in its place. On Windows, if the program exists but can't be started, the built-in client can still make the connection.
* **Other OpenSSH tools**: Claude Desktop takes `ssh-keygen` and `ssh-add` from the pinned program's directory when they exist there. Otherwise, it takes `ssh-keygen` from the user's `PATH`, and `ssh-add` from the operating system's own OpenSSH or else the `PATH`.

> [accordion] When Claude Desktop runs the system ssh
>
> While `sshClientPath` is unset, Claude Desktop on macOS and Linux also runs `/usr/bin/ssh` in cases such as these:
>
> * **The first `ssh` on the `PATH` is a script**: the script makes the connection, and `/usr/bin/ssh` runs the commands, file transfers, and terminals on that connection.
> * **macOS denies the first `ssh` access to the local network**: this can happen to an `ssh` that isn't Apple's. Claude Desktop 2.9939.2 or later then connects with `/usr/bin/ssh`, and uses that program's authentication and `ssh_config` support. If the first `ssh` is a script, the script doesn't run for that connection.
> * **The device is a Mac**: `/usr/bin/ssh` reads the user's SSH configuration, without making a connection.

## SSH configuration on the device

Claude Desktop applies the host's entry in the user's `~/.ssh/config`:

* **OpenSSH client**: `ssh` reads the entry itself, so settings such as `ProxyJump`, certificate host keys, and GSSAPI authentication apply. The app still connects only to the resolved hostname that passed `sshHostAllowlist`. If an identity file has a passphrase, the app asks for it once the host's key is verified.
* **Built-in client**: the hostname, port, user, identity file, SSH agent, and `ProxyCommand` apply. The app skips an identity file that has a passphrase, so load that key into the SSH agent or use an unencrypted key.

For hosts behind a bastion, configure a `ProxyJump` or `ProxyCommand`. `ProxyJump` [works only with the OpenSSH client](/docs/third-party/claude-desktop/ssh-troubleshooting#host-needs-the-openssh-client).

### Host key checks with the OpenSSH client

Distribute your host keys or a host certificate authority to devices, so that each host's key is on record before users connect. OpenSSH's own host key checking applies:

* **A key that isn't on record**: where the app can show a prompt, it shows the fingerprint and asks the user whether to trust the key, unless the user's own SSH configuration accepts new keys without asking. The app records a trusted key in the user's `known_hosts` file.
* **A key that differs from the one on record**: the key is refused, whatever the entry's `StrictHostKeyChecking` says, unless another SSH setting that applies to the host turns that check off, such as `NoHostAuthenticationForLocalhost yes` for a host on a loopback address.

### Refuse unknown host keys

With the OpenSSH client, you can stop the app from asking users to trust a key that isn't on record:

1. Distribute the host keys in the client's system-wide `known_hosts` file, such as `/etc/ssh/ssh_known_hosts`, or distribute a host certificate authority.
2. Set `StrictHostKeyChecking yes`, for example under `Host *`, in the client's system-wide configuration file, such as `/etc/ssh/ssh_config`. That file also governs other uses of the client, such as `git` over SSH.

Where the setting applies, `ssh` refuses a host whose key it can't verify. The user sees a "Couldn't connect to" message, with [SSH host key verification failed](/docs/third-party/claude-desktop/ssh-troubleshooting#ssh-host-key-verification-failed) under **View details**.

A user can override the setting. `ssh` also accepts a key that the user adds to their own `known_hosts` file.

### Host key checks with the built-in client

Have users connect once from a terminal before they add a host in the app. The built-in client needs the host's key in the device's `~/.ssh/known_hosts` as a plain entry. It doesn't prompt to accept a new key, and doesn't evaluate `@cert-authority` entries.

* **Unchecked hosts**: a host connects with its key unchecked when its entry sets `StrictHostKeyChecking no`, sets `UserKnownHostsFile` to `none` or `/dev/null`, and sets no `RevokedHostKeys`. The app shows no password or one-time code prompt for that host, so users need a key or the SSH agent to sign in.
* **Hosts reached through a `ProxyCommand`**: these hosts get the same check as a host reached directly. Before Claude Desktop 2.9939.0, the built-in client skipped host key verification for them.

### Connection timeouts

A connection times out after 30 seconds by default. With the OpenSSH client, a route through a jump host or a `ProxyCommand` can get more time. If a route is always slow, or times out while the user types or approves a sign-in, set a `ConnectTimeout` in the host's entry that leaves enough time.

### SSH settings that stay off

With either client, the connection that carries the session leaves these settings off, whatever the host's entry in `~/.ssh/config` says:

* **Forwarding**: `ForwardAgent`, `ForwardX11`, `Tunnel`, `LocalForward`, `RemoteForward`, and `DynamicForward`.
* **Kerberos delegation**: `GSSAPIDelegateCredentials`. The host doesn't receive the user's Kerberos ticket over this connection, even where the entry says `GSSAPIDelegateCredentials yes`. A `ProxyJump` host is reached by a separate `ssh`, which applies the jump host's own entry.
* **Commands**: `RemoteCommand` and `LocalCommand`.

The session's terminal runs its own `ssh` when it can't use that connection, and whenever the built-in client makes the connection. In Claude Desktop 4.16336.0 or later, that `ssh` leaves all of these settings off too. In earlier versions, it applies the entry's forwarding, Kerberos delegation, and `LocalCommand` settings, so `ForwardAgent yes` forwards the user's SSH agent to the host.