# Disconnects and time limits in SSH remote sessions
Source: https://claude.com/docs/third-party/claude-desktop/ssh-disconnects

See what keeps running on an SSH host when Claude Desktop disconnects, let long turns finish, alert users, and set a time limit

In an [SSH remote session](/docs/third-party/claude-desktop/ssh-remote-sessions), the [Claude Code engine](/docs/third-party/claude-desktop/ssh-remote-sessions#how-a-remote-session-works) runs on the host, so Claude can keep working while the device sleeps, the SSH link is down, or Claude Desktop is closed.

## What happens when Claude Desktop disconnects

The engine finishes the current turn (Claude's work until it finishes responding), or stops at a permission prompt, then idles. An idle engine can still start a turn by itself, for example when a `/loop` task comes due or a background command ends.

An engine that starts while [`scheduledTasksEnabled`](/docs/third-party/claude-desktop/configuration#scheduledtasksenabled) is `false` has none of Claude Code's scheduling tools, so `/loop` can't schedule work. An engine that is already running keeps those tools until Claude Desktop replaces it. Other events, such as the end of a background command, can still start a turn.

### Hosts that end a turn early

A running turn can be lost on these hosts:

* **Linux hosts with a [time limit](#limit-how-long-engines-run-with-no-connection)**: the engine ends at the limit.
* **Hosts that end a user's processes at logout**: the remote server and the engine end with the SSH connection that started them. Linux hosts do this when systemd-logind's `KillUserProcesses` is `yes` for the SSH user. To keep sessions running, ask the host's administrator to exempt the user, for example with `KillExcludeUsers`.

### Tool calls that wait for Claude Desktop

Some tool calls need an answer from Claude Desktop. If a task depends on calls that wait or fail during a disconnect, have the user keep the device awake and connected.

| Tool call | While Claude Desktop is disconnected |
| - | - |
| A file read, search, or edit, if you set [`allowedWorkspaceFolders`](/docs/third-party/claude-desktop/configuration#allowedworkspacefolders) | The call waits up to 10 minutes and then fails, unless [the engine checks the path itself](#allowed-folders-during-a-disconnect) |
| A tool that [`builtinToolPolicy`](/docs/third-party/claude-desktop/configuration#builtintoolpolicy) sets to `ask` by its bare name, such as `Bash` | The call waits up to a week (10 minutes before Claude Desktop 6.6395.0) and then fails |
| A tool from an [MCP server that runs on the device](/docs/third-party/claude-desktop/ssh-plugins#where-mcp-servers-run-in-a-remote-session), including your managed MCP servers | The call fails after about 30 seconds |

For a tool set to `ask` on a Linux or macOS host, the user gets the approval prompt when Claude Desktop reconnects after device sleep or a dropped SSH link. If the user quits and reopens the app during the wait, the call is refused.

For other limits, see [Limits while Desktop is disconnected](https://code.claude.com/docs/en/desktop-ssh-troubleshooting#limits-while-desktop-is-disconnected).

### Allowed folders during a disconnect

If you set `allowedWorkspaceFolders`, Claude Desktop checks each file read, search, and edit before it happens. On a Linux or macOS host, an engine that gets no answer within about 10 seconds can check the path itself, against the list that was in force when the engine started. Requires an engine started by Claude Desktop 6.6395.0 or later.

A call inside your allowed folders then goes on, subject to your [read-only entries](/docs/third-party/claude-desktop/ssh-policy#read-only-folders-on-the-remote-host) and the session's permission mode, and a call outside them fails. In a session that runs in its own git worktree, an edit outside that worktree fails too.

If you change the list or its read-only entries:

* **Running sessions keep the old list**, even while Claude Desktop is connected, until Claude Desktop starts a new engine for them. You can [end the old engine yourself](https://code.claude.com/docs/en/desktop-ssh-admin#files-and-processes-on-the-remote-machine).
* **Engines that Claude Desktop can reach** are told to stop checking paths themselves, once Claude Desktop has read the change.
* **Engines that haven't been told**, for example while Claude Desktop is disconnected, keep checking paths against the old list.

### Reconnect to a running session

While Claude Desktop is disconnected, the remote server keeps the most recent output of each running engine in a 16 MiB buffer. On a Linux or macOS host, if Claude Desktop stayed open, it rejoins the running engine when it reconnects. If it can't load the whole conversation, the session shows "Some output produced while you were disconnected may be missing here."

When the user reopens the session after a quit, Claude Desktop does one of the following, unless it refuses to start the session:

* **Rejoins the engine**: a running turn goes on.
* **Replaces the engine**: if Claude Desktop can't rejoin, for example after some app updates or a change to your managed configuration, it ends the engine and starts a fresh one from the transcript on the host. A finished turn is shown in full, and a running turn is cut short.

### Work that can stop after a configuration change

When Claude Desktop launches and reaches the host, the app can end an engine that started before one of these changes to your managed configuration:

* You turn off telemetry, traces, or a category of content capture
* You change the inference provider, the provider's address, or `otlpEndpoint`
* You remove a host from `allowedEgressHosts`, or block more in `disabledBuiltinTools`

Ending the engine cuts short a running turn and its commands. To continue the work with the new settings, the user opens the session. To be sure that an engine has stopped, [end the engine yourself](https://code.claude.com/docs/en/desktop-ssh-admin#files-and-processes-on-the-remote-machine).

### Turns that Claude Desktop continues by itself

When an engine ends in the middle of a turn, Claude Desktop can start a fresh engine and tell Claude to continue, even if nobody is at the device.

> [!WARNING]
>
> A continued turn keeps the session's permission mode, as far as your managed configuration still allows it, so in auto mode or bypass permissions mode Claude can run commands and call tools without asking. The `disableBypassPermissionsMode` and `autoModeEnabled` keys limit what Claude can run without asking.
>
> A command that was cut off, such as a migration or a delete, may be half done, or may still run where Claude Desktop can't see it. Claude can start it again.

Claude Desktop can continue a turn in these cases:

* **The app stays open**, for example while the host restarts. Claude Desktop doesn't look first for commands that the old engine left running, and it stops after three continues or 24 hours. Requires Claude Desktop 2.42304.0 or later.

  Claude Desktop 19.28495.1 or later can also start a fresh engine and tell Claude to continue where no turn was open but one of Claude's background agents was running when the engine ended. The same limits apply, and Claude Desktop does so at most once between two of the user's messages.
* **Your managed configuration changes**: Claude Desktop can replace an engine that it can't rejoin, even in the middle of a turn. Claude Desktop 5.11492.0 or later can then continue the turn, even if the user quit the app earlier and doesn't reopen the session.
* **The app launches after anything but an ordinary quit by the user**, such as a crash or an update. On a Linux host, Claude Desktop 6.6395.0 or later can then continue the turn, even if nobody opens the session. These conditions, among others, must all hold:
  * Claude Desktop confirms that the old engine has ended, and finds nothing that the engine started still running on the host.
  * The host's [launcher](/docs/third-party/claude-desktop/code-launcher) didn't start the session.
  * The turn first stopped less than 24 hours ago, and Claude Desktop has continued it fewer than three times.

### When an idle engine ends

An idle engine stays on the host, and keeps any credential that Claude Desktop passed, until one of these happens:

* The user archives or deletes the session, or [automatic deletion](/docs/third-party/claude-desktop/data-storage#delete-idle-ssh-and-wsl-sessions) that you turned on for SSH sessions deletes it. In each case, Claude Desktop must be connected to the host.
* Claude Desktop ends the engine to start a fresh one. The app can also end the engine [after some configuration changes](#work-that-can-stop-after-a-configuration-change).
* Claude Desktop replaces the host's remote server, at a connection after an update that includes a new one. In Claude Desktop 19.28495.1 or later, the app puts that off for up to 30 days while a session on the host has a `/loop`, a background task, or a scheduled job, so a fix in the remote server reaches that host later.
* The host restarts.
* On a Linux or macOS host, 30 days pass without a connection from Claude Desktop to the remote server. Requires Claude Desktop 1.52386.0 or later. On a Linux host, you can [set a shorter time](#limit-how-long-engines-run-with-no-connection).
* Someone ends the engine's process on the host.

To list or end these processes yourself on a Linux or macOS host, see [Files and processes on the remote machine](https://code.claude.com/docs/en/desktop-ssh-admin#files-and-processes-on-the-remote-machine). That page calls the engine "Claude Code" and the remote server "the helper".

## Keep a long turn running while Claude Desktop is disconnected

During a disconnect, a turn keeps making model requests for as long as your provider or gateway accepts the credential that the engine already holds. Once the credential is refused, the turn fails with an authentication error.

For a turn that may outlast the credential, have the user keep the device awake and connected. Claude Desktop then renews an expired credential when the provider or gateway answers with HTTP 401 (on Amazon Bedrock, with its expired-token 403). Renewal has these requirements:

* **Credential helper**: the helper must issue a new token when it runs again, and [`inferenceCredentialHelperSilentRefreshEnabled`](/docs/third-party/claude-desktop/credential-helper#turn-off-mid-session-re-runs) must stay `true`.
* **Identity provider sign-in**: the identity provider must issue a refresh token.
* **LLM gateway**: the gateway must answer an expired token with HTTP 401 or 403. Renewal after a 403 requires Claude Desktop 5.11492.5 or later.

If the host's [launcher](/docs/third-party/claude-desktop/code-launcher) starts Claude Code, or the engine uses [an AWS or Google sign-in on the host](/docs/third-party/claude-desktop/ssh-remote-sessions#sign-in-on-the-host-with-aws-or-google), Claude Desktop passes no inference credential, so it renews none.

### Use a credential that outlives the turn

To let a turn finish with the device asleep or Claude Desktop closed, give the engine a credential that outlives the turn. The [other effects of a disconnect](#what-happens-when-claude-desktop-disconnects), such as stopping at a permission prompt, still apply.

> [!WARNING]
>
> These options go against the [advice to prefer short-lived tokens](/docs/third-party/claude-desktop/ssh-remote-sessions#inference-credentials-on-the-remote-host). The engine keeps the credential on each host that your [`sshHostAllowlist`](/docs/third-party/claude-desktop/configuration#sshhostallowlist) admits and where a user has started a session. If someone copies the credential from the host, the copy keeps working after the engine ends, until the credential expires or you revoke it at your provider or gateway.

* **A longer-lived token from a credential helper**: prefer this option to a static key, because the token still expires. If your provider or gateway allows it, issue a token that lasts for your longest turn plus at least [`inferenceCredentialHelperTtlSec`](/docs/third-party/claude-desktop/configuration#inferencecredentialhelperttlsec). That key sets how long Claude Desktop caches the helper's output on the device, not how long the token stays valid.
* **A static API key or bearer token**, if [your provider supports one on a remote host](/docs/third-party/claude-desktop/ssh-remote-sessions#inference-credentials-on-the-remote-host): the key works until your provider or gateway stops accepting it. Everyone who receives the same configuration uses the same key, so revoking it cuts off model requests for all of them.
* **A longer token lifetime for single sign-on or another in-app sign-in**: only the identity provider or cloud provider that issues the token can lengthen its lifetime. For [Workforce Identity sign-in](/docs/third-party/claude-desktop/vertex#in-app-workforce-identity-sign-in), the token lasts for the workforce pool's session duration in Google Cloud (1 hour by default).

> [accordion] When a turn can still start on a nearly expired token
>
> With an in-app sign-in, Claude Desktop gets a new token when the old one is about to expire or has been refused. A longer lifetime makes it less likely that a turn starts on a nearly expired token, but doesn't rule it out.
>
> With a credential helper, Claude Desktop [checks the token](/docs/third-party/claude-desktop/credential-helper#timeouts-and-caching) before each turn that the user starts. In cases such as these, the check doesn't apply, and the engine keeps its token until your provider or gateway refuses it:
>
> * **`inferenceCredentialHelperTtlSec` is 120 seconds or less**: keep the value above 120.
> * **Claude Desktop has restarted since the engine started**, after a quit or for an update: have the user start the long turn in a new session.
> * **Claude starts the turn by itself**: allow for the time from the user's last message to the end of the last such turn.

## Alert the user with hooks on the host

Use [hooks](https://code.claude.com/docs/en/hooks), commands that the engine runs on the host, to tell the user that a turn is waiting at a permission prompt, has finished, or has failed with an API error. The hooks also run while Claude Desktop is disconnected.

**1. Put your alert script on the host**

The engine runs your script as the SSH user and passes it the event as JSON on standard input, with fields such as `hook_event_name`, `session_id`, and `cwd`. The `Stop` event also carries Claude's last message, so forward only the fields that the alert needs.

Have the script print nothing and exit with code 0, because a `Stop` hook's output and exit code [can keep the turn going](https://code.claude.com/docs/en/hooks#stop-decision-control).

**2. Add the hooks**

Before the user starts the session, add this `hooks` key to the SSH user's `~/.claude/settings.json` on the host. Replace `/path/to/alert-user.sh` with your script's path.

```json ~/.claude/settings.json theme={null}
{
  "hooks": {
    "Notification": [
      {
        "matcher": "permission_prompt",
        "hooks": [{ "type": "command", "command": "/path/to/alert-user.sh" }]
      }
    ],
    "Stop": [
      { "hooks": [{ "type": "command", "command": "/path/to/alert-user.sh" }] }
    ],
    "StopFailure": [
      { "hooks": [{ "type": "command", "command": "/path/to/alert-user.sh" }] }
    ]
  }
}
```

**3. Test the alert**

Have the user start a remote session on the host and send a message. The script runs when Claude finishes responding.

The `Notification` hook doesn't run for a [tool call that is waiting for Claude Desktop's own check](#tool-calls-that-wait-for-claude-desktop). Each such wait also delays the `Stop` hook, by up to a week for a tool set to `ask`.

### Alert every user of a host

To cover every user, put the alert hooks in the host's [Claude Code managed settings](https://code.claude.com/docs/en/settings#settings-files) (`/etc/claude-code/managed-settings.json` on Linux).

Follow [Add a key to Claude Code managed settings](/docs/third-party/claude-desktop/code-managed-settings) on the host.

> [!WARNING]
>
> By default, Claude Code managed settings on the host replace [the policy that Claude Desktop supplies](/docs/third-party/claude-desktop/ssh-policy#managed-configuration-on-the-remote-host), even if they hold only hooks. With `parentSettingsBehavior` set to `"merge"`, Claude Desktop's policy still applies, layered under the host's own policy.

## Limit how long engines run with no connection

On a Linux or macOS host, a remote server and its engines stop after 30 days with no connection from Claude Desktop. On a Linux host, you can set a shorter limit that applies to every SSH user. The shorter limit requires Claude Desktop 6.6395.0 or later on each device that connects.

At the limit, the remote server stops and ends its engines and nearly all of what they started, such as a `tmux` server or a `nohup` job. The limit doesn't end Claude Desktop's terminal tabs or what the user started from a login outside Claude Desktop.

The limit isn't a security boundary, because a program that runs under the SSH user's account can outlast it. To bound how long the credential on the host is useful, choose [a credential that expires](/docs/third-party/claude-desktop/ssh-remote-sessions#inference-credentials-on-the-remote-host).

> [accordion] If the remote server is killed
>
> A remote server that is killed outright, for example when the host runs out of memory, applies no limit from then on. An idle engine under it exits within seconds, and an engine in the middle of a turn runs until that turn ends.

### Set the time limit on the host

> [!WARNING]
>
> Tell your users first, and try the limit on a host where no one else has work running. When you set or lower the limit, each remote server that has already had no connection for longer than the new limit stops within two minutes and ends its engines. Their running turns are lost.

If another account owns `/etc/claude-desktop-ssh` or has been able to write to it, [replace the whole folder](/docs/third-party/claude-desktop/ssh-troubleshooting#claude-code-fails-to-start-because-of-the-settings-file-on-the-host) instead of running these commands.

To set a limit of 60 minutes, run these commands as root in a terminal on the host. If you adapt them, keep the `rm -f` line and the `-T` option.

```bash theme={null}
install -d -m 0755 -o root -g root /etc/claude-desktop-ssh &&
rm -f /etc/claude-desktop-ssh/settings.json.new &&
printf '%s\n' '{"unattendedLimitMinutes": 60}' > /etc/claude-desktop-ssh/settings.json.new &&
chown root:root /etc/claude-desktop-ssh/settings.json.new &&
chmod 0644 /etc/claude-desktop-ssh/settings.json.new &&
mv -fT /etc/claude-desktop-ssh/settings.json.new /etc/claude-desktop-ssh/settings.json
```

The file `/etc/claude-desktop-ssh/settings.json` must meet these conditions:

* **Value**: use a whole number of minutes, with no quotes. 1 to 14 count as 15, and more than 43200 (30 days) counts as 43200. `0`, a negative number, a fraction, and an empty file are errors.
* **Owner and mode**: root owns the file and every folder above it, and other accounts can read them but can't write to them, as with mode `0644` on the file and `0755` on the folders.
* **File system**: the file and the folders above it are on the machine's own disk or in the container's image, not on a network share.

Otherwise, remote servers on the host start no new engines until root [fixes the file](/docs/third-party/claude-desktop/ssh-troubleshooting#claude-code-fails-to-start-because-of-the-settings-file-on-the-host). Until then, each remote server keeps applying the limit that it already read, or only the 30 days if it read none.

If SSH logins start in a container, write the file in that container's own `/etc`.

To turn the limit off, run `rm -f /etc/claude-desktop-ssh/settings.json` as root on the host.

### Confirm the time limit

Connect once from Claude Desktop and wait a minute. Then run this command as the SSH user in a terminal on the host:

```bash theme={null}
for log in ~/.claude/remote/run/*/remote-server.log; do echo "$log"; grep '\[Server\].*claude-desktop-ssh/settings.json' "$log" | tail -n 1; done
```

For each device that has connected, the command prints the last line that the device's remote server logged about the file. Ignore a line from before you wrote the file.

* **`sets an unattended limit of 60 minutes`**: the limit is in force for that device.
* **`nobody has used this helper`**: the limit ended that remote server. After a reconnection, look for this line in `remote-server.log.old`.
* **`can't be used`**: [fix the settings file](/docs/third-party/claude-desktop/ssh-troubleshooting#claude-code-fails-to-start-because-of-the-settings-file-on-the-host).
* **`No unattended limit is set`**: check that the file exists and has an `unattendedLimitMinutes` key, spelled exactly.
* **No line**: that remote server comes from a Claude Desktop version earlier than 6.6395.0 and ignores the file. After the device updates, the old server keeps running until Claude Desktop replaces it at a later connection, or until you [end it](https://code.claude.com/docs/en/desktop-ssh-admin#files-and-processes-on-the-remote-machine).

### When the count toward the time limit starts

The count starts when the host notices that no Claude Desktop is connected to the remote server. After a closed lid or a lost network, that takes about 5 to 16 minutes with the SSH server's default settings.

The count doesn't run while Claude Desktop is connected, even with no one at the device. Each reconnection, such as when the device wakes, starts the count over. A turn that the engine starts by itself, such as a `/loop` task, doesn't pause or restart the count, and ends with the engine if it still runs at the limit.

### What users see on a host with a time limit

A session starts with a line such as "This host stops Claude Code after 1 hour when no one is connected."

If the limit ends a running turn, the user sees `Claude Code on <host> stopped before finishing`. The turn is lost, with its shell commands and background tasks, and the conversation is kept. To continue, the user selects **Try again** or sends a message.

### Work that starts on the host with no one at the device

While Claude Desktop is connected, it can start new work on the host with no one at the device, for example:

* **Automatic messages**: a message that no person sent, such as one from another session, can start an engine again.
* **Waiting messages**: a message that was still waiting to be sent goes out at the next launch or reconnection.
* **Interrupted turns**: Claude Desktop can [continue a turn by itself](#turns-that-claude-desktop-continues-by-itself), in the session's permission mode. If Claude Desktop knows that the time limit ended the turn, it waits for the user instead.

The time limit ends this work too, once no one has been connected for that long again.