# Prepare hosts for SSH remote sessions
Source: https://claude.com/docs/third-party/claude-desktop/ssh-hosts

Check that a host meets the requirements for SSH remote sessions, and preinstall the programs where home directories can't run them

For an [SSH remote session](/docs/third-party/claude-desktop/ssh-remote-sessions), Claude Desktop runs a remote server and the [Claude Code engine](/docs/third-party/claude-desktop/ssh-remote-sessions#how-a-remote-session-works) on the host. Check each host before users connect to it.

## Host requirements

Each host needs the following:

* **Operating system**: Linux or macOS on x86_64 or arm64, or Windows on x64 or arm64. Claude Code's [system requirements](https://code.claude.com/docs/en/setup#system-requirements) also apply.
* **C library on Linux**: glibc 2.17 or later, or [musl](https://code.claude.com/docs/en/setup#alpine-linux-and-musl-based-distributions). To check, run `ldd --version` on the host.
* **Shell**: a POSIX shell, or PowerShell on Windows.
* **Git**: `git` on the path, for git features.
* **Home directory**: about 1 GB of disk space that the SSH user can write to and run programs from. A `noexec` mount doesn't work unless you [preinstall the programs](#preinstall-the-remote-server-and-claude-code-on-ssh-hosts) on a Linux host.
* **Memory**: with Claude Desktop 18.57950.2 or later, a stack limit of at least 540 KB on Linux and macOS. For Linux, also see [Hosts with memory limits](#hosts-with-memory-limits).

On a macOS host that users reach through Remote Login, keep projects out of Desktop, Documents, and Downloads. macOS closes those folders to SSH sessions unless the host's administrator [gives all remote users full disk access](https://support.apple.com/guide/mac-help/mchlp1066).

With Claude Desktop 19.28495.1 or later and Claude Code 2.1.345 or later, on a Linux host or in WSL, Claude Code can write to its own `/proc/self/mem` as it starts, to clear the inference credential from its environment. Some endpoint security tools report that write. If a tool refuses the write, the session still starts.

### SSH server

Set up the host's SSH server as follows:

* **SFTP**: turn on the SFTP subsystem. If you can't on a Linux or macOS host, see [Hosts without SFTP](#hosts-without-sftp).
* **Sessions per connection**: if devices use the [built-in SSH client](/docs/third-party/claude-desktop/ssh-clients#choose-the-ssh-client), allow several sessions on one connection. If `sshd_config` sets `MaxSessions 1`, raise the limit, for example to OpenSSH's default of 10, or [use the OpenSSH client](#hosts-that-allow-one-session-per-connection).
* **Key exchange**: offer `ecdh-sha2-nistp521` on the host and on any jump host. To check, run `ssh -S none -o KexAlgorithms=ecdh-sha2-nistp521 <host>` in a terminal on a device, with the name of the host or the jump host, and with `-p <port>` if its port isn't 22. If you see `no matching key exchange method found`, add `ecdh-sha2-nistp521` to the server's `KexAlgorithms` setting and reload the SSH server. Claude Desktop refuses to connect to most servers that offer only `diffie-hellman-*` key exchanges.
* **Forwarding**: the server doesn't need to allow TCP, Unix socket, agent, or X11 forwarding. A `ProxyJump` host must allow TCP forwarding to the SSH port of the session's host.
* **Windows hosts**: use Microsoft's OpenSSH Server. With other SSH servers, the engine doesn't survive a dropped connection.

### Sandbox packages

If your policy has a [sandbox](/docs/third-party/claude-desktop/ssh-policy#sandbox-status-on-the-remote-host), or the host's managed settings [turn one on](/docs/third-party/claude-desktop/ssh-policy#sandbox-from-the-host%E2%80%99s-managed-settings), [install `bubblewrap` and `socat`](https://code.claude.com/docs/en/sandbox-setup#set-up-linux-and-wsl2) on Linux hosts. If either is missing, Claude Code's sandbox can't start, and shell commands run outside it unless a setting [requires the sandbox](/docs/third-party/claude-desktop/ssh-troubleshooting#a-required-sandbox-isn%E2%80%99t-available).

[Check the host](/docs/third-party/claude-desktop/code-sandbox#user-namespaces) before you install them. If the host doesn't allow user namespaces, or maps your users' logins to a confined SELinux user, installing both can make every sandboxed shell command fail.

### Network access

The host must reach your inference endpoint and, if configured, your OTLP collector. Unless you disabled telemetry, the engine on the host also reports to the [same Anthropic hosts](/docs/third-party/claude-desktop/telemetry) as a local Code session. Blocking those Anthropic hosts doesn't affect the session.

Allow `downloads.claude.ai` according to the installer that your devices use:

* **Regular installer**: devices must reach the address. The host downloads the Claude Code engine from it when it can. Otherwise, the device downloads the engine and uploads it to the host.
* **[Offline installer](/docs/third-party/claude-desktop/offline-installation#ssh-remote-sessions-with-the-offline-installer)**: devices don't need the address for Linux x64 and arm64 hosts, but still need it for other hosts.

### Files on the host

Claude Desktop and the Claude Code engine write the following into the SSH user's home directory on the host.

| Path on the host | Contents |
| - | - |
| `~/.claude/remote/srv/<version>/` | The remote server |
| `~/.claude/remote/ccd-cli/` | The Claude Code engine |
| `~/.claude/remote/run/<id>/` | The server's socket, token, and log |
| `~/.claude/remote/plugins/<id>/` | Plugins synced from the device |
| `~/.claude/remote/session-folders/` | The remote server's record of the folders that sessions have worked in |
| `~/.claude/uploads/<session-id>/` | Files the user attached to a message. Not removed when the session ends |
| `~/.ccd/t/` | Claude Code's temporary files, such as pasted images and background task output, on a Linux or macOS host where Claude Code can't use its own folder in the host's temporary directory. A restart of the host doesn't clear this folder |
| `~/.cache/claude-cli-nodejs/` on a Linux host, `~/Library/Caches/claude-cli-nodejs/` on a macOS host, `%LOCALAPPDATA%\claude-cli-nodejs\Cache\` on a Windows host | Claude Code's MCP server logs |
| `~/.claude/` and `~/.claude.json` | Claude Code's own data, including session transcripts. See [Data storage](/docs/third-party/claude-desktop/data-storage) |

Claude Code and the programs that it starts, such as MCP servers, can write elsewhere in the home directory too.

## Hosts with restrictions

If a host logs or restricts SFTP, or restricts SSH sessions or memory, check what changes for remote sessions on that host.

### Hosts without SFTP

A remote session can start on a Linux or macOS host where SFTP is turned off or doesn't work. The session needs at least the following, or [setup fails](/docs/third-party/claude-desktop/ssh-troubleshooting#setup-on-the-host-fails-after-ssh-connects):

* **On the device**: Claude Desktop 3.1623.0 or later, connecting with [the OpenSSH client](/docs/third-party/claude-desktop/ssh-clients#choose-the-ssh-client). The built-in client needs SFTP.
* **On the host**: a POSIX shell with `sh` and the standard Unix tools, a Base64 decoder (`base64` or `openssl`), and a SHA-256 tool (`sha256sum`, `shasum`, or `openssl`).

These features are off without SFTP:

* Image and document previews
* File attachments
* The Changes pane
* Plugins that Claude Desktop copies from the device
* [File downloads](/docs/third-party/claude-desktop/ssh-access#file-downloads-from-the-remote-host), except text files up to 1 MiB. The download option is missing, or fails with `Couldn't download <name>`

With Claude Desktop 4.23118.0 or later, some connections from Windows devices don't use the host's SFTP service for these features. On those connections, the features can keep working for up to seven days after SFTP is turned off or stops working, or longer on a connection that stays open.

> [accordion] Restore the features that need SFTP
>
> The user sees a notice such as "Image and document previews, file attachments, the Changes pane, and your computer's plugins are off." Match the notice's second sentence:
>
> * **"turn on SFTP"**: enable `Subsystem sftp` in the server's `sshd_config`, and reload the SSH server.
> * **"see why SFTP doesn't start"**: in a terminal on the device, run `sftp` with the same host to see what stops it, then fix that on the host.
> * **"let SFTP reach your home folder"**: set up the SSH server so that SFTP sees the home directory at the same path as the login shell does.
> * **"refused the second sign-in"**: the host refused the sign-in for file transfer, for example because the user entered the same one-time code twice. If this happens each time, use a sign-in method that needs no prompt, such as a key held by the SSH agent.
>
> Then have the user quit and reopen Claude Desktop and start a new session.

### Hosts that log or limit SFTP

To record which files a remote session reads or writes, audit file access on the host itself, for example with `auditd` on Linux. The host's SFTP log doesn't show every file, and options on the `Subsystem sftp` line in the host's `sshd_config`, such as `-R` for read-only access, don't limit all of a session's file access:

* **Claude Code**: Claude Code reads and edits files on the host directly.
* **Claude Desktop**: the app can list and read files on the host without the host's SFTP service.
* **Claude Desktop 4.23118.0 or later on Windows devices**: if the device connects with its OpenSSH client and the login asks for a one-time code or a PIN, the app can also transfer files, such as attachments, without the host's SFTP service.

If a Windows device connects with the app's [built-in SSH client](/docs/third-party/claude-desktop/ssh-windows#prepare-windows-devices-for-the-openssh-client) instead, those transfers go through the SFTP service. The built-in client supports [less of the user's SSH configuration](/docs/third-party/claude-desktop/ssh-clients#ssh-configuration-on-the-device).

### Hosts that allow one session per connection

If a host's `sshd_config` sets `MaxSessions 1`, devices can connect only with their OpenSSH client. macOS and Linux devices use that client by default, and need Claude Desktop 3.1623.0 or later. On Windows devices, [use the OpenSSH client for every host](/docs/third-party/claude-desktop/ssh-windows#prepare-windows-devices-for-the-openssh-client).

* **More sign-ins**: a device signs in at least twice each time it connects or reconnects. Expect at least one more sign-in for each terminal tab, and for each session in which the user runs commands that start with `!`.
* **One-time codes**: if the host asks for a one-time code, users get a prompt at each sign-in for a connection or a terminal tab. Commands that start with `!` fail on that host, so have users run commands in a terminal tab.
* **`no more sessions` in the SSH server's log**: this line appears when a macOS or Linux device detects the limit, and can recur. You don't need to act on it.

### Hosts with memory limits

With Claude Desktop 18.57950.2 or later, Claude Code may fail to start on a Linux host where `vm.overcommit_memory` is `2`, or at some `ulimit -d` values under 7 GB.

Where `vm.overcommit_memory` is `2`, Claude Desktop sets `BUN_JSC_structureHeapSizeInKB=524288` so that Claude Code reserves less memory. A [launcher](/docs/third-party/claude-desktop/code-launcher) on that host must pass the variable on. If the launcher runs its own copy of Claude Code or locates Claude Code itself, set the variable in the launcher before you update that copy.

## Preinstall the remote server and Claude Code on SSH hosts

By default, Claude Desktop runs the [remote server](/docs/third-party/claude-desktop/ssh-remote-sessions#how-a-remote-session-works) and Claude Code from each SSH user's home directory. Preinstall them if your hosts don't run programs from there, for example under a `noexec` mount or an application allowlist, or if your policy has root install programs.

With `sshHostProgramsPreinstalled` set to `true`, Claude Desktop uploads neither program and runs both from `/usr/libexec/claude-desktop-ssh`, a folder on the host that root owns. The key requires Claude Desktop 6.6395.0 or later (6.6395.1 or later on a Mac).

Plan for these effects before you turn the key on:

* **Refused hosts**: Claude Desktop refuses hosts that aren't Linux, and Linux hosts that have no version that it accepts. A remote server that already runs on a refused host keeps running, with the work under it, and a device with the key on can't connect to it.
* **Versions**: Claude Desktop 19.39161.1 or later also [accepts older copies](#install-new-versions-before-devices-update). Earlier versions need exactly one version of each program. Claude Desktop starts Claude Code with its background updates turned off.
* **Home directories**: the home directory must still be writable. It holds the remote server's [socket, token, and log](#files-on-the-host), uploaded files, and synced plugins with their programs. A `noexec` mount or an allowlist can stop the plugins' programs from running.
* **Saved sessions on Amazon Bedrock**: users can't [resume a session that is saved on the host](/docs/third-party/claude-desktop/ssh-bedrock#resume-a-session-that-is-saved-on-the-host) with `/resume`.
* **Other code on the host**: the key doesn't restrict other code that runs under the SSH user's account, so it isn't a security boundary against that account.

### Install the remote server and Claude Code on a host

Download the programs on a Linux machine that has `curl`, `gpg`, `zstd`, and `jq` and can reach `downloads.claude.ai`. The hosts don't need to reach that address.

**1. Find the two versions**

In the [Claude Desktop release notes](/docs/cowork/changelog), find the release that your devices will run. Note its `Bundled Claude Code version` and its `SSH helper version`, which is the remote server's version.

**2. Download both programs**

To choose the builds, run `uname -m` and `ldd --version` on a host. Then fill in the two versions, and run these commands in a terminal on the Linux machine, in an empty folder:

```bash theme={null}
HELPER="<SSH helper version>"
HELPER_BUILD=linux-amd64   # linux-arm64 where uname -m prints aarch64; glibc and musl hosts take the same build
CODE="<Claude Code version>"
CODE_BUILD=linux-x64       # linux-arm64 on aarch64; linux-x64-musl or linux-arm64-musl where ldd --version names musl
curl -fsSL -o helper-manifest.json "https://downloads.claude.ai/claude-ssh-releases/$HELPER/manifest.json"
curl -fsSL -o claude-ssh.zst "https://downloads.claude.ai/claude-ssh-releases/$HELPER/$HELPER_BUILD/claude-ssh.zst"
zstd -d claude-ssh.zst -o server
curl -fsSLO "https://downloads.claude.ai/claude-code-releases/$CODE/manifest.json"
curl -fsSLO "https://downloads.claude.ai/claude-code-releases/$CODE/manifest.json.sig"
curl -fsSL -o claude "https://downloads.claude.ai/claude-code-releases/$CODE/$CODE_BUILD/claude"
```

**3. Check the downloads**

[Verify Anthropic's signature](https://code.claude.com/docs/en/setup#verify-the-manifest-signature) on Claude Code's `manifest.json`. Then compare all three files with the manifests, in the same folder:

```bash theme={null}
jq -r --arg b "$HELPER_BUILD" '.platforms[$b] | "\(.checksum)  claude-ssh.zst\n\(.binarySha256)  server"' helper-manifest.json | sha256sum -c
jq -r --arg b "$CODE_BUILD" '.platforms[$b] | "\(.checksum)  claude"' manifest.json | sha256sum -c
sha256sum server claude
```

The commands print `claude-ssh.zst: OK`, `server: OK`, and `claude: OK`, then the checksums of `server` and `claude`. Keep those two checksums. The remote server's manifest isn't signed, so its checksums show only that your copies match what `downloads.claude.ai` served.

**4. Install the files**

Copy `server` and `claude` to a folder on the host that only root can write. As root in that folder, set `HELPER` and `CODE` to the same two versions, and run these commands:

```bash theme={null}
P=/usr/libexec/claude-desktop-ssh
install -d -m 0755 -o root -g root "$P" "$P/srv" "$P/srv/${HELPER:?}" "$P/ccd-cli"
install -m 0755 -o root -g root server "$P/srv/${HELPER:?}/server"
install -m 0755 -o root -g root claude "$P/ccd-cli/${CODE:?}"
```

If the host has an application allowlist, add both installed files to it.

**5. Check the result**

Sign in to the host as one of your SSH users, start `sh`, set `HELPER` and `CODE` again, and run these commands:

```bash theme={null}
P=/usr/libexec/claude-desktop-ssh
stat -c '%U:%G %a %n' / /usr /usr/libexec "$P" "$P/srv" "$P/srv/${HELPER:?}" "$P/srv/${HELPER:?}/server" "$P/ccd-cli" "$P/ccd-cli/${CODE:?}"
sha256sum "$P/srv/${HELPER:?}/server" "$P/ccd-cli/${CODE:?}"
```

Check the output. If a line differs from the following, run neither file. [Correct the file or folder](#correct-a-wrong-file-or-folder), and then start this step again.

* Every `stat` line starts with `root:root` and shows mode `755` or `555`. A stricter mode on `/`, `/usr`, or `/usr/libexec` is fine as long as SSH users can enter the folder.
* The two checksums equal the ones that you kept.

Once every line matches, run both programs in the same terminal:

```bash theme={null}
"${P:?}/srv/${HELPER:?}/server" --version
"${P:?}/ccd-cli/${CODE:?}" --version
```

Each command prints the version that you set in `HELPER` or `CODE`.

#### Conditions for the installed files

Check these conditions for `/usr/libexec/claude-desktop-ssh` yourself, because Claude Desktop doesn't find every fault. If one isn't met, users can get the card [Ask your admin to check Claude's installation](/docs/third-party/claude-desktop/ssh-troubleshooting#ask-your-admin-to-check-claude%E2%80%99s-installation).

* **Owner and mode**: root owns both files and every parent folder, and no group or other account can write to any of them. SSH users can enter the folders, and can read and run both files.
* **Kind of file**: both are regular files with no setuid bit, setgid bit, or file capabilities. Neither the folder nor anything inside it is a symbolic link.
* **Name**: the remote server sits in a folder named for its version, and the Claude Code file is named for its version.
* **File system**: the folder is on the machine's own disk or in the container's image, not on a network share. Where SSH logins start in a container, install the files in that container's image.

Keep both files exactly as you downloaded them, and turn off any packaging step that strips or rewrites programs.

On every host, let SSH users run `/bin/sh`, and `stat` and `readlink` from `/usr/bin` or `/bin`. That `stat` must accept the `-c` option, as the one in GNU coreutils does.

> [accordion] Correct a wrong file or folder
>
> To correct a wrong owner, mode, or checksum, work as root in a terminal on the host:
>
> * **A file**: delete the file and repeat **Install the files**. After `chown` or `chmod` alone, another account that opened the file for writing while the owner or mode was wrong can still change the file's contents.
> * **`/usr/libexec/claude-desktop-ssh` or a folder inside it**: note the versions that the folder holds, delete the folder, and install each of those versions again.
> * **A folder above `/usr/libexec/claude-desktop-ssh`**: if root doesn't own the folder, or another account can write to it, treat the host as compromised.
>
> After you replace a file or folder:
>
> 1. Repeat **Check the result**.
> 2. [List what still runs from the folder](#remove-old-versions).
> 3. As root, end each program whose line ends in `(deleted)`, for example with `kill`. This also ends the work that runs under that program. Leave the other programs running.

### Turn on sshHostProgramsPreinstalled

Deliver the key through device management, starting with one pilot device. Claude Desktop ignores the key in the local configuration, a [bootstrap server](/docs/third-party/claude-desktop/bootstrap)'s response, and the Enterprise Admin Console.

> [!WARNING]
>
> Turning the key on or off interrupts running work, and Claude Desktop can apply the key without a restart. Deliver the change when no work runs on the hosts, overnight runs included, and tell users first.
>
> The first time a device with the key on connects to a prepared host, Claude Desktop ends the remote server that it started from the home directory, and the work under that server. A turn in progress is cut off, and users can resume the conversation afterward.

**1. Prepare the device and its hosts**

Check that the device runs [a version that supports the key](#preinstall-the-remote-server-and-claude-code-on-ssh-hosts), because a version that doesn't recognize the key [can turn off other settings](/docs/third-party/claude-desktop/mdm#keys-that-an-earlier-version-does-not-recognize). Then [decide whether to hold the device's updates](#install-new-versions-before-devices-update), and install the programs for its version on the hosts.

**2. Set the key**

Set `sshHostProgramsPreinstalled` to `true` in the [machine-level profile or policy](/docs/third-party/claude-desktop/mdm#4-deploy-the-configuration), together with your other Claude Desktop keys. A profile or policy that sets only this key leaves the local configuration in force, but [changes other behaviors on the device](/docs/third-party/claude-desktop/mdm#what-a-profile-or-policy-changes-on-a-device).

* **Windows devices**: write a `REG_DWORD` of `1`. Move any keys in user policy (`HKCU`) to machine policy (`HKLM`) first, because a value in machine policy makes Claude Desktop ignore user policy entirely.
* **Linux devices**: if the configuration file is a JSON export, [use the nested keys](#linux-devices-with-an-exported-file).
* **Hosts with a [corporate launcher](/docs/third-party/claude-desktop/code-launcher) in `processWrapper`**: these hosts need both programs too. Set `claudeCodeProcessWrapperEnabled` to `true` in the same profile or policy, and in your bootstrap response or the Enterprise Admin Console if you use one. Otherwise, new sessions can [start without the launcher](/docs/third-party/claude-desktop/code-launcher#devices-that-skip-the-corporate-launcher).

**3. Confirm that the key is on**

Have the user quit and reopen Claude Desktop and connect to a host. With the key on, `ssh.log` in the device's [logs directory](/docs/third-party/claude-desktop/data-storage#where-data-lives) contains `two programs preinstalled on SSH hosts`.

Look for that line on each device, not only on the pilot device. If Claude Desktop can't read a device's policy, it can upload both programs to home directories as it does without the key.

> [accordion] Linux devices with an exported file
>
> If `/etc/claude-desktop/managed-settings.json` is a [JSON export](/docs/third-party/claude-desktop/configuration-format#the-linux-configuration-file) from the in-app configuration window, it has a `$schemaVersion` key. Add each of these keys yourself at its nested place, inside the existing object if the file has one:
>
> * `codeSurface.sshHostProgramsPreinstalled`
> * `autoUpdate.disabled`, for `disableAutoUpdates`
> * `workspace.claudeCodeProcessWrapperEnabled`, for hosts with a launcher
>
> A key at the top level of an export makes Claude Desktop ignore every nested setting, the connection included.

> [accordion] Turn the key off
>
> Set the key to `false`, and have users quit and reopen Claude Desktop. Claude Desktop then puts both programs in home directories again, so it can't use hosts that don't run programs from there. If you held updates only for this key, release them.

### Install new versions before devices update

With Claude Desktop 19.39161.1 or later, you can leave device updates on if you [install each release's programs](#install-the-remote-server-and-claude-code-on-a-host) on every host soon after the release. Don't skip a release, because a few releases together can put a host's copy of Claude Code too far behind the device's own. Install the programs beside the old versions, because devices that haven't updated yet still need those.

Where a host lacks a device's own version of a program, Claude Desktop runs the newest older one that it accepts:

* **Claude Code**: a version whose last number is up to ten below the device's own, but nothing before 2.1.347. Claude Desktop 20.3155.0 through 20.12914.0 accept a wider range, 2.1.347 through 2.1.358. Plan for ten in later releases
* **The remote server**: one that shipped with a Claude Code version in that range

A host needs an accepted version of both programs. Without it, the device can't connect to the host or reach work that already runs on it.

> [!WARNING]
>
> Until you install the new programs, a host can lack fixes that your devices already have, security fixes included. A release with an urgent fix can stop accepting older copies, so install that release's programs at once.

#### Hold device updates

Hold updates if your hosts must run the same versions as your devices, or if devices run a version earlier than 19.39161.1. If a device updates before a host has programs that the new release accepts, the device can't connect to that host or reach work that already runs on it. You can't install a release's programs ahead of the release.

To hold updates, set [`disableAutoUpdates`](/docs/third-party/claude-desktop/configuration#disableautoupdates) to `true` and [distribute new releases yourself](/docs/third-party/claude-desktop/updates#disable-auto-update). Claude Desktop then fetches no updates, security fixes included, until you distribute them.

* Put every other [app-behavior key](/docs/third-party/claude-desktop/mdm#update-keys-and-managed-precedence) that your devices use, such as a proxy key or `claudeCodeProcessWrapperEnabled`, in the same profile or policy.
* If you use a bootstrap server or the Enterprise Admin Console, set `disableAutoUpdates` there too.
* Have each user restart Claude Desktop once after the hold arrives, because an update that is already downloaded can still install. Prepare the hosts for the version that then runs.
* On Linux devices, also [hold updates from apt](/docs/third-party/claude-desktop/telemetry#auto-updates). For the Microsoft Store package, hold updates in the Store.

For each new release:

1. [Install and check its two programs](#install-the-remote-server-and-claude-code-on-a-host) on every host, beside the old versions.
2. Update one pilot device for each operating system, and have each pilot user start a session on each kind of host.
3. Update the other devices.

### Remove old versions

Keep old versions in `/usr/libexec/claude-desktop-ssh` until every device has updated and nothing runs from the old files. To list what still runs from the folder, run this command as root on the host:

```bash theme={null}
ls -l /proc/[0-9]*/exe 2>/dev/null | grep /usr/libexec/claude-desktop-ssh/
```

Claude Desktop doesn't remove the copies that it put in `~/.claude/remote/srv/` and `~/.claude/remote/ccd-cli/` before you turned on `sshHostProgramsPreinstalled`. To remove them, wait until every device that connects to the host has the key on and no work still runs from the copies. Then have each SSH user remove their own copies. Don't delete them as root.