# MCP servers, skills, and hooks in SSH remote sessions
Source: https://claude.com/docs/third-party/claude-desktop/ssh-plugins

See whether an MCP server or hook runs on the device or the SSH host, give a host's users skills, and keep plugin hooks off a host

In an [SSH remote session](/docs/third-party/claude-desktop/ssh-remote-sessions), the [Claude Code engine](/docs/third-party/claude-desktop/ssh-remote-sessions#how-a-remote-session-works) runs on the host. That changes where MCP servers and hooks run, and which of their files and secrets reach the host.

## Where MCP servers run in a remote session

An MCP server runs on the device or on the host, depending on how it was added.

| How the server was added | Where it runs or is reached from |
| - | - |
| As a [managed MCP server](/docs/third-party/claude-desktop/managed-mcp-servers), or in a plugin in the [`org-plugins` directory](/docs/third-party/claude-desktop/organization-plugins) | Device |
| In any other plugin that Claude Desktop copies to the host | Host |
| By a user, as a local server under **Settings > Developer** | Host |
| In Claude Code's own configuration on the host, such as the SSH user's `~/.claude.json` or a project's `.mcp.json` | Host |

[`isLocalDevMcpEnabled`](/docs/third-party/claude-desktop/configuration#islocaldevmcpenabled), `managedMcpServers`, `allowedPluginMcpServers`, and `deniedPluginMcpServers` decide which of these servers load, [as they do for a local Code session](/docs/third-party/claude-desktop/code-keys#applied-as-managed-policy).

For a server that a user adds under **Settings > Developer**, check the following:

* **Secrets**: a secret in an argument or in an `MCP_` variable reaches the host. Claude Desktop sends the server's command, its arguments, and only those of its environment variables whose names start with `MCP_` or are one of a few fixed logging and runtime names, such as `DEBUG` and `NODE_ENV`.
* **Paths**: on a Linux or macOS host, Claude Desktop leaves out a server whose command is a path under a macOS or Windows folder, such as `/Applications/` or `C:\`.

### Move a managed server to the host

A managed local (stdio) server runs on the device, so its tools read and write the device's files. If only Code sessions use the server and it has to work on the host's files, deliver it in a plugin from one of your [plugin marketplaces](/docs/third-party/claude-desktop/plugin-marketplaces) instead of in `managedMcpServers`.

The move has these requirements:

* The host has [SFTP](/docs/third-party/claude-desktop/ssh-hosts#hosts-without-sftp), which Claude Desktop needs to copy the plugin.
* The server's command works on both the host and the device, where local Code sessions start it.
* `isLocalDevMcpEnabled` is `true` and `allowedPluginMcpServers` is unset. Otherwise, the session [can refuse a plugin's local servers](/docs/third-party/claude-desktop/extensions#restrict-mcp-servers).

Before you move a server, review what changes:

* **Secrets**: a secret in the plugin's `.mcp.json` file reaches every device that installs the plugin and every host where a user starts a remote session. A secret in the plugin's [`hooks` directory](#plugin-hooks-on-the-remote-host) can reach the same devices and hosts.
* **The last managed server**: if you remove your last server from `managedMcpServers`, Code sessions again load the MCP servers that users define in Claude Code's own configuration.
* **Tool policy**: `toolPolicy` doesn't move with the server. To keep it, see [Set tool permissions for a plugin server](/docs/third-party/claude-desktop/plugin-mcp-servers#set-tool-permissions-for-a-plugin-server).
* **Users**: with `installationPreference` set to `"required"`, users can't turn off the plugin in the app, but they can in their own Claude Code settings.

> [accordion] If the server doesn't load on the host
>
> Any of these can keep the server out:
>
> * A [`managed-mcp.json`](https://code.claude.com/docs/en/managed-mcp) file on the host
> * `disableSideloadFlags`, `allowedMcpServers`, or `deniedMcpServers` in the host's Claude Code managed settings
> * A setup in which your organization starts Claude Code on the host itself
>
> Don't copy a managed server into Claude Code's own configuration on the host instead. The session never loads a server there that has a managed server's name, and shows no message about it.

## Skills for every user of a host

To give every user of a Linux host the same skills, put each skill at `/etc/claude-code/.claude/skills/<skill-name>/SKILL.md` on the host, not on devices. See [Deploy skills for all users](https://code.claude.com/docs/en/desktop#deploy-skills-for-all-users).

## Plugin hooks on the remote host

Claude Desktop copies a plugin's `hooks` directory to the host with the rest of the plugin, including for plugins that users add themselves. The plugin's [hooks](https://code.claude.com/docs/en/hooks), meaning those in that directory, then run on the host. Requires Claude Desktop 7.37095.0 or later, with macOS or Linux on both the device and the host. In Claude Desktop 20.3155.0 or later, the hooks that the plugin's manifest declares also go to the host and run there.

Copying hooks is on by default for deployments on Amazon Bedrock, Amazon Bedrock Mantle, Claude Platform on AWS, Claude Models on Google Cloud (Anthropic managed), Google Cloud's Agent Platform, Microsoft Foundry, or an [LLM gateway](/docs/third-party/claude-desktop/gateway). That includes a [Claude apps gateway](https://code.claude.com/docs/en/claude-apps-gateway) that serves Code sessions no `code` settings, for example because its policies use [`cli`](https://code.claude.com/docs/en/claude-apps-gateway-config#choose-cli-or-code).

> [!WARNING]
>
> Hooks run as the SSH user, outside the [sandbox](/docs/third-party/claude-desktop/ssh-policy#sandbox-status-on-the-remote-host), on each host that the user connects to, and nobody is asked first. As on a device, a hook can approve Claude's tool calls, so that the user isn't asked. Deny rules in the host's managed settings still hold for Claude's calls, but not for what a hook itself does.

### Keep plugin hooks off a host

To keep the hooks of copied plugins from running on your hosts, use [Claude Code managed settings](https://code.claude.com/docs/en/managed-settings#where-each-mechanism-stores-the-policy), deployed as a file or an OS policy. Don't count on the deployment, the plugin, or a launcher to keep hooks off. A Claude apps gateway's `cli` settings don't reach these sessions on a Claude Desktop that gets its configuration from the gateway.

Set one of these keys to `true`. For a host where no hook from any part of a copied plugin may run, set the key on the host.

| Key and where to set it | Effect on copied plugins | Effect on other hooks |
| - | - | - |
| [`allowManagedHooksOnly`](https://code.claude.com/docs/en/settings-reference#allowmanagedhooksonly) or [`disableAllHooks`](https://code.claude.com/docs/en/settings-reference#disableallhooks) on each device | Claude Desktop copies no `hooks` directory to any host | Plugins' and users' hooks also stop in [sessions in the Claude tab and local Code sessions](/docs/third-party/claude-desktop/hooks#turn-off-user-hooks). `allowManagedHooksOnly` exempts plugins that the managed settings themselves turn on |
| `allowManagedHooksOnly` or `disableAllHooks` on the host | Their hooks don't run. The plugins still load, with their MCP servers and skills | Hooks that users set up on the host, such as [alert hooks](/docs/third-party/claude-desktop/ssh-disconnects#alert-the-user-with-hooks-on-the-host), also stop, as do the hooks of plugins that they installed there |
| [`disableSideloadFlags`](https://code.claude.com/docs/en/settings-reference#disablesideloadflags) on the host | Sessions load no plugin from the device, and show `Managed settings on <host> block desktop skills and plugins.` Before Claude Desktop 19.9903.0, the message starts `Desktop skills and plugins are off in this session.` | Hooks that are set up on the host keep running |

Before you deploy a key, check the following:

* **Managed hooks**: `disableAllHooks` also stops the hooks in the managed settings of the device or host where you set it.
* **Your Claude Desktop policy**: new managed settings can replace Claude Desktop's policy, including the sandbox, so follow [Add a key to Claude Code managed settings](/docs/third-party/claude-desktop/code-managed-settings).
* **Running sessions**: a change to one of these keys on a device, or to `disableSideloadFlags` on a host, applies only to sessions that start after it. To stop the hooks of a session that is already running, [end its engine on the host](/docs/third-party/claude-desktop/ssh-disconnects#when-an-idle-engine-ends).

> [!WARNING]
>
> If you rely on a key such as `pluginConfigs`, `blockedMarketplaces`, or `disableSideloadFlags` on devices to keep all plugin hooks off SSH hosts, set `allowManagedHooksOnly` or `disableAllHooks` before devices update to Claude Desktop 19.56994.0 or later. In earlier versions, such a key stops Claude Desktop from copying any plugin's hooks. From 19.56994.0, Claude Desktop can copy the hooks that Claude Code runs on the device, even with such a key set.

### When plugin hooks stay on the device

A plugin runs on the host without its hooks in cases such as these:

* The device gets its configuration from the [Enterprise Admin Console](/docs/third-party/claude-desktop/admin-console).
* The inference provider is the [Claude API](/docs/third-party/claude-desktop/claude-api), or Code sessions get [`code` (not `cli`) settings from a Claude apps gateway](https://code.claude.com/docs/en/claude-apps-gateway-config#apply-code-settings-in-the-code-tab).
* The device's Claude Code managed settings keep Claude Code from running the plugin's hooks on the device, for example with `allowManagedHooksOnly` or a [`strictKnownMarketplaces`](https://code.claude.com/docs/en/settings-reference#strictknownmarketplaces) list that doesn't allow the plugin's marketplace.
* The plugin has a [mod](/docs/third-party/claude-desktop/code-mods#claude-code-mods). Claude Desktop leaves out the whole `hooks` directory, so the mod doesn't run on the host either.
* The plugin declares `userConfig` options or dependencies, or comes from a marketplace that the user added from a folder or file on the device.

The session then shows a message such as one of these, in some cases only the first time on a host:

* `A plugin from your organization runs without its hooks on <host>`, followed by the reason
* `A plugin from your organization has hooks that can’t be sent over SSH, so it runs without them on <host>.`

Don't take a missing message to mean that the hooks run. For example, the session shows none where `allowManagedHooksOnly` or `disableAllHooks` on the device stops plugin hooks in local sessions too.

A plugin isn't copied at all in cases such as these:

* The plugin's manifest declares hooks, and either the plugin's hooks [stay on the device](#when-plugin-hooks-stay-on-the-device) or the device runs a version before Claude Desktop 20.3155.0.
* Only the device's Claude Code managed settings install the plugin and turn it on.
* The session starts through a [launcher](/docs/third-party/claude-desktop/code-launcher) on the host that locates Claude Code itself and that the host's managed settings don't name. With a launcher that those settings name, hooks are copied.

### Limits of plugin hooks on a host

A plugin's hooks aren't guaranteed to run on a host, and [some sessions start without them](#when-plugin-hooks-stay-on-the-device). Check these limits before you rely on hooks, or on your policy, in remote sessions:

* **A hook that can't start on the host**: by default, the action goes ahead. To stop it instead, see [Block the action when a hook fails](https://code.claude.com/docs/en/hooks#block-the-action-when-a-hook-fails). For a `PreToolUse` hook, the session shows this message, the first time only: `A hook of the "<plugin>" plugin gave no usable answer, so it didn't check this action.`
* **Policy that only devices have**: Claude Code on the host doesn't read the device's Claude Code managed settings. A [policy mod](https://code.claude.com/docs/en/plugins/mods/admin#enforce-a-policy-with-a-mod-of-your-own) that those settings install isn't copied, so copied hooks run without it. Install it through each host's managed settings too.
* **Policy on files and network**: `allowedWorkspaceFolders`, `blockReadsOutsideWorkingDirectories`, `allowedEgressHosts`, and permission rules don't apply to a command that a hook runs.
* **Marketplace lists on a host**: `strictKnownMarketplaces` and `blockedMarketplaces` in the host's managed settings don't stop a copied plugin's hooks. To stop them, set `disableSideloadFlags` there.
* **Environment variables**: hooks run with the host's environment. A variable that only the device sets, and that Claude Desktop doesn't send, is empty on the host. A hook that deletes or writes under the path in that variable can then delete or write other files.
* **A plugin that is turned off or removed on the device**: new sessions start without it, but running sessions can keep its hooks. To be sure that the hooks have stopped, [end the sessions' engines on the host](/docs/third-party/claude-desktop/ssh-disconnects#when-an-idle-engine-ends).
* **Files in the `hooks` directory**: files that a hook wrote there on the device, such as logs or state, are copied too, and whoever administers the host can read them. The copy stays on the host for at least 30 days after its last use, or permanently if no session starts there again.

  Have hooks write outside the plugin's directory, for example in [`${CLAUDE_PLUGIN_DATA}`](https://code.claude.com/docs/en/plugins/components#path-variables-and-persistent-data). Of the [settings that keep hooks off a host](#keep-plugin-hooks-off-a-host), count only on the device's settings to stop the copying.

## WorktreeCreate hooks on the remote host

When a user starts a remote session with **Worktree** turned on, Claude Desktop by default runs the host's [`WorktreeCreate` hook](https://code.claude.com/docs/en/hooks#worktreecreate), and the session works in the folder that the hook creates. If the hook fails, the session doesn't start. Requires Claude Desktop 18.57950.1 or later and a Linux host.

The hook runs as the SSH user, outside the [sandbox](/docs/third-party/claude-desktop/ssh-policy#sandbox-status-on-the-remote-host), so check the [hooks](https://code.claude.com/docs/en/hooks#configuration) on your hosts before devices update. To turn the hook off:

* **For every host**: add `EnterWorktree` to [`disabledBuiltinTools`](/docs/third-party/claude-desktop/configuration#disabledbuiltintools) in Claude Desktop's configuration.
* **For one host**: set `disableAllHooks` in the host's Claude Code managed settings. New managed settings can replace Claude Desktop's policy, including the sandbox, so follow [Add a key to Claude Code managed settings](/docs/third-party/claude-desktop/code-managed-settings).

Claude Desktop doesn't run the hook in cases such as these:

* The hook comes from the project's `.claude/settings.json`.
* The device gets its configuration from the [Enterprise Admin Console](/docs/third-party/claude-desktop/admin-console).
* The inference provider is the [Claude API](/docs/third-party/claude-desktop/claude-api), or Code sessions get [`code` settings from a Claude apps gateway](https://code.claude.com/docs/en/claude-apps-gateway-config#apply-code-settings-in-the-code-tab).

### WorktreeRemove hooks on the remote host

In Claude Desktop 19.28495.1 or later, when a user deletes a session that works in a folder the `WorktreeCreate` hook created, Claude Desktop also runs the host's `WorktreeRemove` hook, which can delete that folder. Claude Desktop doesn't run the `WorktreeRemove` hook if the folder is a Git worktree with uncommitted changes.

In Claude Desktop 19.39161.0 or later, on installs without the Enterprise Admin Console, a user can also run the `WorktreeRemove` hook for an archived session by clicking **Delete folder** and confirming.

If the folder isn't under Git, only the hook can protect unsaved work, so have the hook stop with an error when it finds unsaved work. Automatic deletion doesn't run the hook. The settings that turn off the `WorktreeCreate` hook also turn off the `WorktreeRemove` hook.

## Hooks in the header of a skill, command, or sub-agent

With Claude Desktop 19.9903.1 or later, in **Auto mode**, a hook in the header of a skill, slash command, or sub-agent (the `hooks` key of the file's frontmatter) doesn't approve a tool call. Such a hook can still deny or ask.

> [accordion] Keep an approval that you rely on
>
> 1. Check what the hook approves. After you move it, the hook runs in every session that loads it, not only after the skill or sub-agent starts.
> 2. If the hook also denies or asks, split it and move only the part that approves, because [some sessions](#when-plugin-hooks-stay-on-the-device) run a plugin without its `hooks` directory.
> 3. Move the hook to its plugin's `hooks` directory, within the [limits on plugin hooks](#plugin-hooks-on-the-remote-host), or to a [settings file on the host](/docs/third-party/claude-desktop/ssh-disconnects#alert-the-user-with-hooks-on-the-host). If you use managed settings, follow [Add a key to Claude Code managed settings](/docs/third-party/claude-desktop/code-managed-settings), because new managed settings can replace Claude Desktop's policy, including the sandbox.
> 4. Take the moved hook out of the header. Once the skill has started, a copy that stays in the header runs in place of the plugin's copy, and its approval doesn't count.