# Policy and sandbox in SSH remote sessions
Source: https://claude.com/docs/third-party/claude-desktop/ssh-policy

See which managed settings apply on an SSH host, check that the host runs your sandbox and policy, and refuse hosts without a sandbox

In an [SSH remote session](/docs/third-party/claude-desktop/ssh-remote-sessions), Claude Code runs on the host, so the host's operating system, packages, and settings affect how your policy applies.

## Managed configuration on the remote host

Most of the [policy that Claude Desktop applies to a local Code session](/docs/third-party/claude-desktop/code#how-configuration-propagates) applies on the remote host too. If the host has its own Claude Code managed settings, those [take precedence over that policy](/docs/third-party/claude-desktop/code#interaction-with-claude-code%E2%80%99s-own-managed-settings), as they do for local sessions.

These settings reach the host:

* **Telemetry**: `disableEssentialTelemetry` and `disableNonessentialTelemetry`.
* **OpenTelemetry export**: `otlpEndpoint`, `otlpProtocol`, `otlpHeaders`, `otlpResourceAttributes`, and `otlpContentCapture`, unless the collector's address is `localhost` on the device. Remote sessions use the same `service.name` as local Code sessions. An `otlpHeadersHelper` runs on the device at session start, and the remote session keeps those headers for its lifetime.
* **Tools and permission modes**: `disabledBuiltinTools`, `builtinToolPolicy`, `autoModeEnabled`, and `disableBypassPermissionsMode`.
* **Files and folders**: [`allowedWorkspaceFolders`](#workspace-folders-on-the-remote-host) and [`blockReadsOutsideWorkingDirectories`](#reads-outside-working-directories-on-the-remote-host), both evaluated on the host.
* **Network access**: `allowedEgressHosts`, as Claude Code managed settings. The network and filesystem sandbox that this key and `allowedWorkspaceFolders` produce needs Claude Code's [sandbox dependencies](https://code.claude.com/docs/en/sandbox-setup#set-up-linux-and-wsl2) on the host. Without them, commands run unsandboxed, unless you [refuse such sessions](#refuse-sessions-on-a-host-without-a-working-sandbox).
* **MCP servers**: `managedMcpServers`, as the Claude Code managed setting that keeps the session from loading MCP servers that users define in Claude Code's own configuration on the host. The managed servers themselves are [reached from the device](/docs/third-party/claude-desktop/ssh-plugins#where-mcp-servers-run-in-a-remote-session).
* **Plugins**: Claude Desktop copies plugins from your [allowed marketplaces](/docs/third-party/claude-desktop/extensions) to the host. It copies their `hooks` directories too, within the [limits on plugin hooks](/docs/third-party/claude-desktop/ssh-plugins#plugin-hooks-on-the-remote-host). For a hook that has to run on every host, see [Run a hook for every user](/docs/third-party/claude-desktop/hooks#run-a-hook-for-every-user).

### Workspace folders on the remote host

In [`allowedWorkspaceFolders`](/docs/third-party/claude-desktop/configuration#allowedworkspacefolders), list the folders that users work in on the host. Claude Desktop refuses to start a session in a directory outside every entry. On the host, `~` is the SSH user's home, and `%VAR%` entries are ignored.

Don't list the SSH user's home or a folder that contains it, such as `/home`. The home holds SSH keys and shell startup files, which Claude can read in a listed folder. Setting `mode` to `ro` on `~` doesn't keep Claude from changing them.

> [accordion] Folders that users reach through a symbolic link
>
> Claude Desktop leaves out some listed links, such as a link inside another listed folder, and refuses to start a session in a folder that only such a link allows. Check where the link leads before you list it or its target:
>
> * **An SSH user's home, or a folder that contains one**: don't list the link or its target. List the folders that users work in inside their homes, such as `~/projects`. Write each path from `~`, not from the link.
> * **A hidden folder in an SSH user's home, such as `~/.ssh`, or a folder inside one**: don't list the link or its target. Have users work in a folder that isn't hidden and isn't their home, and list that folder.
> * **Any other folder that you want users to work in**: list that folder instead of the link.

### Read-only folders on the remote host

When you set `mode` to `ro` on an [`allowedWorkspaceFolders`](/docs/third-party/claude-desktop/configuration#allowedworkspacefolders) entry, Claude Desktop gives Claude Code on a Linux or macOS host permission rules that deny edits under that path. Requires Claude Desktop 2.31226.0 or later. On earlier versions, the folder is allowed but not read-only.

> [!WARNING]
>
> Where a folder must not change, use the host's file permissions to keep the SSH user from writing to it. The rules are Claude Code's own checks on what Claude does. They don't apply to the SSH user, or to other programs that run under that account.

Where the rules apply, they cover the following:

* **Claude's file tools**: they refuse to create or change a file under the path, even in bypass permissions mode. A writable entry inside a read-only one is read-only for them too.
* **Shell commands that Claude runs with its Bash tool**: on a host where Claude Code's sandbox runs, it keeps them from writing under the path. It may not stop commands in a folder that is listed through a symbolic link, so list each read-only folder by its real path, and keep it outside writable entries.

  The sandbox doesn't cover commands listed in Claude Code's `sandbox.excludedCommands`, or a path that contains one of `* ? [ ] ( ) { } | +` or a double quote.

Programs such as these can still change the folder:

* Shell commands on a host where the sandbox doesn't run
* MCP servers on the host, hooks from Claude Code's configuration on the host, [mods](https://code.claude.com/docs/en/plugins/mods/overview) in plugins installed on the host, and the [hooks of copied plugins](/docs/third-party/claude-desktop/ssh-plugins#plugin-hooks-on-the-remote-host)
* The session's terminal, including commands that Claude runs there
* Claude Desktop and Claude Code, which can create git worktrees inside the folder

Check your hosts and entries for these cases:

* **A Windows host**: the session doesn't enforce `mode`.
* **An entry that is or contains the SSH user's `~/.claude` folder, such as `~`**: the session doesn't enforce `mode`, so list narrower folders.
* **A Linux or macOS host with its own Claude Code managed settings**: unless those set [`parentSettingsBehavior`](/docs/third-party/claude-desktop/code#interaction-with-claude-code%E2%80%99s-own-managed-settings) to `"merge"`, Claude Code ignores the rules and the sandbox settings that come with them. Where Claude Code ignores the rules, Claude Desktop 18.19841.0 or later applies `mode` to Claude's file tools only.

  Under `"merge"`, the host's own values still win where the two differ, so `sandbox.enabled` set to `false` there leaves shell commands unsandboxed.

### Reads outside working directories on the remote host

[`blockReadsOutsideWorkingDirectories`](/docs/third-party/claude-desktop/configuration#blockreadsoutsideworkingdirectories) needs the host's sandbox dependencies to hide files from shell commands. On a host without them, or a Windows host, the key still confines Claude's file tools. Shell commands on those hosts can read outside the working directories, and [only some commands need approval](/docs/third-party/claude-desktop/code-sandbox#reads-outside-the-working-directories).

Files that a user attaches stay readable, except on a Windows host, where this key keeps the session's plugin files and attachments outside the file tools' reach.

## Sandbox status on the remote host

Claude Desktop 2.26454.0 or later asks Claude Code on the host whether the [sandbox](/docs/third-party/claude-desktop/code-sandbox) from your Claude Desktop policy is turned on and running. When the sandbox isn't confirmed, the session continues and shell commands can run outside the sandbox. You can [refuse sessions](#refuse-sessions-on-a-host-without-a-working-sandbox) on a host where the sandbox can't start, or [require it in the host's settings](#require-the-sandbox-where-managed-settings-apply).

Find the session's message, or the `reason` that [your collector receives](#sandbox-events-in-your-collector), for the cause and the fix.

| Message in the session | `reason` | Cause | Fix |
| - | - | - | - |
| Shell commands on `<host>` are running outside your organization's sandbox, which couldn't start | `cannot_start` | The sandbox is turned on but isn't running, for example because a Linux host lacks the dependencies | [Check the host first](/docs/third-party/claude-desktop/code-sandbox#user-namespaces). Then install the [dependencies](https://code.claude.com/docs/en/sandbox-setup#set-up-linux-and-wsl2) on it and start a new session |
| Your organization's sandbox isn't running on `<host>`. Claude Code has no sandbox for that operating system | `unsupported` | The host runs Windows, for example | Use a macOS or Linux host |
| Your organization's sandbox policy isn't fully applied on `<host>`, so shell commands there may go beyond its limits | `overridden` | Claude Code managed settings on the host replace your policy, even when they don't mention the sandbox, or they turn the sandbox off or loosen it. Under `refuse`, entries in `sandbox.excludedCommands` are also a cause | In the host's managed settings, set `parentSettingsBehavior` to `"merge"` and remove `sandbox` values that conflict with your policy. If a policy helper supplies those settings, add your policy's sandbox settings to what the helper returns instead. For excluded commands, see [What refuse leaves out](#what-refuse-leaves-out) |
| No message | `unknown` | Claude Code gives no answer that Claude Desktop can read | In a session on that host, ask Claude to run the two commands under [Check that sandboxing works](https://code.claude.com/docs/en/sandbox-setup#confirm-commands-run-inside-the-sandbox) |

With Claude Desktop 3.6556.1 or later, a session that shows the `overridden` message or the [policy message](#policy-status-on-the-remote-host) doesn't add the other until the first no longer applies. Your collector still receives the event of the check whose message is held back, and the **Sandbox** row of `/status` still shows the sandbox's state.

In Claude Desktop 20.24353.0 or later, a host whose Claude Code managed settings turn the sandbox off shows none of these messages and no **Sandbox** row in `/status`. Your collector still receives the event, with the `reason` `overridden`. Set `parentSettingsBehavior` to `"merge"` in the same settings. Without it, they replace your whole policy, and the session can still show the [policy message](#policy-status-on-the-remote-host).

On a device that uses the local configuration file, these messages can name the sandbox `set in Setup` instead.

The status is Claude Code's own report, and Claude Desktop compares only part of it with your policy:

* **Folders**: Claude Desktop doesn't compare the folders that the sandbox allows with the folders in your policy.
* **Network hosts**: if the report lists the allowed network hosts and one from your policy is missing, Claude Desktop 3.6556.1 or later reports `overridden`. It doesn't check for network hosts that the remote host's own settings add.

### Check the sandbox in one session

Have the user open the session, wait until Claude has finished replying, and enter `/status` in the message box. Requires Claude Desktop 2.31226.0 or later. If your policy includes the sandbox, the **Sandbox** row of the **Session info** card shows one of these values:

| Value | Meaning or [`reason`](#sandbox-status-on-the-remote-host) |
| - | - |
| **On · Strict** | Claude Code reports the sandbox from your policy turned on and running |
| **Off · can't start** | `cannot_start` or `unsupported` |
| **Off** | `overridden`, and Claude Code reports no sandbox running |
| **On · not fully applied** | `overridden`, and Claude Code reports a sandbox that Claude Desktop can't match to your policy |
| **Couldn't check** | `unknown` |

If the row is missing, have the user send a message and enter `/status` again after Claude's reply.

### Sandbox from the host's managed settings

Where your policy has no sandbox, Claude Desktop 4.16336.0 or later reports a sandbox that the host's managed settings turn on but that isn't running. Your policy has no sandbox if `allowedEgressHosts` contains `*` and `allowedWorkspaceFolders` is unset. For an unset `allowedEgressHosts`, see [Unset allowlist in Code sessions](/docs/third-party/claude-desktop/web-tools#unset-allowlist-in-code-sessions).

After such a report, the session continues and shell commands run outside the sandbox. To keep Claude Code from starting instead, set [`sandbox.failIfUnavailable`](https://code.claude.com/docs/en/sandbox-admin-config#enforce-sandboxing-with-managed-settings) to `true` in the host's managed settings.

* **What Claude Desktop reports**: it reports only `cannot_start` and `unsupported`, with the [same messages](#sandbox-status-on-the-remote-host), `/status` value, and event as for your policy's sandbox. The **Sandbox** row appears only after a report. Check a fix in a new session.
* **A host that has the dependencies**: it can still report `cannot_start`, for example on Ubuntu 24.04 without an [AppArmor profile for bubblewrap](https://code.claude.com/docs/en/sandbox-troubleshooting#add-an-apparmor-profile-for-bubblewrap).
* **No report**: don't take it as proof that the sandbox runs. To confirm, have the user ask Claude to run the two commands under [Check that sandboxing works](https://code.claude.com/docs/en/sandbox-setup#confirm-commands-run-inside-the-sandbox).
* **A locally configured device**: Claude Desktop skips this check where neither device management, the Enterprise Admin Console, nor a bootstrap server delivers the configuration. A profile of only [app-behavior keys](/docs/third-party/claude-desktop/mdm#update-keys-and-managed-precedence) doesn't count as delivering it.

## Refuse sessions on a host without a working sandbox

To stop Code sessions over SSH on a host where the [sandbox](/docs/third-party/claude-desktop/code-sandbox) from your policy can't start, set [`sshHostSandboxUnavailable`](/docs/third-party/claude-desktop/configuration#sshhostsandboxunavailable) to `refuse` in Claude Desktop's configuration. With the key unset or set to `warn`, such sessions run with a [warning](#sandbox-status-on-the-remote-host), and shell commands can run outside the sandbox.

1. Update your devices first. The [configuration changelog](/docs/third-party/claude-desktop/configuration-changelog) gives the versions. Earlier versions of Claude Desktop run sessions as under `warn`, and on Windows and Linux a profile with the key [can turn off their other settings](/docs/third-party/claude-desktop/mdm#keys-that-an-earlier-version-does-not-recognize).
2. If a Claude apps gateway delivers your configuration, update it too. An older gateway doesn't start with the key.
3. Set the key. Write `refuse` or `warn` in lower case, because any other value that isn't empty, such as `Warn`, counts as `refuse`.
   * **If a bootstrap server or the Enterprise Admin Console delivers your configuration**: set the key there, because Claude Desktop drops a device management profile's value.
   * **Otherwise**: add the key to a profile that holds your whole configuration, because a profile that sets it replaces the local configuration. A device's first profile also [changes other behaviors](/docs/third-party/claude-desktop/mdm#what-a-profile-or-policy-changes-on-a-device).

Expect Claude Desktop to ask users to restart it after the key changes, even users who don't use SSH.

### What refuse does on a host

Claude Code on the host checks the sandbox each time it starts for a session, and exits if the sandbox isn't available. The session shows the card [A required sandbox isn't available](/docs/third-party/claude-desktop/ssh-troubleshooting#a-required-sandbox-isn%E2%80%99t-available).

* **Windows hosts**: Claude Code reports no sandbox there, so sessions don't start, apart from the [cases where sessions still run](#where-sessions-still-run-under-refuse).
* **Sessions that are already running**: they continue until their next start. A resumed session, a scheduled run, and a side chat each count as a start.

### Where sessions still run under refuse

Check your policy, devices, and hosts for these cases:

* **Your configuration asks for no sandbox**: this is the case where [`allowedEgressHosts`](/docs/third-party/claude-desktop/configuration#allowedegresshosts) contains `*` and [`allowedWorkspaceFolders`](/docs/third-party/claude-desktop/configuration#allowedworkspacefolders) is unset. On a device whose only configuration is the local configuration file, [an unset `allowedEgressHosts` doesn't turn on the sandbox by itself](/docs/third-party/claude-desktop/web-tools#unset-allowlist-in-code-sessions) either. Both keys reach well beyond SSH, so read their entries before you change them.

* **The device [moves to an admin console organization](/docs/third-party/claude-desktop/ssh-access#devices-that-move-to-an-admin-console-organization)**: `refuse` from the device's profile, or from the profile's bootstrap server, then doesn't apply.

* **Claude Code managed settings on the host replace your policy**: they do so unless `parentSettingsBehavior` there is `"merge"`, and settings from a policy helper do so either way. `refuse` then applies only if settings on the host turn a sandbox on.

* **Server-managed or gateway settings replace your policy**: they can do so on every host, even one that has no managed settings or whose managed settings set `"merge"`. For when each one replaces your policy, see [Server-managed settings with the Claude API](/docs/third-party/claude-desktop/code#server-managed-settings-with-the-claude-api) and [Code settings from a Claude apps gateway](/docs/third-party/claude-desktop/code#code-settings-from-a-claude-apps-gateway).

* **Managed settings loosen the sandbox**: even under `"merge"`, values in the host's managed settings, the server-managed settings, or a gateway's `code` settings take priority over your policy's values. Examples are `sandbox.enabled` or `sandbox.failIfUnavailable` set to `false`.

* **A launcher on the host locates Claude Code itself**: with [`claudeCodeProcessWrapperEnabled`](/docs/third-party/claude-desktop/configuration#claudecodeprocesswrapperenabled) on, a session through such a launcher gets no sandbox settings from your policy, whatever `parentSettingsBehavior` says.

  `refuse` does apply through a launcher that the host's managed settings name in `processWrapper`, where those settings set `"merge"`, no server-managed or gateway settings apply, and the launcher passes its arguments on.

* **The sandbox passes the check and fails later**: the session starts with no card, and each shell command that would run in the sandbox fails or is refused. Have the host's administrator repair the sandbox.

To find sessions that started under `refuse` and run without a confirmed sandbox, look for `refuse_set` on the [sandbox event in your collector](#sandbox-events-in-your-collector).

### Require the sandbox where managed settings apply

These changes to Claude Code's managed settings reach beyond SSH remote sessions, so check what else each one applies to:

* **Merge your policy**: where Claude Code's managed settings replace your policy, set [`parentSettingsBehavior`](/docs/third-party/claude-desktop/code#interaction-with-claude-code%E2%80%99s-own-managed-settings) to `"merge"` in them. `"merge"` applies to every application that starts Claude Code under those settings, Claude Desktop's local Code sessions included, and [lets that application's allow rules and sandbox allowlists apply](https://code.claude.com/docs/en/managed-settings#let-an-embedding-host-add-policy).

  If the same settings set `sandbox.failIfUnavailable` to `true`, the sessions for which your policy asks for a sandbox then [don't start on Windows](https://code.claude.com/docs/en/sandbox-admin-config#plan-for-native-windows), or on any machine where the sandbox can't start.

* **Require a sandbox in Claude Code's own policy**: follow [Deploy a Bash sandboxing policy](https://code.claude.com/docs/en/sandbox-admin-config#enforce-sandboxing-with-managed-settings) and [How Claude Code combines managed sources](https://code.claude.com/docs/en/managed-settings#how-claude-code-combines-managed-sources). This is the only way for a session through a launcher that locates Claude Code.

  That policy applies to every Claude Code that reads it, including Claude Code in a terminal. Settings that you create for it replace your Claude Desktop policy too, unless they set `"merge"`.

To keep Claude Code from starting on a host whose operating system has no sandbox or that lacks a dependency, set `sandbox.failIfUnavailable` to `true` and `parentSettingsBehavior` to `"merge"` in the host's Claude Code managed settings. The requirement then applies together with your policy, where no server-managed or gateway settings apply.

> [!WARNING]
>
> Where a sandbox starts that didn't run before, a `true` for [`sandbox.autoAllowBashIfSandboxed`](https://code.claude.com/docs/en/settings-reference#sandbox-autoallowbashifsandboxed) in a user's, a project's, or a local settings file on the host takes effect. Outside Auto mode, sandboxed Bash commands then run without a prompt, even past an ask rule for all of Bash.

### What refuse leaves out

Don't count on `refuse` to keep everything on the host inside the sandbox:

* **A refused host**: Claude Desktop still connects to it and installs Claude Code there, and MCP servers and `SessionStart` hooks can run before Claude Code exits.
* **Other programs**: MCP servers on the host, hooks, `!` commands, and the session's terminal (including commands that Claude runs there) run outside the sandbox.
* **The SSH account and repositories**: `refuse` doesn't protect against the SSH user, or against settings in that account or in a repository.
* **Excluded commands**: the sandbox doesn't cover commands listed in Claude Code's `sandbox.excludedCommands`. Under `refuse`, Claude Desktop shows the [`overridden`](#sandbox-status-on-the-remote-host) warning where Claude Code reports such commands, and the session continues.

  To clear the warning, remove the entries from the SSH user's `~/.claude/settings.json` on the host, and from the Claude Code managed settings that apply there. Setting `parentSettingsBehavior` to `"merge"` doesn't clear it.

## Policy status on the remote host

Claude Desktop 3.6556.1 or later asks Claude Code on the host which permission rules apply there. The check fails in either of these cases:

* Claude Code lists none of the deny and ask rules sent with your policy as managed policy.
* Claude Code reports that it left out your policy, and [a limit from your policy is missing](/docs/third-party/claude-desktop/code-policy-status#how-claude-desktop-reports-a-replaced-policy) from the managed settings that Claude Code applies instead.

After a failed check, [your collector can receive an event](#policy-events-in-your-collector). The session continues and shows this message, unless it already shows the sandbox's [`overridden` message](#sandbox-status-on-the-remote-host):

```text theme={null}
Your organization's policy isn't fully applied on <host>. Ask your admin or whoever manages that machine to check its Claude Code managed settings. Setting "parentSettingsBehavior": "merge" there usually fixes this, unless it's already set.
```

If Claude Code says which settings it applies, the message also names the missing limits.

On a device that uses the local configuration file, the message can start with `The policy set in Setup` instead.

To fix the host, set `parentSettingsBehavior` to `"merge"` in its Claude Code managed settings, which otherwise replace your policy. If a [`policyHelper`](https://code.claude.com/docs/en/settings-reference#policyhelper) supplies those settings, [add the missing limits to what the helper returns](/docs/third-party/claude-desktop/code-policy-status#apply-your-policy-on-the-device) instead. Once the check passes, a session that still shows the message adds "Your organization's policy applies on `<host>` again."

Settings that produce deny and ask rules include:

* [`builtinToolPolicy`](/docs/third-party/claude-desktop/configuration#builtintoolpolicy) entries other than `allow`
* Scoped [`disabledBuiltinTools`](/docs/third-party/claude-desktop/configuration#disabledbuiltintools) entries such as `Bash(curl *)`
* [Read-only folders](#read-only-folders-on-the-remote-host)
* A managed MCP server's `toolPolicy` entries set to `blocked` or `ask`

### Limits of the policy check

The result is Claude Code's own report from the host, not proof, and a failed check blocks nothing. The absence of the message and its [collector event](#policy-events-in-your-collector) doesn't show that a host applies your policy:

* The check passes as soon as Claude Code lists one sent rule as managed policy, even if the host's own managed settings supply that rule or replace other parts of your policy.
* If your policy has no deny or ask rule, you get no message or event unless Claude Code itself reports that it left the policy out.
* If the host's Claude Code version doesn't report its permission rules, you get no message or event.
* After Claude Desktop restarts, a session doesn't show the message again until Claude Code has answered again.

## Monitor failed checks in your collector

With [`otlpEndpoint`](/docs/third-party/claude-desktop/configuration#otlpendpoint) set, your collector receives events for failed sandbox and policy checks under the `service.name` value `claude-desktop`, unless [`otlpDesktopLogLevel`](/docs/third-party/claude-desktop/configuration#otlpdesktoploglevel) is `off`.

Both events carry `session_id`, Claude Desktop's ID for the session. Count distinct IDs, because a session can send an event more than once. The events don't name the host, so ask the user that the [user attribution](/docs/third-party/claude-desktop/telemetry-export#user-attribution) attributes identify.

### Sandbox events in your collector

A failed [sandbox check](#sandbox-status-on-the-remote-host) sends `desktop_ssh_sandbox_check_failed` with these attributes:

* **`reason`**: `cannot_start`, `unsupported`, `overridden`, or `unknown`
* **`sandbox_on`**: `false` when Claude Code reports no sandbox running, `true` when it reports one that Claude Desktop can't match to your policy, and absent when Claude Code doesn't say
* **`backend_kind`**: `ssh`
* **`refuse_set`**: `true` when Claude Desktop sent the [`refuse`](#refuse-sessions-on-a-host-without-a-working-sandbox) requirement with the session's start. It is absent otherwise, including for a session through a launcher that locates Claude Code and for a process that started before you set the key.

A sandbox that passes the check and fails later sends no event, and neither does a refused start, so a missing event is no proof that the sandbox runs.

### Policy events in your collector

A failed [policy check](#policy-status-on-the-remote-host) sends `desktop_ssh_policy_check_failed` with these attributes:

* **`reason`**: `rules` when Claude Code lists none of the sent rules as managed policy, or `claude_code` when Claude Code itself reports that it left out your policy
* **`backend_kind`**: `ssh`, or `wsl` for [a Code session in WSL](/docs/third-party/claude-desktop/code-policy-status#policy-status-on-the-device)

No event marks the recovery.