# SSH remote sessions in Claude Desktop on 3P
Source: https://claude.com/docs/third-party/claude-desktop/ssh-remote-sessions

Turn on SSH remote sessions, choose the hosts that users can reach, and check that your credential works there

An SSH remote session is a [Code](/docs/third-party/claude-desktop/code) session whose Claude Code engine runs on another machine that the user reaches over SSH, while the session's interface stays in Claude Desktop on the user's device. Users can work on code that lives on a development server, a build box, or a cloud workstation without copying it to their device.

![Diagram of an SSH remote session. Claude Desktop on the user's device shows the session and connects to the host over SSH. On the host, the Claude Code engine edits files, runs commands, and sends model requests to your inference endpoint.](https://mintcdn.com/claude-ai/lrRelWSjnYHc8Xfh/images/third-party/diagrams/ssh-remote-session.svg?fit=max\&auto=format\&n=lrRelWSjnYHc8Xfh\&q=85\&s=5065ecf7eac01edb9ce72862ec7cecb8)

> [!NOTE]
>
> SSH remote sessions in Claude Desktop on 3P require Claude Desktop 1.40609.0 or later.

## Enable SSH remote sessions

In Claude Desktop on third-party (3P), SSH remote sessions are off until you allow hosts, because enabling them sends your inference credential to the hosts users connect to, unless the credential is one that stays on the device.

**1. Check your inference credential**

Confirm that your credential kind [works on a remote host](#inference-credentials-on-the-remote-host), and review who on the host can get the credential.

**2. Prepare hosts and devices**

Check each host against the [host requirements](/docs/third-party/claude-desktop/ssh-hosts#host-requirements), which include its own network route to your inference endpoint. Devices need the [OpenSSH client](/docs/third-party/claude-desktop/ssh-clients), and Windows devices have [further requirements](/docs/third-party/claude-desktop/ssh-windows).

**3. Allow the hosts**

Set [`sshHostAllowlist`](/docs/third-party/claude-desktop/configuration#sshhostallowlist) in your managed configuration, and list only hosts that you trust (see [Allowlist values](#allowlist-values)). The key appears in the **Code surface** section of the [in-app configuration window](/docs/third-party/claude-desktop/in-app-configuration) while Code is enabled.

For example, this key in [Claude Desktop's Linux configuration file](/docs/third-party/claude-desktop/configuration-format#the-linux-configuration-file), alongside your other settings, turns the feature on for one domain:

```json /etc/claude-desktop/managed-settings.json theme={null}
{
  "sshHostAllowlist": ["*.dev.example.com"]
}
```

In a `.mobileconfig` or registry policy, write the array as a JSON string as described under [Value types](/docs/third-party/claude-desktop/configuration-format#value-types). In a [bootstrap](/docs/third-party/claude-desktop/bootstrap) response, the key sits inside the `codeSurface` object.

**4. Start a session**

Quit and reopen Claude Desktop on a device that has the new configuration. In Code, open the environment picker and pick an SSH host, or add one by entering its address, port, and an identity file. If the session doesn't start, see [Troubleshoot SSH remote sessions](/docs/third-party/claude-desktop/ssh-troubleshooting).

### Allowlist values

The value of `sshHostAllowlist` decides which hosts users can connect to.

| Value | Behavior |
| - | - |
| Unset | Off, unless a Claude Code managed-settings `sshHostAllowlist` on the device allows hosts (see [Interaction with Claude Code managed settings](/docs/third-party/claude-desktop/ssh-access#interaction-with-claude-code-managed-settings-on-the-device)) |
| `[]` | Off. Delivered by an administrator, `[]` also overrides a Claude Code managed-settings allowlist on the device |
| `["*"]` | Users can connect to any host |
| `["build01.corp.example.com", "*.dev.example.com"]` | Users can connect only to hosts that match an entry |

While SSH remote sessions are off, the environment picker offers no SSH host, and any attempt to connect to a saved host is refused.

Each entry is an exact hostname, an IP address, or a `*.` wildcard.

* `*.dev.example.com` matches `dev.example.com` and any subdomain of it at any depth.
* Matching is case-insensitive and ignores a `user@` prefix.
* Entries do not restrict the port.
* A value that is not an array of strings counts as `[]`.

Claude Desktop matches entries against the `HostName` that the device's `~/.ssh/config` gives for the entered host, or against the entered host itself when the configuration has no entry for it or can't be evaluated. In the allowlist, enter the hostnames that aliases resolve to.

A session's [jump hosts](/docs/third-party/claude-desktop/ssh-access#jump-hosts-and-the-allowlist) must match an entry too. The allowlist limits which hosts Claude Desktop connects to. It doesn't limit what the device can reach over SSH from a terminal. To limit that, or wherever you need a hard boundary, use network controls.

Before you remove or replace an entry, see [Change the allowlist](/docs/third-party/claude-desktop/ssh-access#change-the-allowlist).

## Inference credentials on the remote host

> [!WARNING]
>
> In `sshHostAllowlist`, list only hosts that you trust. Where Claude Desktop passes a credential, a remote session runs Claude Code on the SSH host with your organization's inference credential, for as long as that process runs, including while Claude Desktop is closed.
>
> The same user account on the host, or a root user, can get the credential, so prefer one that expires (single sign-on, or a credential helper that issues short-lived tokens) over a long-lived key. Where users [sign in on the host with AWS or Google](#sign-in-on-the-host-with-aws-or-google), the engine uses credentials that are kept on the host, also while Claude Desktop is closed, and the same accounts can get those.

Which credential kinds work on a remote host depends on the provider:

| Provider | Works on a remote host | Refused at session start |
| - | - | - |
| [LLM gateway](/docs/third-party/claude-desktop/gateway) | Static API key, single sign-on, credential helper | |
| [Claude API](/docs/third-party/claude-desktop/claude-api) | Static API key, Sign in with Claude Console, credential helper | |
| [Microsoft Foundry](/docs/third-party/claude-desktop/foundry) | API key, in-app Entra ID sign-in, credential helper | |
| [Amazon Bedrock](/docs/third-party/claude-desktop/bedrock) | Bearer token, identity provider sign-in, credential helper. On a Linux or macOS host, [with a sign-in on the host](#sign-in-on-the-host-with-aws-or-google): in-app AWS sign-in (IAM Identity Center), [named profile](/docs/third-party/claude-desktop/ssh-bedrock#amazon-bedrock-with-a-named-profile) | In-app AWS sign-in or named profile on a Windows host; named profile with `inferenceBedrockAwsDir` not below the user's home directory, or with no `inferenceBedrockProfile` where the folder is `~/.aws` |
| [Amazon Bedrock Mantle](/docs/third-party/claude-desktop/mantle) | Bearer token, credential helper | |
| [Claude Platform on AWS](/docs/third-party/claude-desktop/claude-platform-on-aws) | API key, credential helper. On a Linux or macOS host, [with a sign-in on the host](#sign-in-on-the-host-with-aws-or-google): AWS sign-in (IAM Identity Center), AWS profile | The same as for Amazon Bedrock |
| [Google Cloud's Agent Platform](/docs/third-party/claude-desktop/vertex) | In-app Workforce Identity sign-in, credential helper. On a Linux or macOS host, [with a sign-in on the host](#sign-in-on-the-host-with-aws-or-google): in-app Google sign-in, credentials file, gcloud sign-in | In-app Google sign-in, credentials file, or gcloud sign-in on a Windows host; credentials file that isn't below the user's home directory on the device |
| [Claude Models on Google Cloud (Anthropic managed)](/docs/third-party/claude-desktop/google-cloud-anthropic-managed) | Credential helper, in-app Google sign-in with **Google OAuth scopes** empty or no wider than the default. On a Linux or macOS host, [with a sign-in on the host](#sign-in-on-the-host-with-aws-or-google): in-app Google sign-in with wider scopes, credentials file, gcloud sign-in | In-app Google sign-in with wider scopes, credentials file, or gcloud sign-in on a Windows host; credentials file that isn't below the user's home directory on the device |

Before Claude Desktop 20.12914.0, the only sign-in on the host that works is an Amazon Bedrock named profile, and in-app Google sign-in is refused.

When the configured credential is a refused kind, the session fails at session start unless a [launcher](/docs/third-party/claude-desktop/code-launcher) starts Claude Code. See [SSH sessions can't use your model provider settings](/docs/third-party/claude-desktop/ssh-troubleshooting#ssh-sessions-can%E2%80%99t-use-your-model-provider-settings).

The host needs its own network route to the inference endpoint and must trust the endpoint's certificate. Claude Desktop passes the endpoint address to the remote engine but not the device's proxy settings, CA certificates, or the `AWS_*` and `GOOGLE_*` variables in the user's shell. A gateway at `localhost` on the device is refused for remote sessions.

If a Linux host reaches the endpoint only through a proxy, name the proxy in one of these places:

* **Claude Code's settings on the host**: set `HTTPS_PROXY` under `env` in the SSH user's `~/.claude/settings.json` or in the host's managed settings, not in a project's settings, as described under [Network configuration](https://code.claude.com/docs/en/network-config). If you create the host's first managed settings for this, also set `parentSettingsBehavior` to `"merge"` in them. Otherwise, they [replace the policy that Claude Desktop supplies](/docs/third-party/claude-desktop/ssh-policy#managed-configuration-on-the-remote-host) for sessions on the host
* **The SSH user's login shell**, for example in `/etc/profile.d`: in Claude Desktop 20.3155.0 or later, Claude Desktop uses the login shell's proxy and certificate variables, but only after a first failure. When a message fails because Claude Code on the host can't connect, the user sends another message, and Claude Code then starts with these variables. To avoid the failed message, use Claude Code's settings instead. Claude Desktop doesn't use these variables if Claude Code managed settings, on the device or on the host, set a proxy or certificate variable.

### Sign in on the host with AWS or Google

In Claude Desktop 20.12914.0 or later, Claude Code on a Linux or macOS host can sign in with AWS or Google credentials that are kept on the host. Claude Desktop then passes no credential. Each user prepares each host once, in a terminal there:

| Credential kind in your configuration | What the host needs |
| - | - |
| AWS sign-in (IAM Identity Center) | A profile in `~/.aws/config`, under any name, for the AWS account and role in your configuration. The user runs `aws configure sso --use-device-code` with AWS CLI 2.22 or later, and enters your start URL and SSO region. |
| AWS profile | [A profile of the same name](/docs/third-party/claude-desktop/ssh-bedrock#set-up-the-profile-on-each-host) |
| In-app Google sign-in that isn't passed to the host, or gcloud sign-in | The user's gcloud sign-in. The user runs `gcloud auth application-default login --no-launch-browser`. |
| Google credentials file | A credentials file at the same place below the user's home directory as on the device |

* **When the sign-in on the host expires**: messages fail until the user signs in on the host again. Claude Desktop can't renew it.
* **Network**: the host must also reach the [hosts that the sign-in uses](/docs/third-party/claude-desktop/firewall#inference-provider-hosts).
* **The host's own instance role or service account**: Claude Code doesn't use it if the host has no AWS profile or Google credentials file that fits.
* **Permissions**: commands that Claude runs on the host can use the same credentials. A gcloud sign-in carries all of the user's Google Cloud permissions. An IAM Identity Center sign-in gives access to every AWS account and role that is assigned to the user, not only to the role in the profile.
* **Credentials that are on a host before you update**: new sessions use them as they are. To prevent this, keep the host off `sshHostAllowlist`, or have a [launcher](/docs/third-party/claude-desktop/code-launcher) start Claude Code there.
* **Hosts where your launcher is missing**: if Claude Desktop finds no launcher on a host, a new session uses the user's sign-in on that host. Earlier versions refuse the session, except with an Amazon Bedrock named profile. Before you update, check that every host in `sshHostAllowlist` names your launcher, or take the host off the list. Also check that `claudeCodeProcessWrapperEnabled` is `true` on every device, and in your bootstrap response if you use a bootstrap server, because a device without that setting skips your launcher.

### Credentials that are already on the host

Unless the host's [launcher](/docs/third-party/claude-desktop/code-launcher) starts Claude Code or your configuration uses a credential kind that [needs a sign-in on the host](#sign-in-on-the-host-with-aws-or-google), Claude Desktop passes the session's credential to the remote engine. For model requests, the engine then doesn't use these on the host: an AWS profile, SSO cache, or instance or container role; an Azure CLI sign-in or managed identity; or Google application default credentials.

Commands, hooks, and local MCP servers that run on the host run as the SSH user, and may be able to use those credentials. Claude Desktop copies no AWS, Azure, or Google credential files to the host.

Where the host's [launcher](/docs/third-party/claude-desktop/code-launcher) starts Claude Code, Claude Desktop passes no inference credential and refuses no credential kind. Claude Code uses the credential that the launcher or the SSH account's own environment sets, or, on Google Cloud's Agent Platform, the account's application default credentials.

## How a remote session works

1. **Connect.** Claude Desktop connects to the host that the user picks, through the device's OpenSSH client or [its built-in SSH client](/docs/third-party/claude-desktop/ssh-clients#choose-the-ssh-client). It applies the host's entry from the device's [`~/.ssh/config`](/docs/third-party/claude-desktop/ssh-clients#ssh-configuration-on-the-device), and prompts in the app if the host asks for a password or a one-time code.
2. **Deploy.** Claude Desktop places a remote server and the Claude Code engine under `~/.claude/remote/` in the SSH user's home directory on the host ([Files on the host](/docs/third-party/claude-desktop/ssh-hosts#files-on-the-host) lists the paths).
3. **Run.** The remote server starts the engine on the host with the policy from your managed configuration and the inference credential that Claude Desktop passes, if it passes one. Every file read, edit, shell command, and git operation runs on the host, in the working directory the user chose there.
4. **Stream.** Permission prompts appear in Claude Desktop, and the engine waits on the host until the user answers.

The engine can [keep running while Claude Desktop is disconnected](/docs/third-party/claude-desktop/ssh-disconnects).

### Account that a remote session runs under

On a Linux or macOS host, the remote server and the engine run as the SSH user. Installing and starting them needs no `sudo`. The shell commands and [MCP servers](/docs/third-party/claude-desktop/ssh-plugins#where-mcp-servers-run-in-a-remote-session) that the engine starts there also start as the SSH user. Review the SSH user's rights on the host, `sudo` rules included.

## Next steps

* **Hosts**: check the [host requirements](/docs/third-party/claude-desktop/ssh-hosts#host-requirements), or [preinstall the remote server and Claude Code on SSH hosts](/docs/third-party/claude-desktop/ssh-hosts#preinstall-the-remote-server-and-claude-code-on-ssh-hosts) and [keep them up to date](/docs/third-party/claude-desktop/ssh-hosts#install-new-versions-before-devices-update)
* **Devices**: [choose the SSH client](/docs/third-party/claude-desktop/ssh-clients#choose-the-ssh-client) (`sshTransport`, `sshClientPath`), review the [SSH configuration](/docs/third-party/claude-desktop/ssh-clients#ssh-configuration-on-the-device), and [prepare Windows devices](/docs/third-party/claude-desktop/ssh-windows#prepare-windows-devices-for-the-openssh-client)
* **Connections and downloads**: [pre-configure connections](/docs/third-party/claude-desktop/ssh-access#pre-configure-ssh-connections-for-users) (`sshConfigs`), [turn off local Code sessions](/docs/third-party/claude-desktop/ssh-access#turn-off-local-code-sessions) (`disableDesktopLocalSessions`), [allow jump hosts](/docs/third-party/claude-desktop/ssh-access#jump-hosts-and-the-allowlist), [see which allowlist applies](/docs/third-party/claude-desktop/ssh-access#interaction-with-claude-code-managed-settings-on-the-device), or [limit file downloads](/docs/third-party/claude-desktop/ssh-access#file-downloads-from-the-remote-host) (`remoteFileDownloads`)
* **Policy and sandbox**: see [which settings apply on the host](/docs/third-party/claude-desktop/ssh-policy#managed-configuration-on-the-remote-host), check the [sandbox status on the remote host](/docs/third-party/claude-desktop/ssh-policy#sandbox-status-on-the-remote-host), or [refuse sessions on a host without a working sandbox](/docs/third-party/claude-desktop/ssh-policy#refuse-sessions-on-a-host-without-a-working-sandbox)
* **MCP servers, skills, and hooks**: see [where MCP servers run](/docs/third-party/claude-desktop/ssh-plugins#where-mcp-servers-run-in-a-remote-session), and control [plugin hooks on the host](/docs/third-party/claude-desktop/ssh-plugins#plugin-hooks-on-the-remote-host)
* **Disconnects and time limits**: [keep a long turn running](/docs/third-party/claude-desktop/ssh-disconnects#keep-a-long-turn-running-while-claude-desktop-is-disconnected), [alert the user](/docs/third-party/claude-desktop/ssh-disconnects#alert-the-user-with-hooks-on-the-host), or [limit how long engines run with no connection](/docs/third-party/claude-desktop/ssh-disconnects#limit-how-long-engines-run-with-no-connection)
* **Amazon Bedrock**: use [Amazon Bedrock with a named profile](/docs/third-party/claude-desktop/ssh-bedrock#amazon-bedrock-with-a-named-profile), or [resume a session that is saved on the host](/docs/third-party/claude-desktop/ssh-bedrock#resume-a-session-that-is-saved-on-the-host)
* **Errors**: find the message in [Troubleshoot SSH remote sessions](/docs/third-party/claude-desktop/ssh-troubleshooting)

## Related

* [Code in Claude Desktop on 3P](/docs/third-party/claude-desktop/code)
* [`sshHostAllowlist` in the configuration reference](/docs/third-party/claude-desktop/configuration#sshhostallowlist)
* [Desktop and filesystem access](/docs/third-party/claude-desktop/local-access)