# Troubleshoot SSH remote sessions
Source: https://claude.com/docs/third-party/claude-desktop/ssh-troubleshooting

Find the cause and the fix for an error in an SSH remote session, from connection and sign-in failures to setup on the host

When an [SSH remote session](/docs/third-party/claude-desktop/ssh-remote-sessions) fails, look up the title of the error card that the user sees, or the text under **View details** on that card. Earlier versions of Claude Desktop can word a message differently.

## Connection errors

Your allowlist, the host's key, and the device's [SSH client](/docs/third-party/claude-desktop/ssh-clients) can each stop a connection.

### Your organization doesn't allow this SSH connection

The device's `sshHostAllowlist` is unset, empty, or has no entry for the host or one of its jump hosts. The card's details say which. The connection test and the "Couldn't connect to" card report this error as "Your organization's settings don't allow this connection".

* **To allow the host**: list the `HostName` that the device's `~/.ssh/config` resolves it to. An entry that lists only an alias doesn't allow the host.
* **To allow a jump host**: read the warning under [Jump hosts and the allowlist](/docs/third-party/claude-desktop/ssh-access#jump-hosts-and-the-allowlist), then add the first name in the details.

  ```text theme={null}
  SSH host "bastion.corp.example.com" is not allowed by your organization's managed settings. It is a jump host on the way to "build01".
  ```

If the device isn't using the allowlist that you expect, check [which configuration source supplies it](/docs/third-party/claude-desktop/ssh-access#interaction-with-claude-code-managed-settings-on-the-device) and whether the device [moved to an admin console organization](/docs/third-party/claude-desktop/ssh-access#devices-that-move-to-an-admin-console-organization).

### SSH to this device isn't available

The host resolves to the device itself (`localhost`, `127.0.0.1`, or a tunnel or port forward that ends on the device) while `allowedWorkspaceFolders` restricts workspace folders. Connect to a different host, or use a local session unless `disableDesktopLocalSessions` turns those off.

### SSH host key verification failed

The host's key has changed, or it isn't in the device's `~/.ssh/known_hosts` and wasn't trusted in the app. Connect to the host from a terminal on the device to check and record the current key, then retry.

With the device's OpenSSH client, if `StrictHostKeyChecking yes` applies to the host, connecting from a terminal doesn't record its key. Instead, check the key and add it to the system-wide `known_hosts` file, or give the host a certificate from your host certificate authority (see [Refuse unknown host keys](/docs/third-party/claude-desktop/ssh-clients#refuse-unknown-host-keys)).

With the built-in client, the connection test reports "Host key changed or not trusted". That client also fails the check, even for a known key, when it can't run `ssh-keygen`. If the device blocks `ssh-keygen`, for example with an application control policy, allow it to run.

> [accordion] If ssh-keygen.exe is missing on a Windows device
>
> A missing `ssh-keygen.exe` can also appear as a card under [Host needs the OpenSSH client](#host-needs-the-openssh-client), with "Host key can't be checked" in the connection test.
>
> 1. If you set `sshClientPath`, look for `ssh-keygen.exe` beside the program that it names.
> 2. As the user who runs Claude Desktop, open a new Command Prompt or PowerShell window and run `where.exe ssh-keygen`.
> 3. If neither step finds the program, install Win32-OpenSSH 9.4 or later, and repeat step 2 to confirm that it is on the user's `PATH`.
> 4. Quit and reopen Claude Desktop.
>
> Until you can install Win32-OpenSSH, set `sshClientPath` for the affected devices to the absolute path of an `ssh.exe` that has `ssh-keygen.exe` beside it, such as the one in Git for Windows. Then quit and reopen Claude Desktop.
>
> * Name another client only on devices with one user, not on devices that several users share.
> * SSH connections fail on a device where the path doesn't exist.
> * With `sshTransport` set to `system-openssh`, that `ssh.exe` also carries the connection, and must meet the [conditions for the Git for Windows client](/docs/third-party/claude-desktop/ssh-windows#use-the-openssh-client-of-git-for-windows).
>
> On a device with no `sshClientPath`, no usable OpenSSH client, and no `ssh-keygen.exe` on the user's `PATH`, the app uses the built-in client whatever `sshTransport` says. Claude Desktop 6.6395.0 or later then runs the `ssh-keygen.exe` that Git for Windows installs in `Program Files\Git\usr\bin`, if there is one.

### Host needs the OpenSSH client

The built-in client made the connection, but the host needs [the device's OpenSSH client](/docs/third-party/claude-desktop/ssh-clients#choose-the-ssh-client). The card gives the cause, such as "Claude's built-in SSH can't connect through a jump host (ProxyJump)", `<host> needs a jump host, which Claude can't use here`, or `Claude can't check <host>'s key here`.

If the card's title names a step, follow it:

| Card title | Why the app used the built-in client |
| - | - |
| "Ask your admin to change sshTransport from builtin to system-openssh" | Your configuration sets [`sshTransport`](/docs/third-party/claude-desktop/configuration#sshtransport) to `builtin` |
| "Ask your admin to correct the sshTransport setting" | The app can't read the value, for example because of a misspelling |
| "Ask your IT team to install Microsoft OpenSSH 9.4 or newer, then quit and reopen Claude" | The app found no usable OpenSSH client |
| "Check your network or VPN and try again, or quit and reopen Claude" | The configuration from the Enterprise Admin Console or a bootstrap server hasn't loaded |
| "Quit and reopen Claude; if this comes back, ask your IT team to let Claude use the system OpenSSH client" | The device couldn't start the OpenSSH client earlier in this run of the app |

### Ask your IT team to fix the configured SSH program

Select **View details** for the program's path, then check for these causes:

* The program that `sshClientPath` names is missing, can't be run, or is too old.
* On Windows, that program doesn't meet the conditions for a [Git for Windows client](/docs/third-party/claude-desktop/ssh-windows#use-the-openssh-client-of-git-for-windows) or a [client installed per user](/docs/third-party/claude-desktop/ssh-windows#use-an-openssh-client-installed-per-user).
* On macOS or Linux, with no `sshClientPath` and `sshTransport` set to `system-openssh`, the device can't start its own `ssh`.
* On Windows or Linux, with the built-in client, the device blocks the `ssh-keygen` beside the program that `sshClientPath` names. Allow the program on the `ssh-keygen:` line of the details to run. The connection test reports this cause as "The SSH program your organization configured can't be used".

### This computer won't start Claude's SSH sign-in helper

The operating system blocked a helper program that shows the OpenSSH client's prompts. Sign-ins that need a password, a one-time code, or a key passphrase fail, and Claude Desktop can't reconnect by itself with a saved password. Allow the program, then have the user try again:

* **Windows**: [allow the helper programs in application control](/docs/third-party/claude-desktop/ssh-windows#allow-the-programs-in-application-control). With Claude Desktop 4.16336.0 or later and `sshTransport` unset or `auto`, the [built-in client connects instead](/docs/third-party/claude-desktop/ssh-windows#when-windows-devices-use-the-built-in-client) if the app itself can't start the helper.
* **macOS and Linux**: allow `claude-ssh-askpass` in the folder that **View details** names. For `spawn EACCES` on Linux, also check that the folder isn't mounted `noexec`.

### Claude's SSH sign-in helper isn't working on this computer

A helper program that shows the OpenSSH client's prompts is missing or doesn't work. Sign-ins that need a password, a one-time code, or a key passphrase fail, and Claude Desktop can't reconnect by itself with a saved password.

> [!WARNING]
>
> On Windows, don't uninstall or reset the MSIX package, and tell the user not to, even if the card says to reinstall. An uninstall or a reset can delete [data that is kept in the package](/docs/third-party/claude-desktop/data-storage#other-data-locations-on-windows). Update Claude Desktop or deploy a newer version instead. If no newer version is available, contact your Anthropic representative.

Select **View details** and match the `What failed:` line:

* **`it is missing`**: on macOS or Linux, reinstall Claude Desktop. On Windows, update it.
* **`its test run failed`, `its test run timed out`, `its test run sent no answer`, `its test run could not be started`, or (on Windows) `it failed while starting up`**: have the user try again, then quit and reopen Claude Desktop if the card returns. If neither helps, reinstall the app on macOS or Linux, or update it on Windows.
* **`ssh seems unable to start it, though Claude can`**: in your application control policy, allow `ssh` to start the helper (`claude-ssh-askpass` on macOS and Linux, or the program on the `Not working:` line on Windows). Have the user wait until then, because each try can send the host empty passwords, which can count toward an account lockout.
* **`it cannot reach Claude because ssh's stderr is redirected, for example by a wrapper script`**: change the program that `sshClientPath` names, or the first `ssh` on the user's `PATH`, so that it leaves standard error untouched.
* **`its token file could not be written`** (Windows): the app couldn't write a file under the user's `%TEMP%` folder. Have the user try again.

### This computer's ssh refuses a backslash or dollar sign in user names

On a macOS or Linux device, Claude Desktop couldn't pass a user name such as `DOMAIN\user` to the OpenSSH client. Select **View details** and match the last line:

* **`needs the Include line in this file to use a full path`**: in the file that the line names, write the `Include` path in full, starting with `/`.
* **`couldn't find which system ssh_config this ssh reads` or `couldn't write that file`**: have the user try again.
* **`the name is the jump host's`**, on the card "This computer's ssh refuses the jump host's user name": in the user's `~/.ssh/config`, move the name from `ProxyJump` to a `User` line in the jump host's own `Host` block.

## Credential and launcher errors

Claude Code on the host needs an inference credential that works there.

### SSH sessions can't use your model provider settings

The card's details name one of these causes:

* **The credential kind is refused**: switch to a kind that [works on a remote host](/docs/third-party/claude-desktop/ssh-remote-sessions#inference-credentials-on-the-remote-host). For an Amazon Bedrock named profile, check [its requirements](/docs/third-party/claude-desktop/ssh-bedrock#amazon-bedrock-with-a-named-profile).
* **The inference endpoint is on the device itself**: point the app at an endpoint that the host can reach.

If `claudeCodeProcessWrapperEnabled` is on and a Linux or macOS host names no launcher, the card for a refused credential kind is `Your organization's launcher isn't set up on <host>` instead.

### Couldn't start Claude Code: No AWS config found

The card `Couldn't start Claude Code on <host>`, with `No AWS config found` in its details, means that Claude Desktop sees neither a `config` nor a `credentials` file in the host's AWS folder.

[Add the named profile on the host](/docs/third-party/claude-desktop/ssh-bedrock#set-up-the-profile-on-each-host), or make the files readable for the user's account, then have the user try again. If a launcher should start Claude Code, check that the host names one.

### Couldn't start Claude Code: no sign-in on the host

In Claude Desktop 20.12914.0 or later, if the host has no [AWS or Google sign-in that fits](/docs/third-party/claude-desktop/ssh-remote-sessions#sign-in-on-the-host-with-aws-or-google), the card `Couldn't start Claude Code on <host>` names the command to run there, or where to put the Google credentials file. Have the user do that, and then select **Try again**.

### Claude Code couldn't sign in to your model provider

The card `Claude Code on <host> couldn't sign in to your model provider` (in earlier versions, `to AWS`) means that Claude Code got no working credentials from the AWS or Google sign-in on the host, or that the provider refused the request.

1. In a terminal on the host, check that the AWS profile or the Google credentials file exists and has permission for your provider.
2. Sign in to AWS or Google on the host again.
3. Have the user select **Try again**.

### This session needs your organization's launcher

A launcher started this session, or the session that it was made from. To continue the session, make sure that the host still names the launcher and that `claudeCodeProcessWrapperEnabled` is on.

Claude Desktop shows this card only if a new session can use [an AWS or Google sign-in on the host](/docs/third-party/claude-desktop/ssh-remote-sessions#sign-in-on-the-host-with-aws-or-google). The user can select **New session**. The new session uses that sign-in, if the host has one.

In Claude Desktop 18.57950.1 or later, if the host's managed settings named the launcher that started the session and now name none, while `claudeCodeProcessWrapperEnabled` is on, the user sees the card `Continue without your organization’s launcher?` instead. If the user selects **Continue without launcher**, the session permanently moves to the AWS or Google sign-in on the host, outside any sandbox that the launcher set up.

## Setup on the host fails after SSH connects

If Claude Desktop can't place or start [the remote server or the engine](/docs/third-party/claude-desktop/ssh-remote-sessions#how-a-remote-session-works) on the host, select **View details** and match the code in square brackets or the start of the message. A cause with no card of its own appears under `Couldn't copy Claude Code to <host>` or `Couldn't install Claude Code on <host>`.

### SSH server and shell errors

* **`[SFTP_UNAVAILABLE]`**: enable `Subsystem sftp` in the host's `sshd_config`, or see [Hosts without SFTP](/docs/third-party/claude-desktop/ssh-hosts#hosts-without-sftp).
* **`[SFTP_NOT_STARTED]`** (`SFTP doesn't start on <host>`): in a terminal on the device, run `sftp` with the same host to see what stops it. Then check the settings and files that the message names, or see [Hosts without SFTP](/docs/third-party/claude-desktop/ssh-hosts#hosts-without-sftp).
* **`[SESSION_LIMIT]`** (`<host> allows too few SSH sessions per connection`): raise `MaxSessions` in the host's `sshd_config`, for example to OpenSSH's default of 10, and reload the SSH server. If the host must keep its limit, [use the device's OpenSSH client](/docs/third-party/claude-desktop/ssh-hosts#hosts-that-allow-one-session-per-connection).
* **`[EXEC_NO_INPUT]`** (`Commands on <host> get no input`): have the user keep their shell startup files on the host, such as `~/.bashrc` or `~/.zshenv`, from asking questions in non-interactive shells. If none asks, have the host's administrator let SSH commands receive input.

  To test a host, run `echo hi | ssh user@build01.corp.example.com cat` in a terminal on the device, with your own user and host. It prints `hi` if commands get input.

### Install errors

* **`[ENOSPC]` or `[EDQUOT]`**: a disk or quota is full. If the message starts with `Couldn't prepare the deploy locally`, free space on the device. Otherwise, free [enough space](/docs/third-party/claude-desktop/ssh-hosts#host-requirements) in the SSH user's home directory on the host.
* **`Unsupported remote platform`**: use a host with a [supported operating system and processor](/docs/third-party/claude-desktop/ssh-hosts#host-requirements).
* **`[CLI_NOT_RUNNABLE]`** (`Claude Code didn't run on <host>`): one cause is a glibc older than 2.17. Run `ldd --version` on the host to check.
* **`[NO_INSTALL_RESULT]`**: the install step printed no result. One cause is a home directory mounted `noexec`.
* **`[SERVER_NOT_RUNNABLE]` or `[SETUP_DIR_NOEXEC]`** (`Ask <host>'s administrator to let Claude's server run`): have the host's administrator make sure that the SSH user can run programs from `~/.claude/remote`. Causes include a home directory mounted `noexec`, security software on the host (for the first code), and a restricted login shell (for the second).

### Download errors

These errors mean that the device couldn't download the remote server (`(server binary)` in the message) or the engine (`(cli archive)`). If your network blocks `downloads.claude.ai`, allow it. If you can't, and your SSH hosts run Linux on x64 or arm64, install Claude Desktop with the [offline installer](/docs/third-party/claude-desktop/offline-installation#ssh-remote-sessions-with-the-offline-installer).

* **`[DOWNLOAD_BUSY]`** (`Try again in a few minutes`): if the error keeps coming back, check whether a proxy limits downloads from `downloads.claude.ai`.
* **`[DOWNLOAD_FAILED]`** (`Check your internet connection or ask your IT team to allow <address>`): check the device's connection. Do the same for `Couldn't prepare the deploy locally` with a network code such as `[ETIMEDOUT]`.
* **`[DOWNLOAD_BLOCKED]`** (`Check your proxy or firewall settings, or ask your IT team to allow <address>`): a proxy, a firewall, or the download server refused the download, for example with HTTP `403` or `407` or a certificate error.
* **`[DOWNLOAD_GOT_WEB_PAGE]`** (`Sign in to your network or ask your IT team to allow <address>`): a web page, such as the network's sign-in page or a proxy's block page, came back in place of the download.

## Errors with preinstalled programs

These errors appear on devices that have [`sshHostProgramsPreinstalled`](/docs/third-party/claude-desktop/ssh-hosts#preinstall-the-remote-server-and-claude-code-on-ssh-hosts) on.

### Ask your admin to set up Claude

The card `Ask your admin to set up Claude on <host>` says that the host lacks Claude Code or the SSH helper (the remote server), or `doesn’t have the version of Claude this app needs`.

1. Have the user select **View details**, then **Copy details**, and send you the text, which gives the missing versions. For Claude Code, it can give a range, and any version in the range works. If it names none, ask for `ssh.log` from the device's [logs directory](/docs/third-party/claude-desktop/data-storage#where-data-lives), which names each missing file.
2. [Install the missing versions on the host](/docs/third-party/claude-desktop/ssh-hosts#install-the-remote-server-and-claude-code-on-a-host).
3. Check that the SSH user can enter every parent folder.

### Ask your admin to check Claude's installation

The card `Ask your admin to check Claude’s installation on <host>` says `Claude is installed on this host but didn’t pass its startup check.`

Find the path and the reason in `ssh.log` in the device's [logs directory](/docs/third-party/claude-desktop/data-storage#where-data-lives). Then, as the SSH user, run the commands under **Check the result** in the [install steps](/docs/third-party/claude-desktop/ssh-hosts#install-the-remote-server-and-claude-code-on-a-host). Causes include the following:

* A file or a parent folder doesn't meet the [conditions for the installed files](/docs/third-party/claude-desktop/ssh-hosts#conditions-for-the-installed-files).
* The SSH user can't run the file, the build is for another processor or C library, or an application allowlist on the host doesn't trust the file yet.
* Claude Code reports a version that differs from its file's name.

### Connect to a Linux host that your organization has set up

The card says `Your organization allows SSH sessions only on Linux hosts it has set up for Claude.` Have the user connect to a Linux host where you preinstalled the programs. If the host already runs Linux, change the SSH user's login shell from PowerShell to another shell.

## Errors when a session starts or runs

The host's sandbox, its settings file, and the user's MCP servers can each cause an error after SSH connects.

### A required sandbox isn't available

Claude Code exits as it starts, because it requires a sandbox that isn't available on the host. The card's details give the reason.

* **`dependencies are missing` on a Linux host**: [check the host first](/docs/third-party/claude-desktop/code-sandbox#user-namespaces), then install the [sandbox dependencies](https://code.claude.com/docs/en/sandbox-setup#set-up-linux-and-wsl2), and have the user send a message in the session.
* **A Windows host**: use a macOS or Linux host, because Claude Code reports no sandbox on Windows.

Don't follow the hint `Set sandbox.failIfUnavailable=false to allow unsandboxed execution` if the details show it, because that switches the requirement off.

The requirement comes from [`sshHostSandboxUnavailable`](/docs/third-party/claude-desktop/ssh-policy#refuse-sessions-on-a-host-without-a-working-sandbox) set to `refuse` in your configuration, or from `sandbox.failIfUnavailable`. That setting can be in Claude Code settings on the host, server-managed settings, a gateway's `code` settings, or a policy helper's output.

### Git commands fail with Read-only file system

Have the user start a new session at the top of the repository. On a Linux host where [your policy's sandbox runs](/docs/third-party/claude-desktop/ssh-policy#sandbox-status-on-the-remote-host), Git commands in a session opened in a subfolder fail with a message such as `Unable to create '<path>/.git/index.lock': Read-only file system`.

> [!NOTE]
>
> These cases are covered elsewhere:
>
> * **An `allowedWorkspaceFolders` entry with `mode` set to `ro`**: see [Read-only folders on the remote host](/docs/third-party/claude-desktop/ssh-policy#read-only-folders-on-the-remote-host)
> * **A message with `unable to unlink old`**: see [Claude Code's sandbox troubleshooting](https://code.claude.com/docs/en/sandbox-troubleshooting#a-git-command-fails-with-unable-to-unlink-old)

### This message went without your MCP servers

With Claude Desktop 4.4212.0 or later and the device's OpenSSH client, the first message can wait up to ten seconds (`Setting up your MCP servers on <host>…`) for the local servers that the user added under **Settings > Developer**.

If the engine doesn't get them in time, the user sees `This message went without your MCP servers. If you need them, send it again once they're connected.` Have the user wait until Claude finishes responding before they resend it.

In Claude Desktop 20.10192.0 or later, the first message of a new session can also go out without a server that takes more than about five seconds to start. Claude can use that server's tools in a later message, once the server has connected. Where [tool search is off](/docs/third-party/claude-desktop/gateway-requirements#mcp-tool-search), and in earlier versions, the first message waits up to about 30 seconds for such a server.

### Claude Code fails to start because of the settings file on the host

The card `Couldn't start Claude Code on <host>` reads "Send the details to your IT team so they can fix the settings file on `<host>`." The remote server starts no new engines until `/etc/claude-desktop-ssh/settings.json` and the folders above it meet the conditions under [Set the time limit on the host](/docs/third-party/claude-desktop/ssh-disconnects#set-the-time-limit-on-the-host).

> [!WARNING]
>
> Don't run `chown` or `chmod` on the existing file, even where the details suggest it, because an account that has it open can still write to it.

Select **View details**, and go through these checks in order:

1. If only the file's contents are wrong, [write the file again](/docs/third-party/claude-desktop/ssh-disconnects#set-the-time-limit-on-the-host) with your own number, and stop here.
2. If the details name a file system, changing an owner or mode doesn't help. If they say that `/` or `/etc` is on that file system or shows uid 65534, or they name a 9p share, replacing the folder doesn't help either, so follow the details or [remove the file](/docs/third-party/claude-desktop/ssh-disconnects#set-the-time-limit-on-the-host), and stop here.
3. If the details mention the owner or mode of `/` or `/etc`, check whether an account other than root owned that folder or could write to it. If so, treat the host as compromised and stop this repair. Otherwise, fix the owner and mode of that folder alone, without `-R`. Leave every other folder that the details name as it is.
4. If the details mention any of the following, replace the whole `/etc/claude-desktop-ssh` folder, because another account may have been able to change what it holds:
   * An owner, a mode, a symbolic link, or a file system
   * That the file isn't a regular file
   * A file or folder outside `/etc/claude-desktop-ssh`, other than `/` and `/etc`

> [accordion] Replace the settings folder
>
> Read the [warning about lost turns](/docs/third-party/claude-desktop/ssh-disconnects#set-the-time-limit-on-the-host) first, because it applies to this repair too. Run the commands as root in a terminal on the host.
>
> 1. Make a new folder beside the old one, with your own number in place of 60:
>
>    ```bash theme={null}
>    case $(stat -f -c %t /etc) in ef53 | 58465342 | 9123683e | 2fc12fc1) ;; *) echo "these lines are not for this kind of /etc"; false ;; esac &&
>    mkdir -m 0755 /etc/claude-desktop-ssh.new &&
>    printf '%s\n' '{"unattendedLimitMinutes": 60}' > /etc/claude-desktop-ssh.new/settings.json &&
>    chmod 0644 /etc/claude-desktop-ssh.new/settings.json
>    ```
>
>    * If `mkdir` says that `/etc/claude-desktop-ssh.new` exists, rename that folder and run the commands again.
>    * If the commands print `these lines are not for this kind of /etc`, stop. On an overlay or a share, as in most running containers, `mv` can copy and delete the folder instead of renaming it. Rebuild the image, or remake that layer, so that root makes the folder and its files as at the first setup.
>
> 2. If you want no limit, run `rm -f /etc/claude-desktop-ssh.new/settings.json`.
>
> 3. If your administrators keep other files in the old folder, put them into `/etc/claude-desktop-ssh.new` now, from your own copies and not from the old folder.
>
> 4. Swap the folders. The old one is kept as `/etc/claude-desktop-ssh.old`:
>
>    ```bash theme={null}
>    test -d /etc/claude-desktop-ssh.new &&
>    mv -fT /etc/claude-desktop-ssh /etc/claude-desktop-ssh.old &&
>    mv -fT /etc/claude-desktop-ssh.new /etc/claude-desktop-ssh && echo swapped
>    ```
>
>    * If the commands print neither `swapped` nor an error, the new folder wasn't there. Repeat every step from step 1.
>    * If `mv` can't overwrite `/etc/claude-desktop-ssh.old`, rename that folder and run the three lines again.
>    * If `mv` says `Device or resource busy`, unmount what is mounted on the folder, take it out of `/etc/fstab`, and run the three lines again.
>    * If `mv` says that there is no `/etc/claude-desktop-ssh`, run the last line.
>
> 5. Restart any container or sandbox into which the folder is mounted.
>
> To remove the old folder, as root:
>
> 1. If `ls -ld /etc/claude-desktop-ssh.old` shows a link, run `rm /etc/claude-desktop-ssh.old`, with no slash at the end, and skip the remaining steps.
> 2. Close the folder to other accounts with `[ ! -L /etc/claude-desktop-ssh.old ] && chown root:root /etc/claude-desktop-ssh.old && chmod 0700 /etc/claude-desktop-ssh.old`.
> 3. Unmount whatever `grep ' /etc/claude-desktop-ssh\.old' /proc/self/mountinfo` lists. Otherwise, removing the folder empties those mounts.
> 4. Once you no longer need the folder, and after the host's next restart, run `rm -rf -- /etc/claude-desktop-ssh.old`.

## Resume is missing or fails on an SSH host

If `/resume` is missing from the slash menu, check the following:

* The device has the [Claude Desktop version that `/resume` requires](/docs/third-party/claude-desktop/ssh-bedrock#resume-a-session-that-is-saved-on-the-host).
* The device [sends requests straight to Amazon Bedrock](/docs/third-party/claude-desktop/ssh-bedrock#where-resuming-a-saved-session-is-available). If it doesn't, users can run `claude --resume` in a terminal on the host.
* On a version before 18.19841.0, the user is in a new session and hasn't sent a message yet.

### The list of saved sessions fails to load

* **`Your organization's settings don't allow resuming sessions from this host or folder.`** Check that `sshHostAllowlist` allows the host, that `allowedWorkspaceFolders` allows the folder, and that the credential kind [works on a remote host](/docs/third-party/claude-desktop/ssh-remote-sessions#inference-credentials-on-the-remote-host).
* **`Can't list this host's sessions.`** The host doesn't [hold the session to Amazon Bedrock](/docs/third-party/claude-desktop/ssh-bedrock#where-resuming-a-saved-session-is-available). Check first whether its managed settings lack both `"parentSettingsBehavior": "merge"` and an `allowedProviders` list. For other causes, [check the log](#find-why-resume-refuses-a-host).
* **`Sessions on this host can't be listed.`** The device or the host doesn't [qualify](/docs/third-party/claude-desktop/ssh-bedrock#where-resuming-a-saved-session-is-available), for example because the host runs Windows. For other causes, [check the log](#find-why-resume-refuses-a-host).
* **`Couldn't load sessions from the host.`** The connection is down, or the host gave no usable answer. Have the user select **Try again**. If the message returns, [check the log](#find-why-resume-refuses-a-host), and check that any launcher [answers correctly and in time](/docs/third-party/claude-desktop/ssh-bedrock#resume-through-a-corporate-launcher).

### A saved session is missing from the list

If the list is empty (`No Claude Code sessions found in this folder on the host.`) or lacks a session, check for these causes:

* Claude Desktop already has the session for this host, in the sidebar or archived.
* The session was saved for another folder, even a subfolder. The list covers the real path of the folder that the user picked, and that folder's Claude Code worktrees.
* A program started the session, for example with `claude -p`.
* The folder has many newer session files, or the session's file is over 64 MiB, is too slow to check, or holds another provider's reply. The user can see `Only recent sessions that ran on Amazon Bedrock are listed.` Have them resume the session in a terminal on the host.

### The selected session fails to resume

A failure at the first message can appear on the card `Couldn't start Claude Code on <host>`. If the card is titled `Something went wrong`, have the user try again to see the reason.

* **`Couldn't resume that session.`** Check the [conditions for resuming](/docs/third-party/claude-desktop/ssh-bedrock#where-resuming-a-saved-session-is-available).

* **`This session can only continue on Amazon Bedrock.`** (`Claude Code wasn't started, because this session can only continue on Amazon Bedrock.`) Check that the device, the host, and the session file still meet the [conditions for resuming](/docs/third-party/claude-desktop/ssh-bedrock#where-resuming-a-saved-session-is-available).

* **`That session's file is missing or didn't pass a safety check.`** Check that the file exists under `~/.claude/projects` on the host, and check its [owner and mode](/docs/third-party/claude-desktop/ssh-bedrock#security-limits-of-a-resumed-session).

* **`The host says that another user owns or can change that session's file`**: check the file's owner and mode under `~/.claude/projects`. For example, `sudo claude` wrote the file as root, or its mode is `0664`.

* **`This session's file or folder on the host is missing or didn't pass a safety check.`** Check that the folder that the session ran in exists and that the SSH user can enter it. Then check that the file exists under `~/.claude/projects`, and check its owner and mode.

  At the first message, Claude Desktop checks the session's files again, and refuses one that records a deferred tool call. The details read `Claude Code wasn't started, because this session's file on the host couldn't be checked, can be changed by another user, or holds a command that would run by itself.`

* **`Claude Code on <host> had no working credentials`**: have the user sign in again on the host, for example to the company sign-in behind the launcher's credential, then select **Try again**.

* **`A check on the host didn't finish.`** (`Claude Code wasn't started, because a check on the host didn't finish.`) Have the user try again. If the message returns and you have a launcher, [check the launcher](/docs/third-party/claude-desktop/ssh-bedrock#resume-through-a-corporate-launcher).

* **`Resumed sessions need Amazon Bedrock's own address, which isn't set on the host.`** Before Claude Desktop 19.9903.0, the message starts `A resumed session can only use Amazon Bedrock's own address`. Apply the fix that matches, or have the user start a new session or resume this one in a terminal on the host:
  * If the launcher points requests at a proxy or gateway, have it send resumed sessions to Amazon Bedrock's own address.
  * If `AWS_ENDPOINT_URL`, `AWS_ENDPOINT_URL_BEDROCK`, or `AWS_ENDPOINT_URL_BEDROCK_RUNTIME` in the SSH user's environment on the host isn't an Amazon Bedrock endpoint, unset the variable.
  * Don't widen `allowedProviders` in the host's managed settings unless a new session fails too. In that case, add the provider in use to the list, and no provider other than `bedrock` and `mantle`.

### Find why resume refuses a host

For a Linux or macOS host, open `main.log` in the device's [logs directory](/docs/third-party/claude-desktop/data-storage#where-data-lives), and find the newest line that contains `[SSH] Whether conversations on <host> may be resumed here:`. Before Claude Desktop 18.19841.0, look for `[SSH] Whether Claude Code on <host> goes to Amazon Bedrock and is held to it:`.

The line's last word gives the result:

| The line ends in | What it means |
| - | - |
| `bound` | The host qualifies |
| `other_provider` | Claude Code on the host, started through the launcher if there is one, names a provider other than Amazon Bedrock |
| `no_list_in_force` | No provider list is in force on the host: its managed settings lack both `"parentSettingsBehavior": "merge"` and an `allowedProviders` list, or a launcher doesn't pass on every option |
| `wider_list_in_force` | The `allowedProviders` list in the host's managed settings holds more than `bedrock` and `mantle` |
| `install_lacks_launcher`, `host_goes_by_launcher`, `launcher_file` | The host has a launcher that locates Claude Code itself |
| `install_lacks_bedrock` | The device isn't set up to send requests straight to Amazon Bedrock |
| `preinstalled` | The device has `sshHostProgramsPreinstalled` on |
| `credential_stays_here` | The credential kind doesn't [work on a remote host](/docs/third-party/claude-desktop/ssh-remote-sessions#inference-credentials-on-the-remote-host), and the host's managed settings name no launcher |
| `timed_out`, `silence` | The host or the launcher took too long to answer |
| `run_failed`, `not_json`, `too_much` | `claude auth status --json` exited with an error, or printed something other than its answer |
| `launcher_not_told` | The host's managed settings can't be read, the launcher that they name can't be used, or the host gave no answer about it |
| `lost`, `no_claude_code`, `launcher_file_not_told` | The connection dropped, or the host didn't say yet which Claude Code or launcher it has. Have the user try again |