# Prepare Windows devices for SSH remote sessions
Source: https://claude.com/docs/third-party/claude-desktop/ssh-windows

Set up Microsoft OpenSSH, Git for Windows, or a per-user OpenSSH client for SSH remote sessions from Windows devices

A Windows device connects to the host of an [SSH remote session](/docs/third-party/claude-desktop/ssh-remote-sessions) through an OpenSSH client or Claude Desktop's built-in SSH client. The [settings for the SSH client](/docs/third-party/claude-desktop/ssh-clients) apply to Windows devices too.

## Prepare Windows devices for the OpenSSH client

With Claude Desktop 4.16336.0 or later, a Windows device uses its OpenSSH client for new hosts by default. Hosts that the device already connects to [stay on the built-in client](#when-windows-devices-use-the-built-in-client). Earlier versions default to the built-in client for every host.

1. Choose a client with [`sshTransport`](/docs/third-party/claude-desktop/configuration#sshtransport):
   * **OpenSSH for new hosts and new PCs**: leave the key unset.
   * **OpenSSH for every host**: set the key to `system-openssh`.
   * **The built-in client for every host**: set the key to `builtin`. If `sshClientPath` starts with `%LOCALAPPDATA%\`, remove `sshClientPath`, or SSH connections fail.
2. Unless you chose `builtin`, check the [OpenSSH client requirements](#openssh-client-requirements-on-windows) and decide whether to allow [saved passwords](#saved-passwords).
3. If you set `sshTransport`, [deliver the setting](#deliver-the-sshtransport-setting).

### Deliver the sshTransport setting

If you use a [bootstrap server](/docs/third-party/claude-desktop/bootstrap) or the Enterprise Admin Console, set your `sshTransport` and `sshClientPath` values there, not only in the registry. An available bootstrap response or the console's configuration replaces both registry values, even if it leaves the keys out.

Values from the server or the console also reach the macOS and Linux devices that it serves. On those devices, `builtin` switches to the built-in client, and a Windows path in `sshClientPath` makes SSH connections fail.

* **Bootstrap server**: return values that are meant for Windows only to Windows devices. If a response leaves out one of these keys and the registry sets it, Claude Desktop 4.29.0 or later writes `the device profile sets` and the key's name to `ssh.log` in the [logs directory](/docs/third-party/claude-desktop/data-storage#where-data-lives).
* **Enterprise Admin Console**: a client that isn't Microsoft's, or a path that starts with `%LOCALAPPDATA%\`, doesn't connect when it comes from the console. See [Devices that move to an admin console organization](/docs/third-party/claude-desktop/ssh-access#devices-that-move-to-an-admin-console-organization).

An open app applies an `sshTransport` change in the registry at its next configuration check. From a bootstrap server or the console, an open app applies a new value only if it is `builtin`, once two configuration checks in a row return it. Other values apply, at the latest, once the app has been reopened and has downloaded the configuration.

To apply a change at once on a Windows device, have the user quit and reopen Claude Desktop, because a connected host keeps its client until the connection drops, which can take days. The reopened app can [fail to rejoin the engine](/docs/third-party/claude-desktop/ssh-disconnects#reconnect-to-a-running-session), and a turn that still runs on the host is then cut short.

Going back to `builtin` undoes nothing that was written while the OpenSSH client was in use. Saved passwords, new entries in the user's `known_hosts` file, and [tightened access lists on key files](#check-key-files) stay.

## OpenSSH client requirements on Windows

The device needs a usable OpenSSH client, and your security software has to let that client run.

### Check the client version

Unless you set [`sshClientPath`](/docs/third-party/claude-desktop/configuration#sshclientpath), a usable client is Microsoft OpenSSH (Win32-OpenSSH) 9.4 or later.

1. Signed in as the user, run `ssh -V` in a Command Prompt window. Look for a version that starts with `OpenSSH_for_Windows_` and is 9.4 or later.
2. If you see anything else, run `ssh.exe -V` in `%SystemRoot%\System32\OpenSSH`, and then in `%ProgramFiles%\OpenSSH`. Claude Desktop uses the first usable client on the `PATH`, then in those folders in that order.

If you set `sshClientPath`, check that program instead. With `sshTransport` set to `system-openssh`, the program can also be [a client that isn't Microsoft's](#use-the-openssh-client-of-git-for-windows).

### Install a usable client

If a device has no usable client, install one:

1. Add the **OpenSSH Client** optional feature in Windows and install pending Windows updates, or install [Microsoft's newer build](https://learn.microsoft.com/en-us/troubleshoot/windows-server/system-management-components/upgrade-in-box-openssh-to-latest-openssh-release).
2. Check the version again, then have the user quit and reopen Claude Desktop.
3. To [move the hosts that the device already uses](#move-a-host-to-the-openssh-client) to the new client, set `sshTransport` to `system-openssh`.

### Allow the programs in application control

Allow these programs in your application control policy:

* **The OpenSSH client**: allow the `ssh.exe` that the [version check](#check-the-client-version) found, and the `ssh-keygen.exe` beside it.
* **Claude Desktop's sign-in helpers**: allow `claude-ssh-askpass.exe`, `claude-ssh-broker.exe`, and `claude-ssh-proxy.exe` by their publisher, `Anthropic, PBC`, because their folder changes with each update. Let the rule match any product name and any file version.

If [Windows refuses to start the helpers](/docs/third-party/claude-desktop/ssh-troubleshooting#this-computer-won%E2%80%99t-start-claude%E2%80%99s-ssh-sign-in-helper), `ssh` can't show its prompts, and it refuses a host whose key isn't on record.

### Allow the programs in firewalls and endpoint security

Allow `ssh.exe` outbound wherever you allow Claude Desktop. If `ssh.exe` starts but can't reach the network, its connections fail or time out, and the built-in client doesn't take over. The error points to the network or the host, not to `ssh.exe`.

Until you can allow `ssh.exe`, [set `sshTransport`](#deliver-the-sshtransport-setting) to `builtin` for Windows devices only. The session's terminal stays blocked, because it runs `ssh.exe` with either client.

If your security software blocks a sign-in helper after a Claude Desktop update, see [Endpoint security software](/docs/third-party/claude-desktop/installation-troubleshooting#endpoint-security-software).

### Check key files

`ssh` ignores a private key file that any account but the user, SYSTEM, or Administrators can read. After a sign-in fails because of such a file, Claude Desktop tightens the file's access list where it can, and connects again. `ssh.log` records the list before and after.

> [accordion] PuTTY key files (.ppk)
>
> `ssh` doesn't read `.ppk` files. If a connection's identity file in the app is a `.ppk` file, Claude Desktop 18.35363.0 or later gives `ssh` a copy in OpenSSH format, unless that file keeps the host [on the built-in client](#when-windows-devices-use-the-built-in-client).
>
> Claude Desktop keeps the copy in the `ssh\ppk-keys` folder of its [application-data directory](/docs/third-party/claude-desktop/data-storage#where-data-lives) for as long as a saved connection names the `.ppk` file. Only the user, SYSTEM, and Administrators can open the copy. If the key has a passphrase, the copy is encrypted with the same passphrase. Otherwise, the copy isn't encrypted.
>
> In these cases, Claude Desktop doesn't convert the key. Export it in OpenSSH format, and have the user select the exported file as the connection's identity file.
>
> * The key has no passphrase, and its file is on a network share, on a different drive from the application-data directory, or encrypted by Windows.
> * Only `~/.ssh/config` names the file.
> * The device runs a version of Claude Desktop before 18.35363.0.

### Check SSH configuration files

Connections fail if `ssh` rejects the user's `~/.ssh/config`. To test the file, run `ssh -G build01.corp.example.com` with your own host, as the user in a Command Prompt window. Use the client's full path if it isn't the first `ssh` on the `PATH`. If `ssh` accepts the file, it prints the host's settings.

## Sign-ins with the OpenSSH client on Windows

With the OpenSSH client, a Windows device signs in at least twice each time it connects or reconnects, and once more for each terminal. A Windows host needs at least one more sign-in each time.

* **Login limits**: the sign-ins stay open together, so leave room for them in any per-user login limit on the host.
* **Load balancers and round-robin DNS**: send all connections from one device to the same machine.
* **Prompts**: Claude Desktop repeats a typed password or key passphrase for the other sign-ins of that connection. A host that asks for a one-time code, a push approval, or a security key touch asks again at each sign-in.

### Saved passwords

When the session's host asks for the account password, the sign-in dialog has a **Remember password for `<host>`** checkbox.

To turn off saved passwords, set [`disableSshSavedPasswords`](https://code.claude.com/docs/en/desktop#managed-settings) to `true` before devices start to use the OpenSSH client. Follow [Add a key to Claude Code managed settings](/docs/third-party/claude-desktop/ssh-access#add-a-key-to-claude-code-managed-settings) to put the setting on the device. Neither the Enterprise Admin Console nor a bootstrap server can deliver the setting.

With the setting on, the dialog has no checkbox, and the app doesn't use saved passwords when it connects to a host. The setting doesn't delete those passwords.

> [accordion] Delete a saved password
>
> Have the user follow these steps:
>
> 1. In the [environment picker](https://code.claude.com/docs/en/desktop#start-a-session), hover over the connection and click its gear icon.
> 2. Click **Edit connection…** if it appears.
> 3. Next to **Password saved**, click **Forget**.
>
> Removing the connection in the app also deletes its saved password, unless another connection in the app has the same **SSH host** and **SSH port**.
>
> If **Forget** is hidden on a version before Claude Desktop 18.19841.0, have the user remove the connection instead, or update Claude Desktop if the connection comes from `sshConfigs`.

## When Windows devices use the built-in client

With `sshTransport` unset or `auto`, a host that the device has reached only with the built-in client stays on that client, unless the cause was [temporary](#other-cases-that-use-the-built-in-client). A device with no usable OpenSSH client and no `sshClientPath` uses the built-in client for every connection, whatever `sshTransport` says.

The built-in client's [host key check](/docs/third-party/claude-desktop/ssh-clients#host-key-checks-with-the-built-in-client) reads the user's `known_hosts` file alone, not the system-wide one or a `RevokedHostKeys` file. To use `ssh`'s own check, [move hosts to the OpenSSH client](#move-a-host-to-the-openssh-client).

> [accordion] Other cases that use the built-in client
>
> With `sshTransport` unset or `auto`, the app also uses the built-in client in these cases, and in those under [Choose the SSH client](/docs/third-party/claude-desktop/ssh-clients#choose-the-ssh-client):
>
> * The host's identity file in the app is a PuTTY `.ppk` file that the built-in client can read, such as a version 2 RSA key with no passphrase.
> * The host asks for a password or a one-time code while a user waits, and Windows doesn't let the app start its sign-in helper.
> * `sshClientPath` names a client that isn't Microsoft OpenSSH 9.4 or later, and doesn't [start with `%LOCALAPPDATA%\`](#use-an-openssh-client-installed-per-user). The app still runs that program to read the user's SSH configuration and to run the session's terminal.
>
> These cases are temporary, and don't keep a new host on the built-in client:
>
> * The configuration from the Enterprise Admin Console or a bootstrap server hasn't loaded yet at this launch. If your bootstrap response sets `system-openssh`, set it in the registry too, so that it applies in this case.
> * The app can't read its record of earlier connections.
> * Windows won't start `ssh.exe`, or the program in `sshClientPath` gives no answer.

> [accordion] Find which client connected
>
> Search `ssh.log` in the [logs directory](/docs/third-party/claude-desktop/data-storage#where-data-lives) for `master ready for` (the OpenSSH client) or `[SSH2Connection] Connected to` (the built-in client). If both appear for one connection, the later one counts.
>
> For the reason, search for `this connection attempt uses`. For example, that line ends with `host_kept` for a host already in use.

### Move a host to the OpenSSH client

On a device with a usable OpenSSH client, set `sshTransport` to `system-openssh`. After one connection succeeds with that setting, earlier use doesn't keep any host on the built-in client, even if you remove the setting. Users can't move a host by editing its saved connection, or by removing the connection and adding it again at the same address.

A host that is given a jump host also moves, at its first connection after the user quits and reopens Claude Desktop. Until then, the built-in client connects to the host without the jump host.

## Use the OpenSSH client of Git for Windows

With Claude Desktop 3.6556.1 or later, you can name an OpenSSH client that isn't Microsoft's, such as the `ssh.exe` of Git for Windows. Placing that client first on the `PATH` never lets it make the connection. Name another client only on devices with one user, not on devices that several users share.

1. Install the client before you deliver the settings. On a device that lacks the file, every SSH connection fails, and the built-in client doesn't take over.
2. In your application control policy, allow the client, the `ssh-keygen.exe` beside it, and the [sign-in helpers](#allow-the-programs-in-application-control).
3. In [machine policy](/docs/third-party/claude-desktop/mdm#4-deploy-the-configuration) (`HKLM\SOFTWARE\Policies\Claude`), set [`sshClientPath`](/docs/third-party/claude-desktop/configuration#sshclientpath) to the client's absolute path and [`sshTransport`](/docs/third-party/claude-desktop/configuration#sshtransport) to `system-openssh`.
4. If you use a bootstrap server, [return both settings](#deliver-the-sshtransport-setting) to Windows devices. A response that leaves out `sshClientPath` cancels your choice of client.

The client makes the connection only if both settings are in place and all of these conditions hold:

* **Folder**: the client is an `.exe` file under Program Files or Program Files (x86). With Claude Desktop 4.4212.0 or later, the path must still resolve to one of those folders with every link and junction followed. For `AppData\Local`, see [Use an OpenSSH client installed per user](#use-an-openssh-client-installed-per-user).
* **Version**: the client is OpenSSH 8.5 or later and accepts the options that Claude Desktop passes, as a current Git for Windows does. To see the version, run the client with `-V` in a Command Prompt window, for example `"C:\Program Files\Git\usr\bin\ssh.exe" -V`.
* **Source of both settings**: both values come from machine policy, or from the bootstrap server that machine policy names. Values from a user's own configuration file or from `HKCU` don't count. Neither do values from an admin console organization that a user's own sign-in points the device to.

### SSH files and prompts with a named client

With a client that isn't Microsoft's, plan for these differences:

* **SSH files**: the client uses the `.ssh` folder of the user's Windows profile. Git Bash can use another folder, so a key or `known_hosts` entry that works in Git Bash can be missing for Claude Desktop. For system-wide settings, the client reads `etc\ssh` under Git's folder, not `%ProgramData%\ssh`.
* **Prompts**: Claude Desktop asks for a password, a one-time code, or a key passphrase only on a direct connection. A connection is direct if the SSH configuration gives the host no jump host, `ProxyCommand`, `KnownHostsCommand`, `PKCS11Provider`, or `SecurityKeyProvider`, and has no `Match exec` line. Prompts also need a working `ssh-keygen.exe` beside the client.

When Claude Desktop can't ask, only an SSH key that needs nothing typed signs in. A sign-in that needs a prompt fails with the card "Ask your IT team about your organization's SSH program", and `ssh.log` names the cause.

### Find why a named client fails

If `sshTransport` is `system-openssh` and a [condition](#use-the-openssh-client-of-git-for-windows) doesn't hold, connections fail with the card [Ask your IT team to fix the configured SSH program](/docs/third-party/claude-desktop/ssh-troubleshooting#ask-your-it-team-to-fix-the-configured-ssh-program). Select **View details** and read the `Claude needs:` line. If that line is missing or names only Microsoft's OpenSSH, read `ssh.log` in the [logs directory](/docs/third-party/claude-desktop/data-storage#where-data-lives).

With `system-openssh` and a named client, the built-in client tries the connection only if the named file exists but Windows won't start it, or it gives no answer when Claude Desktop tests it.

## Use an OpenSSH client installed per user

With Claude Desktop 4.4212.0 or later, you can name an OpenSSH client under each user's `AppData\Local` folder, such as a per-user copy of Git for Windows. Use a per-user client only on devices with one user, not on devices that several users share.

> [!WARNING]
>
> Install the client under Program Files where your packaging allows it. Under `AppData\Local`, the user, and any program that runs as the user, can replace the client and the files that it loads. On these devices, the user can get around `sshClientPath` and `sshHostAllowlist`. A replaced client also sees SSH passwords and key passphrases, saved passwords included, and everything that the session sends and receives.

1. Install the client, and update Claude Desktop. Versions before 4.4212.0 reject a per-user path, and every SSH connection on the device fails.
2. In your application control policy, allow the client and the `ssh-keygen.exe` beside it.
3. In machine policy (`HKLM\SOFTWARE\Policies\Claude`), set [`sshTransport`](/docs/third-party/claude-desktop/configuration#sshtransport) to `system-openssh`. Set [`sshClientPath`](/docs/third-party/claude-desktop/configuration#sshclientpath) to a path that starts with `%LOCALAPPDATA%\`, such as `%LOCALAPPDATA%\Programs\Git\usr\bin\ssh.exe`. Write it as `REG_SZ`, not `REG_EXPAND_SZ`.
4. Read the path back from the registry, and check that your tool didn't expand the variable.
5. If you use a bootstrap server, [return both settings](#deliver-the-sshtransport-setting) to Windows devices only. In JSON, write each backslash twice.

The client makes the connection only if it meets the **Version** and **Source of both settings** [conditions for Git for Windows](#use-the-openssh-client-of-git-for-windows), and all of these conditions too:

* **Value in machine policy**: machine policy holds the unexpanded path as a `REG_SZ` value. Claude Desktop accepts the value from a bootstrap response only if machine policy has the same value, character for character. It rejects a value from an [admin console organization](/docs/third-party/claude-desktop/admin-console), even if machine policy has the same value.
* **Real location**: with every link and junction followed, the path resolves to a file in `AppData\Local` under the signed-in user's profile folder. Claude Desktop checks where the client is, not who can write to its folder, so make sure that no other user can.
* **No administrator rights**: Claude Desktop runs without administrator rights.

The differences in [SSH files and prompts](#ssh-files-and-prompts-with-a-named-client) apply to a per-user client too.

After you change or remove the path, have users quit and reopen Claude Desktop, because a running app can keep using the old client. If the client's folder name contains a version number, change the path in machine policy and the bootstrap response together at each upgrade.

### Find why a per-user client fails

If a [condition](#use-an-openssh-client-installed-per-user) doesn't hold, or `sshTransport` is unset, `auto`, or `builtin`, connections fail with the card [Ask your IT team to fix the configured SSH program](/docs/third-party/claude-desktop/ssh-troubleshooting#ask-your-it-team-to-fix-the-configured-ssh-program). Select **View details** and read the `Claude needs:` line. If the card has no such line, read the `ssh:` line:

* **The line shows `%LOCALAPPDATA%`**: Claude Desktop rejected the value. For the cause, find the last line with `sshClientPath begins with` in `ssh.log` in the [logs directory](/docs/third-party/claude-desktop/data-storage#where-data-lives).
* **The line shows a path without the variable**: the user has no `.exe` file at that path.

A path in another account's folder, such as `C:\Windows\System32\config\systemprofile`, means that the tool that wrote the value expanded the variable.

> [accordion] Administrator rights, moved profiles, and blocked clients
>
> * **Administrator rights**: Claude Desktop has these rights when it is started as administrator, under the built-in Administrator account, and for an administrator on a device with User Account Control turned off. It can also have them when a service, a scheduled task, or an SSH session starts it.
> * **Moved or mounted profiles**: Claude Desktop looks in `AppData\Local` under the user's profile folder, even if `LOCALAPPDATA` points elsewhere. It refuses a profile folder that is a UNC path. If you use profile containers, test one device first.
> * **A blocked client**: if application control blocks the client, the built-in client tries the connection, and `ssh.log` says that the program gave no answer. If the `ssh-keygen.exe` beside the client is blocked too, the connection fails.