# Show a status line
Source: https://claude.com/docs/third-party/claude-desktop/status-line

Show a status line above the message box in Claude Desktop on 3P: one line of your organization's own text, such as budget used, from a program you install

The status line is one line of your organization's own text, such as budget used or a data-handling label, above the message box in the Claude and Code tabs. [Claude Desktop on third-party (3P)](/docs/third-party/claude-desktop/overview) runs a program that you install on the user's device and shows the first line the program prints.

![The Claude Desktop message box. Above it, right-aligned in small gray text, a ten-square bar and the words 82% of \$500 used this month. The first eight squares and the 82% are colored.](https://mintcdn.com/claude-ai/_XP3pgAHpW92TgGc/images/third-party/status-line-budget.png?fit=max\&auto=format\&n=_XP3pgAHpW92TgGc\&q=85\&s=1b85b3f879c80bb9cd03b7c192bf92fd)

A status line that shows budget use, with made-up data.

> [!NOTE]
>
> These cases are covered on other pages:
>
> * **A notice across the top of the app window, with no program to install**: set the [`banner`](/docs/third-party/claude-desktop/configuration#banner) key
> * **A message that each user can close, on the start screen or in a dialog**: set the [`organizationAnnouncement`](/docs/third-party/claude-desktop/configuration#organizationannouncement) key
> * **Your own message when your gateway blocks a user at a spend limit**: see [Block requests at a spend limit](/docs/third-party/claude-desktop/gateway-spend-limits#block-requests-at-a-spend-limit)

## Turn on the status line

The status line requires Claude Desktop 4.4212.0 or later and is off until you set the [`sessionStatusLine`](/docs/third-party/claude-desktop/configuration#sessionstatusline) key.

**1. Install the program**

Put the program where users can't change it. Claude Desktop runs it only from a location that meets these rules:

* **macOS and Linux**: root owns the file and every parent folder, with no write access for group or others, and the path isn't under `/home`, `/net`, or `/Volumes`
* **Windows**: the file is under `Program Files` or `Program Files (x86)` on the drive where Windows is installed

To try the [macOS and Linux sample](#sample-status-line-programs) on a test device, save it as `status-line` and run these commands in your terminal:

```bash theme={null}
sudo mkdir -p /opt/example/bin
sudo cp status-line /opt/example/bin/status-line
echo "410 500" | sudo tee /opt/example/budget.txt
sudo chown -R 0:0 /opt/example
sudo chmod 755 /opt/example /opt/example/bin /opt/example/bin/status-line
sudo chmod 644 /opt/example/budget.txt
```

**2. Set the key**

Set the key's `command` field to the program's full path, with no arguments or shell syntax:

```json theme={null}
{ "sessionStatusLine": { "command": "/opt/example/bin/status-line" } }
```

In JSON, double each backslash in a Windows path:

```json theme={null}
{ "sessionStatusLine": { "command": "C:\\Program Files\\Example\\status-line.ps1" } }
```

Add the key to the same [configuration source](/docs/third-party/claude-desktop/configuration-format#which-configuration-source-applies-on-a-device) as your other keys.

* **macOS profile or Windows registry**: write the value as a [JSON string](/docs/third-party/claude-desktop/configuration-format#value-types-in-a-profile-or-registry-policy)
* **Bootstrap server**: the key applies after the user approves it in a dialog, unless the device [trusts the server's values without prompting](/docs/third-party/claude-desktop/bootstrap#keys-that-require-user-consent)

If one configuration serves several operating systems, such as a bootstrap server's response, add `platformOverrides` with a `command` under `win32` (Windows), `darwin` (macOS), or `linux`. In a macOS profile, a Windows registry policy, or the [Linux configuration file](/docs/third-party/claude-desktop/configuration-format#the-linux-configuration-file), set only `command`. Versions before 4.16336.0 reject the whole key when it contains `platformOverrides`, and show no status line, so add `platformOverrides` only after every device has updated. The top-level `command` is required and runs on any system you don't list:

```json theme={null}
{
  "sessionStatusLine": {
    "command": "/opt/example/bin/status-line",
    "platformOverrides": {
      "win32": { "command": "C:\\Program Files\\Example\\status-line.ps1" }
    }
  }
}
```

**3. Restart Claude Desktop and check the line**

Quit and reopen Claude Desktop, then open an existing session, or start a new one and send a message. The line appears above the message box.

On Claude Desktop 4.16336.0 or later, if [`inferenceModelPricingEnabled`](/docs/third-party/claude-desktop/configuration#inferencemodelpricingenabled) is also on, the status line replaces the "Session cost (estimate)" line.

## Write the status line program

Claude Desktop starts the status line program with no arguments and no window, as the user who runs Claude Desktop.

* **File type**: on macOS and Linux, an executable file, such as a compiled program or a script that starts with `#!`. Claude Desktop doesn't check the interpreter that a `#!` line names, so also install that interpreter where users can't change it. Python also runs code from the user's folders unless you start it with `-I`, for example `#!/usr/bin/python3 -I`. On Windows, an `.exe` file or a `.ps1`, `.cmd`, or `.bat` script.

* **Input**: one line of JSON on standard input, with the session ID, the model, and the [session cost](#session-cost-in-the-status-line-input). A field with no value is left out, so handle a missing `model` or `cost`. Later versions can add fields, so ignore any that the program doesn't use. Don't build a file path from these values.

  ```json theme={null}
  {"session_id":"local_1f0c2a9e-7b3d-4c58-9a16-5e2d8b40c7f3","model":{"id":"claude-sonnet-5","display_name":"Claude Sonnet 5"},"cost":{"total_cost_usd":1.24}}
  ```

* **Output**: the first non-empty line of standard output, read as UTF-8, up to 200 characters. Markup and links show as plain text. A line wider than the message box ends in "…" and shows in full on hover.

* **Colors**: text is gray by default. ANSI codes `31` to `36` and `91` to `96` show red, green, yellow, blue, magenta, and cyan, and `0` or `39` returns to gray. Other colors show gray, and codes such as bold have no effect.

* **Paths**: the working directory is `/` (`System32` on Windows). `PATH` is `/usr/bin:/bin:/usr/sbin:/sbin`, or the System32, Windows, and Windows PowerShell folders on Windows, so call other tools by their full path.

* **Environment**: the app's variables, minus `ANTHROPIC_*`, `CLAUDE_*`, `ELECTRON_*`, `GIT_*`, and variables that change which code a program loads, such as `PYTHONPATH` or `LD_LIBRARY_PATH`.

* **Time limit**: 10 seconds, after which Claude Desktop stops the program and anything it started.

### Session cost in the status line input

`cost.total_cost_usd` is the session's estimated cost so far. Claude Desktop sends it only while [`inferenceModelPricingEnabled`](/docs/third-party/claude-desktop/configuration#inferencemodelpricingenabled) is on and the session has an estimate. The value is a number in US dollars with up to six decimal places and no exponent. It's for display only and can differ from your provider's bill.

* **Source**: Claude Desktop's own sum for the session, added up on the user's device. It covers sessions in the Claude and Code tabs, including [Code sessions over SSH](/docs/third-party/claude-desktop/ssh-remote-sessions). With no status line set, the built-in "Session cost (estimate)" line above the message box shows the same sum.
* **Models with no price**: a model ID that can't be matched to a Claude model, such as an opaque gateway alias, adds nothing to the sum. After you give that ID a rate in [`inferenceModelPricing`](/docs/third-party/claude-desktop/configuration#inferencemodelpricing), only its later usage counts. The input doesn't show that the sum is partial.
* **Missing `cost`**: don't show \$0. Check for each of these causes:
  * `inferenceModelPricingEnabled` is off
  * The session has no priced estimate yet, such as before Claude Desktop records the cost of the session's first turn or when the session has used only models with no price
  * Claude Desktop [couldn't read its usage ledger](#troubleshoot-a-missing-status-line), the local record of these estimates
* **Scripts written for Claude Code**: [Claude Code's status line](https://code.claude.com/docs/en/statusline) always sends `cost`, among many other fields. Claude Desktop sends only the fields in the [sample input](#write-the-status-line-program), so check whether a script that you carry over reads other fields or falls back to 0 when `cost` is missing. Claude Desktop's sum can also differ from Claude Code's total, for example after `/clear`.

This macOS and Linux script prints the cost. While `cost` is missing it prints nothing, so no line shows:

```sh theme={null}
#!/bin/sh
# Prints, for example: Session cost (estimate): $1.24
LC_ALL=C
export LC_ALL
cost=$(sed -n 's/.*"total_cost_usd":\([0-9.]*\).*/\1/p')
[ -n "$cost" ] || exit 0
printf 'Session cost (estimate): $%.2f\n' "$cost"
```

### Status line scripts on Windows

A `.ps1` script runs in Windows PowerShell, not PowerShell 7.

* **Execution policy**: if Group Policy allows only signed scripts, sign the `.ps1` script with a certificate that each device trusts, and add that certificate to each device's Trusted Publishers store. If Group Policy turns scripts off, use a `.cmd` or `.exe` file.
* **Encoding**: a script must print UTF-8, or characters outside ASCII can show as "�" or "?". In a `.ps1` script, set UTF-8 output in the first statement, as the [Windows sample](#sample-status-line-programs) does, and save the file as UTF-8 with BOM. In a `.cmd` or `.bat` script, put `chcp 65001 >nul` right after `@echo off`, and save the file as UTF-8 without BOM.

### Sample status line programs

Both samples print a budget line, `■■■■■■■■□□ 82% of $500 used this month`.

> [tab] macOS and Linux
>
> ```sh theme={null}
> #!/bin/sh
> # Prints, for example: ■■■■■■■■□□ 82% of $500 used this month
> # Your own scheduled job keeps this file up to date. It holds dollars used and
> # the limit as two whole numbers, for example: 410 500
> BUDGET_FILE=/opt/example/budget.txt
>
> # Unless the file holds two whole numbers, print nothing so no line shows.
> [ -r "$BUDGET_FILE" ] || exit 0
> read -r used limit < "$BUDGET_FILE"
> case "$used" in ''|0?*|*[!0-9]*) exit 0 ;; esac
> case "$limit" in ''|0*|*[!0-9]*) exit 0 ;; esac
>
> percent=$((used * 100 / limit))
> if [ "$percent" -ge 90 ]; then color=31      # red
> elif [ "$percent" -ge 70 ]; then color=33    # yellow
> else color=32                                # green
> fi
>
> full="" empty=""
> for step in 10 20 30 40 50 60 70 80 90 100; do
>   if [ "$percent" -ge "$step" ]; then full="${full}■"; else empty="${empty}□"; fi
> done
>
> printf '\033[%sm%s\033[0m%s \033[%sm%s%%\033[0m of $%s used this month\n' \
>   "$color" "$full" "$empty" "$color" "$percent" "$limit"
> ```

> [tab] Windows
>
> ```powershell theme={null}
> # Print UTF-8, so that characters outside ASCII show correctly.
> [Console]::OutputEncoding = New-Object Text.UTF8Encoding $false
>
> # Read the session data, one line of JSON. Use fields such as $session.model.display_name.
> $line = [Console]::In.ReadLine()
> $session = $line | ConvertFrom-Json
>
> # Fixed numbers keep the sample short. Replace them with your own budget data.
> $esc = [char]27
> $yellow = $esc + '[33m'
> $reset = $esc + '[0m'
> $full = ([string][char]0x25A0) * 8
> $empty = ([string][char]0x25A1) * 2
> $bar = $yellow + $full + $reset + $empty
> Write-Output ($bar + ' ' + $yellow + '82%' + $reset + ' of $500 used this month')
> ```

## When the status line updates

Claude Desktop runs the status line program at these moments:

* A session opens
* Claude finishes a turn
* A turn's result arrives
* The user picks another model
* The app regains focus

There's no timer, so new data shows the next time one of these happens.

A turn's result closes the turn, and Claude Desktop doesn't add the turn to the [session cost](#session-cost-in-the-status-line-input) until the result arrives. That can be seconds after Claude's answer ends, for example when a [Stop hook](https://code.claude.com/docs/en/hooks#stop) runs first. The program can then run twice for the turn, and the first run's `cost` may not include the turn yet.

If the program exits with a code other than 0, prints nothing, or takes longer than 10 seconds, the line disappears and the user sees no error. The next successful run brings the line back.

## Troubleshoot a missing status line

Search `main.log` in the [logs directory](/docs/third-party/claude-desktop/data-storage#where-data-lives) on the user's device for `sessionStatusLine`. Claude Desktop doesn't log every failure of the same kind, so restart it after each fix. The entries don't include the program's output.

* **`Failed to parse managed config`** or **`was not applied`**: Claude Desktop rejected the whole key. A `Failed to parse` entry says what is wrong. A version before 4.16336.0 logs `sessionStatusLine.platformOverrides ignored`, so update that device.
* **`was not run`**: fix the cause the entry gives, such as a folder that users can write to or a Windows path outside `Program Files`
* **`ended with exit code`**: any code other than 0 hides the line, even if the program printed one
  * **macOS and Linux**: code 127 means that a command the script runs wasn't found, so call each tool by its full path
  * **Windows**: a `.ps1` script that an [execution policy](#status-line-scripts-on-windows) blocks ends with code 1
* **`was stopped after 10 seconds`**: the program hit the [time limit](#write-the-status-line-program). On Windows, a `.ps1` script can be slow to start for a few minutes after a user first opens Claude Desktop, and a `.cmd` or `.exe` file starts faster. If the line appears after a later turn ends or the app regains focus, nothing needs fixing.
* **`runs without the session's cost`**: Claude Desktop couldn't read its usage ledger, the local record of cost estimates, so the program ran with no `cost` in its input. The entry gives the cause. If `cost` comes back after a later turn ends or the app regains focus, nothing needs fixing.
* **No entry**: the program printed nothing, which isn't logged, or the key hasn't reached the app. Restart Claude Desktop and check [which configuration source applies](/docs/third-party/claude-desktop/configuration-format#which-configuration-source-applies-on-a-device).

To see the program's own error messages, run it in a new terminal window with Claude Desktop's working directory and `PATH`:

> [tab] macOS and Linux
>
> ```bash theme={null}
> cd /
> echo '{"session_id":"test","cost":{"total_cost_usd":1.24}}' | env -i HOME="$HOME" PATH=/usr/bin:/bin:/usr/sbin:/sbin /opt/example/bin/status-line
> echo "exit code: $?"
> ```

> [tab] Windows
>
> Paste these lines into PowerShell. They start a `.ps1` script with Claude Desktop's options and module path:
>
> ```powershell theme={null}
> Set-Location "$env:SystemRoot\System32"
> $env:PATH = "$env:SystemRoot\System32;$env:SystemRoot;$env:SystemRoot\System32\WindowsPowerShell\v1.0"
> $env:PSModulePath = "$env:SystemRoot\System32\WindowsPowerShell\v1.0\Modules;$env:SystemRoot\System32\WindowsPowerShell\v1.0\Modules"
> '{"session_id":"test","cost":{"total_cost_usd":1.24}}' | powershell.exe -NoProfile -NonInteractive -ExecutionPolicy Bypass -File "C:\Program Files\Example\status-line.ps1"
> "exit code: $LASTEXITCODE"
> ```