# Telemetry and connections to Anthropic
Source: https://claude.com/docs/third-party/claude-desktop/telemetry

What Claude Desktop on 3P sends to Anthropic, how to turn telemetry and other connections off, and which connections remain

When Claude Desktop on third-party (3P) is configured with Google Cloud's Agent Platform, Amazon Bedrock, or Microsoft Foundry, the app sends conversation content only to your configured inference endpoint.

The app does, by default, send a small amount of operational telemetry (crash reports and product analytics) that helps Anthropic diagnose issues and improve the product. It also checks for updates and fetches the published model catalog, and in [Code](/docs/third-party/claude-desktop/code) sessions Claude Code checks each fetched domain with Anthropic. You can [turn off each of these connections](#turn-off-connections-to-anthropic) in managed configuration, except `apt` updates on Linux and, if you use the Enterprise Admin Console, the model catalog.

![Diagram of where Claude Desktop on a user's device sends data, for a deployment on Google Cloud's Agent Platform or Amazon Bedrock that doesn't use the Enterprise Admin Console. A solid arrow carries conversation content to your inference provider. A second solid arrow is the download of the workspace and the Claude CLI from Anthropic, which devices with the offline installer don't need. A dashed arrow, for connections that you can turn off, carries telemetry, update checks, model catalog requests, and domain checks to Anthropic. A second dashed arrow, for a connection that is off until you set it up, carries the OpenTelemetry export to your own collector.](https://mintcdn.com/claude-ai/a6BdppoXz6Wm4vdx/images/third-party/diagrams/telemetry-data-paths.svg?fit=max\&auto=format\&n=a6BdppoXz6Wm4vdx\&q=85\&s=3881a64a780e0db63b4b6ec6324bf65b)

The diagram shows a deployment on Google Cloud's Agent Platform or Amazon Bedrock that doesn't use the [Enterprise Admin Console](#connections-to-anthropic-that-remain). The diagram leaves out some connections, such as sign-in, artifact previews, MCP App widgets, [optional features](#connections-that-optional-features-add), and third-party hosts.

Data handling at the inference endpoint depends on the provider. For Google Cloud's Agent Platform and Amazon Bedrock, data handling is governed by the cloud provider. For Microsoft Foundry, Anthropic operates the Claude models and handles conversation data as an independent processor for Microsoft. On the Claude API, Claude Platform on AWS, and Claude Models on Google Cloud (Anthropic managed), conversations are sent to Anthropic. See [Data handling by provider](/docs/third-party/claude-desktop/overview#data-handling-by-provider) for each provider's data path.

> [!NOTE]
>
> These cases are covered on other pages:
>
> * **Opening hosts on your firewall**: see [Firewall rules](/docs/third-party/claude-desktop/firewall)
> * **Keeping your own audit trail**: see [Export telemetry to your collector](/docs/third-party/claude-desktop/telemetry-export)

## Turn off connections to Anthropic

Each of these connections has a managed-configuration key that turns it off, except `apt` updates on Linux, which you turn off on the device, and the [model catalog](#model-catalog), which you can't turn off in the Enterprise Admin Console. Before you set the keys, check [where the telemetry keys apply](#where-the-telemetry-keys-apply) and the [effect on support](#essential-telemetry). For a complete configuration, see the [Locked down profile](/docs/third-party/claude-desktop/security-profiles#locked-down-profile).

| Connection | What it carries | Key that turns it off |
| - | - | - |
| [Crash, error, and performance reporting](#essential-telemetry) | Diagnostic metadata, never prompt or response content | [`disableEssentialTelemetry`](/docs/third-party/claude-desktop/configuration#disableessentialtelemetry) set to `true` |
| [Product analytics](#non-essential-telemetry) | Feature adoption, session counts, and UI interactions, plus Claude Code usage telemetry, which [includes names](#claude-code-usage-telemetry) such as those of skills and plugins, and the answer to the [question for a new user](/docs/third-party/claude-desktop/unified-claude#first-start-for-a-new-user). No prompt or response content. | [`disableNonessentialTelemetry`](/docs/third-party/claude-desktop/configuration#disablenonessentialtelemetry) set to `true` |
| [Connector and site icons, artifact previews, and MCP App widgets](#non-essential-services) | Icon fetches, and the sandboxed iframe pages that render previews and widgets. Some of these requests go to third-party hosts rather than to Anthropic, such as the icon fetches to `www.google.com` and `*.gstatic.com`. | [`disableNonessentialServices`](/docs/third-party/claude-desktop/configuration#disablenonessentialservices) set to `true` |
| [Auto-updates](#auto-updates) | Requests to Anthropic's update feed, and downloads of new builds | [`disableAutoUpdates`](/docs/third-party/claude-desktop/configuration#disableautoupdates) set to `true`. On Linux, also [keep Anthropic's apt repository off the device](#updates-through-apt-on-linux). |
| [Model catalog](#model-catalog) | Requests for the signed model catalog that labels the model picker | [`modelCatalogEnabled`](/docs/third-party/claude-desktop/configuration#modelcatalogenabled) set to `false`, or [`modelCatalogUrl`](/docs/third-party/claude-desktop/configuration#modelcatalogurl) set to a mirror inside your network. The [Enterprise Admin Console](#model-catalog) has neither key. |
| [Web Fetch domain check](/docs/third-party/claude-desktop/web-tools#web-fetch) in [Code](/docs/third-party/claude-desktop/code) sessions | The hostname of each page Claude Code fetches, sent to `api.anthropic.com` before the fetch | [`skipWebFetchPreflight`](/docs/third-party/claude-desktop/configuration#skipwebfetchpreflight) set to `true`, or `WebFetch` added to [`disabledBuiltinTools`](/docs/third-party/claude-desktop/configuration#disabledbuiltintools) |

> [!WARNING]
>
> These settings control only the application's telemetry, update, and non-essential service connections. They do not change how your inference provider handles conversation content at the endpoint. On Microsoft Foundry, the Claude models behind your inference endpoint run in an Anthropic-operated service, so conversation content reaches Anthropic-operated infrastructure regardless of these settings. The same is true on the Claude API, Claude Platform on AWS, and Claude Models on Google Cloud (Anthropic managed).

### Where the telemetry keys apply

Check where your devices get their configuration and where their sessions run:

* **A [bootstrap server](/docs/third-party/claude-desktop/bootstrap)**: essential and non-essential telemetry are each off unless the server's response sets the category's key to `false`
* **The [Enterprise Admin Console](/docs/third-party/claude-desktop/admin-console)**: you turn the telemetry categories on and off on the console's **Telemetry & updates** page. To find out whether a managed profile's keys apply on a device that uses the console, see [Which settings apply on a device with a managed profile](/docs/third-party/claude-desktop/admin-console-migration#which-settings-apply-on-a-device-with-a-managed-profile).
* **A deployment that runs every session on a server and none on the device**: `disableEssentialTelemetry` and `disableNonessentialTelemetry` don't apply. The app sends Anthropic no crash, error, or performance reports and no product analytics. Where that server sends Anthropic a usage report and accepts counts from the app, the app gives the server counts of the app's starts and failures, and the totals go into that report.

In Claude Desktop 20.24353.0 or later, when you set `disableEssentialTelemetry` or `disableNonessentialTelemetry` to `true`, an app that is open stops sending that category shortly after its next configuration check, without waiting for a restart. `disableNonessentialTelemetry` also applies to the Claude Code sessions that are already running on the device. The app still asks the user to restart.

### Connections to Anthropic that remain

With Microsoft Foundry or the Claude API as your provider, conversation content reaches Anthropic-operated infrastructure whichever connections you turn off. The same is true on Claude Platform on AWS and Claude Models on Google Cloud (Anthropic managed).

With all six connections turned off, on a device that doesn't use the Enterprise Admin Console or the [optional features](#connections-that-optional-features-add), what remains depends on the installer:

* **Standard installer**: the only remaining Anthropic-operated egress is `downloads.claude.ai`, for the VM workspace bundle and Claude CLI binary at session start. The only other required egress is your inference provider.
* **[Offline installer variant](/docs/third-party/claude-desktop/offline-installation)**: `downloads.claude.ai` is not needed either, and your inference provider is the only required egress

An app that receives its configuration from the [Enterprise Admin Console](/docs/third-party/claude-desktop/admin-console) still connects to Anthropic with all of these keys set:

* **Configuration**: the app contacts `api.anthropic.com` at every launch and at each configuration check (every 10 minutes by default) to download its configuration
* **Sign-in**: the app contacts `claude.ai` when the user signs in. For the other sign-in hosts, see [Required hosts](/docs/third-party/claude-desktop/admin-console#required-hosts).
* **Model catalog**: in Claude Desktop 20.10192.0 or later, the app requests the [model catalog](#model-catalog) from `downloads.claude.ai`
* **Usage analytics**: while the organization's **Report desktop usage to this organization** switch is on, the app also sends [usage analytics](/docs/third-party/claude-desktop/admin-console-analytics#usage-analytics) counts to `api.anthropic.com` every few minutes during use

Some connections to other hosts also remain. The virtual machine of tasks [checks for its own updates](/docs/third-party/claude-desktop/firewall#updates-inside-the-virtual-machine) directly, and the [Locked down profile](/docs/third-party/claude-desktop/security-profiles#locked-down-profile) names the hosts that the app reaches for Code sessions. For Windows devices, also see [Windows Error Reporting](/docs/third-party/claude-desktop/data-storage#windows-error-reporting) and [Certificate checks on Windows](/docs/third-party/claude-desktop/firewall#certificate-checks-on-windows).

### Connections that optional features add

These optional features add connections to Anthropic when you turn them on. For the hosts that each one needs, see [Hosts for optional features](/docs/third-party/claude-desktop/firewall#hosts-for-optional-features).

* **[SSH remote sessions](/docs/third-party/claude-desktop/ssh-remote-sessions)**: they download the remote-session components from `downloads.claude.ai`. See [SSH remote sessions with the offline installer](/docs/third-party/claude-desktop/offline-installation#ssh-remote-sessions-with-the-offline-installer).
* **Python-based [desktop extensions](/docs/third-party/claude-desktop/configuration#isdesktopextensionenabled)**: unless [`disableAutoUpdates`](/docs/third-party/claude-desktop/configuration#disableautoupdates) is `true`, the app can request programs that these extensions need, such as the `uv` package manager, from `downloads.claude.ai`
* **Sign in with Claude Console**: used for the [Claude API](/docs/third-party/claude-desktop/claude-api) with no static key or credential helper
* **[Import from claude.ai](/docs/third-party/claude-desktop/import)**: only while a user signs in to claude.ai and fetches an export in the import wizard
* **The [built-in browser](/docs/third-party/claude-desktop/browser)**: for its [site safety check](/docs/third-party/claude-desktop/browser#site-safety-check)
* **The [remote Microsoft 365 connector](/docs/third-party/claude-desktop/connectors-m365-remote)**: the app connects to the connector service that Anthropic hosts, at the host in the entry's `url` (`microsoft365.mcp.claude.com` in the setup steps)
* **Slack, if users sign in through Anthropic's Slack app**, as they also do with Slack's own plugin for Claude: Slack notifies Anthropic when a user's sign-in is revoked or a workspace removes the app. The notice names the workspace and the user. To avoid these notices, enter the [client ID](/docs/third-party/claude-desktop/mcp-sign-in#oauth-fields) of your own Slack app in the connector's entry before users sign in. With either app, the connection from the user's device to Slack doesn't go through Anthropic. Slack messages that Claude reads or writes become part of the conversation, which goes to your [inference provider](/docs/third-party/claude-desktop/overview#data-handling-by-provider).

## Telemetry categories

Each category has its own key. Check [where the telemetry keys apply](#where-the-telemetry-keys-apply).

### Essential telemetry

Essential telemetry is crash reports, error stack traces, and performance timings. It contains diagnostic metadata (app version, OS, error type, redacted stack frames) but **never prompt or response content**. It's tagged with an organization ID. Set [`deploymentOrganizationUuid`](/docs/third-party/claude-desktop/configuration#deploymentorganizationuuid) so Anthropic support can find issues you report.

With `disableEssentialTelemetry` set to `true`, the app and Claude Code send Anthropic no crash or error reports. The key also stops [product analytics](#non-essential-telemetry) and [Claude Code's usage telemetry](#claude-code-usage-telemetry). With the Claude API, usage metrics for your organization's own reports continue unless you also set `disableNonessentialTelemetry` to `true`. Before Claude Desktop 20.24353.0, set both keys to `true` to stop product analytics and Claude Code's usage telemetry. To keep sending product analytics, set both keys to `false`.

The default of `disableEssentialTelemetry` is `false`. With a bootstrap server, both keys count as `true` until your response sets them. For where the reports go, see [Essential telemetry hosts](/docs/third-party/claude-desktop/firewall#essential-telemetry-hosts).

In Claude Desktop 20.3155.0 or later, an app that gets its configuration from the [Enterprise Admin Console](/docs/third-party/claude-desktop/admin-console) keeps these reports on the device until a user signs in and Anthropic tells the app which data terms your organization has. If your organization has any of these terms, the app deletes the reports and sends none:

* HIPAA: your organization is [HIPAA-ready](https://support.claude.com/en/articles/13296973-hipaa-ready-enterprise-plans)
* Zero data retention, or a retention period other than Anthropic's default for the data that Anthropic stores for your organization. The console's retention periods for chats, tasks, and Code sessions on the device don't count
* Encryption keys that your organization manages, or approval to add them
* Data storage outside the US

One report can still leave the device: if the app fails to start before it has read your organization's terms for the first time, it sends a report about that failed start. To get help while the app sends no reports, collect application logs from affected devices yourself and send them to Anthropic.

> [!WARNING]
>
> Disabling essential telemetry opts you into a **manual support model**. Anthropic receives no crash or error reports from your fleet, so to get help with an issue your team will need to collect application logs from affected machines and send them to Anthropic directly. Leave this enabled during initial rollout.

On Claude Desktop 2.7032.0 and later, the [**Keep only your organization ID and restrictions on disk**](/docs/third-party/claude-desktop/admin-console-data#configuration-kept-on-devices) switch in the [Enterprise Admin Console](/docs/third-party/claude-desktop/admin-console) also stops the app's crash reports, even while `disableEssentialTelemetry` is `false`. Error stack traces and performance timings still leave the device while `disableEssentialTelemetry` is `false`.

### Non-essential telemetry

Non-essential telemetry is product-usage analytics: feature adoption, session counts, and UI interactions. It's used to understand how Claude Desktop is used in aggregate, and it contains no prompt or response content. In Claude Desktop 20.3155.0 or later, it can include a new user's answer to the [question about what kind of work they do](/docs/third-party/claude-desktop/unified-claude#first-start-for-a-new-user). On Claude Platform on AWS and Claude Models on Google Cloud (Anthropic managed), Anthropic can link usage metrics to your organization's workspace.

With `disableNonessentialTelemetry` set to `true`, no product analytics leave the device. The default is `false` (`true` with a bootstrap server).

In Claude Desktop 20.3155.0 or later, the same key also removes **Send feedback** and the `/feedback` command from Code sessions. **Send feedback** [saves a report as a file](/docs/third-party/claude-desktop/data-storage#removing-data) and doesn't send the report to Anthropic.

The same key stops the requests for Anthropic's list of plugins that Claude Code makes for automatic plugin updates in local Code sessions. [Automatic plugin updates](/docs/third-party/claude-desktop/extensions#automatic-plugin-updates-in-local-code-sessions) in local Code sessions stop, unless a user sets Claude Code's `FORCE_AUTOUPDATE_PLUGINS` variable.

#### Claude Code usage telemetry

Claude Code's usage telemetry is part of non-essential telemetry and goes to `api.anthropic.com`. While the category is on, [allow that host at the perimeter](/docs/third-party/claude-desktop/firewall#non-essential-telemetry-hosts). Claude Code sends this telemetry from outside the agent's sandbox, so the host needs no entry in `allowedEgressHosts`.

Claude Code's usage telemetry includes these names:

* **Skills, slash commands, and plugins**: Claude Code sends their names.
* **Marketplaces**: Claude Code sends the name of a marketplace that is in the device's [Claude Code managed settings](/docs/third-party/claude-desktop/code#interaction-with-claude-code%E2%80%99s-own-managed-settings). In Code sessions, Claude Code also sends the name of a marketplace that the user adds or that a project's Claude Code settings list. For plugins from [`allowedPluginMarketplaces`](/docs/third-party/claude-desktop/configuration#allowedpluginmarketplaces) or the [`org-plugins/` directory](/docs/third-party/claude-desktop/organization-plugins), Claude Code sends the word `inline` instead of a marketplace name.
* **Connectors and their tools**: Claude Code sends a hash of each connector's name, each connector's address, and each tool's name. Someone who guesses a name or an address can match the guess to its hash. Claude Code can send the names without hashing when Anthropic lists the connector publicly, or when a user runs a slash command that the connector provides.
* **Models**: Claude Code sends a placeholder word or the name of the Claude model, such as `claude-opus-4-6` for the ID `acme/claude-opus-4-6`. Usage metrics for your organization's own reports, and usage telemetry from versions before Claude Desktop 20.24353.0, can carry the model ID as you entered it, with the AWS account ID in an Amazon Bedrock ARN masked.

The hashes for connector and tool names in the Claude tab, and the masked AWS account ID, require Claude Desktop 18.19841.1 or later.

### Non-essential services

Non-essential services include icons for connectors and websites shown in the UI, the sandboxed iframe that renders interactive artifact previews, and the sandboxed iframes that render [MCP Apps](/docs/connectors/building/mcp-apps/getting-started), the interactive widgets connectors can display. For each host, see [Non-essential service hosts](/docs/third-party/claude-desktop/firewall#non-essential-service-hosts).

In Claude Desktop 20.10192.0 or later, the app shows an icon for each website that Claude finds in a web search or cites. The app asks Google for the icon by the site's main domain, such as `example.com`, and doesn't send the address of the page. For a name without a public domain, such as an intranet host, the app sends no request. In a [HIPAA-ready](https://support.claude.com/en/articles/13296973-hipaa-ready-enterprise-plans) organization that uses the Enterprise Admin Console, the app sends none of these requests. In any other organization that handles protected health information, set `disableNonessentialServices` to `true` to stop them.

With `disableNonessentialServices` set to `true` (the default is `false`), icon, artifact-preview, and MCP App widget fetches are blocked, with these effects:

* **Connectors, websites, and artifacts**: connectors and websites show generic icons. In the Claude tab, HTML files that Claude creates still open in the app as working pages. In Claude Desktop 20.3155.0 or later, React files that Claude creates in the Claude tab also open as working pages, which the app shows without Anthropic's preview page.
* **Videos on slides**: [videos in slide decks](/docs/third-party/claude-desktop/design-and-slides#videos-on-slides) don't play
* **MCP App widgets**: in place of a widget, the conversation shows "There was a problem displaying content from" and the connector's name
* **Spellcheck**: on Linux, the app doesn't download spellcheck dictionaries. In Claude Desktop 20.24353.0 or later, the app also doesn't download them on Windows, for the languages that Windows can't check itself. Without a language's dictionary, misspelled words in that language aren't underlined.
* **Code sessions**: the app doesn't read the status of GitLab merge requests or Gerrit changes. The setting doesn't affect GitHub pull requests. To find a session's pull request, the app looks up the name of the session's branch on the repository's GitHub host with the user's own GitHub sign-in, also before the branch is pushed.

The key doesn't turn off [drawings and charts in conversations](#drawings-and-charts-in-conversations).

### Auto-updates

The app checks Anthropic's update feed and downloads new builds. With `disableAutoUpdates` set to `true` (the default is `false`), the app never checks for or downloads updates, and your IT team must redistribute new builds. [Automatic plugin updates](/docs/third-party/claude-desktop/extensions#automatic-plugin-updates-in-local-code-sessions) in local Code sessions also stop, unless a user sets Claude Code's `FORCE_AUTOUPDATE_PLUGINS` variable.

#### Updates through apt on Linux

On Linux, installing the standard `claude-desktop` package adds Anthropic's apt repository. `apt upgrade` then installs new versions from `downloads.claude.ai`, and so do unattended upgrades on devices that have them turned on, whatever the value of `disableAutoUpdates`. To keep Linux devices on the versions you distribute:

* **Before you install the package**: add the line `CLAUDE_DESKTOP_ADD_REPO=false` to `/etc/default/claude-desktop`, creating the file if it doesn't exist
* **On a device that already has the package**: add the same line, and also delete `claude-desktop.list` and `claude-desktop-updates.sources` from `/etc/apt/sources.list.d/`, if the files exist

The [offline package for Linux](/docs/third-party/claude-desktop/offline-installation#install-the-offline-package-on-linux) doesn't add the repository. If the device had the standard package before, [remove the repository](/docs/third-party/claude-desktop/offline-installation#from-the-standard-package-to-the-offline-package) that it added.

### Model catalog

The app fetches the signed model catalog that labels the model picker from `downloads.claude.ai` at launch and then every 5 to 15 minutes, including on devices installed with the offline installer. In Claude Desktop 20.10192.0 or later, an app that receives its configuration from the [Enterprise Admin Console](/docs/third-party/claude-desktop/admin-console) fetches the catalog too, and you can't turn the fetch off or use a mirror in the console. What the console's settings say about a model takes priority over the catalog. Before Claude Desktop 20.10192.0, such an app never fetches the catalog.

The catalog isn't needed to run the app, and a blocked catalog request affects nothing else. While the catalog is unreachable, sessions still start and the model picker keeps the names and effort options the app last fetched or shipped with. If you don't use the Enterprise Admin Console, you can [turn the fetch off or use a mirror](#turn-off-connections-to-anthropic).

## Drawings and charts in conversations

Claude can draw charts, diagrams, and question forms in a conversation, without an approval prompt. Claude Desktop shows each drawing in a frame that the app serves itself. Drawings require Claude Desktop 19.9903.0 or later.

In Claude Desktop 20.3155.0 or later, a drawing can load code libraries, map data, and fonts from six public sites: `cdnjs.cloudflare.com`, `cdn.jsdelivr.net`, `unpkg.com`, `esm.sh`, `fonts.googleapis.com`, and `fonts.gstatic.com`. A drawing reaches each site only if an entry of [`allowedEgressHosts`](/docs/third-party/claude-desktop/configuration#allowedegresshosts) that isn't an [object](/docs/third-party/claude-desktop/web-tools#open-public-pages-or-package-sites) allows the site, for example `"*"`. Your perimeter firewall must [allow the site](/docs/third-party/claude-desktop/firewall#hosts-for-optional-features) too. These cases differ:

* **No list**: drawings in tasks and chats reach no site. In a Code session on a device whose only configuration is the local configuration file, a drawing can reach all six.
* **[`disableNonessentialServices`](/docs/third-party/claude-desktop/configuration#disablenonessentialservices) is `true`**: drawings still work, but reach no site.

Before Claude Desktop 20.3155.0, a drawing's frame has no network access.

> [!WARNING]
>
> When the user clicks in a drawing, the drawing can open a web link without asking the user, and the link's address can carry text from the conversation to that site. Claude Desktop still asks the user first if there was no click, and for some links, such as an address of about 150 characters or more. Before Claude Desktop 19.28495.1, Claude Desktop asks about every link in a drawing, except in a [project chat](/docs/third-party/claude-desktop/data-storage#project-chats).

* **Turn drawings off**: add `mcp__visualize__show_widget` to [`disabledBuiltinTools`](/docs/third-party/claude-desktop/configuration#disabledbuiltintools)
* **Offer ready-made cards**: in Claude Desktop 20.10192.0 or later, set [`mcpAppWidgetsEnabled`](/docs/third-party/claude-desktop/configuration#mcpappwidgetsenabled) to `true` to let Claude also answer with ready-made cards, such as a comparison, a quiz, an itinerary, or a list of products. The cards are off by default. If your collector [records Claude's responses](/docs/third-party/claude-desktop/telemetry-export#content-capture), the records leave the cards out.
* **Turn Claude Code's charts off**: in Claude Desktop 19.28495.1 or later, in a Code session on a macOS or Linux device, or over SSH on a macOS or Linux host, Claude can also draw charts with Claude Code's own chart tool. A session on Windows or in WSL has no such charts. To turn those charts off, add `mcp__easel__chart` to `disabledBuiltinTools`.
* **In an organization managed from the [Enterprise Admin Console](/docs/third-party/claude-desktop/admin-console)**: Claude doesn't draw if the organization is [HIPAA-ready](https://support.claude.com/en/articles/13296973-hipaa-ready-enterprise-plans), and Claude Code's chart tool is off if the organization has zero data retention

## Telemetry for your own collector

Independently of what's sent to Anthropic, you can [export session activity to your own OpenTelemetry collector](/docs/third-party/claude-desktop/telemetry-export).

* **[Content capture](/docs/third-party/claude-desktop/telemetry-export#content-capture)**: content is exported only to your configured `otlpEndpoint`. Anthropic does not receive it.
* **[User attribution](/docs/third-party/claude-desktop/telemetry-export#user-attribution)**: the `enduser.id` and `process.owner` attributes are attached only to the OpenTelemetry export. The Anthropic-bound telemetry does not carry them.
* **[Traces (beta)](/docs/third-party/claude-desktop/telemetry-export#traces-beta)**: spans for model requests and tool executions
* **[Tags (beta)](/docs/third-party/claude-desktop/usage-tags)**: what work costs, by a tag that you define
* **[EDR install events](/docs/third-party/claude-desktop/telemetry-edr-events)**: what Claude's virtual machine reports about an EDR sensor's install
* [Store the logs in files](/docs/third-party/claude-desktop/telemetry-export#store-the-opentelemetry-logs-in-files), and [check content capture on a device](/docs/third-party/claude-desktop/telemetry-export#check-content-capture-on-a-device)

## Hosts to allow on your firewall

Follow [Firewall rules](/docs/third-party/claude-desktop/firewall) to allow these hosts on your firewall, which [differs from the agent egress allowlist](/docs/third-party/claude-desktop/firewall#perimeter-firewall-versus-agent-egress-allowlist):

* [Always required hosts](/docs/third-party/claude-desktop/firewall#always-required-hosts)
* [Inference provider hosts](/docs/third-party/claude-desktop/firewall#inference-provider-hosts)
* [Hosts for updates, telemetry, and services](/docs/third-party/claude-desktop/firewall#hosts-for-updates-telemetry-and-services)
* [Hosts for optional features](/docs/third-party/claude-desktop/firewall#hosts-for-optional-features)
* [Updates inside the virtual machine](/docs/third-party/claude-desktop/firewall#updates-inside-the-virtual-machine)

If devices connect through a proxy, see [Network proxy](/docs/third-party/claude-desktop/network-proxy).