# EDR install events
Source: https://claude.com/docs/third-party/claude-desktop/telemetry-edr-events

Read the events that Claude Desktop sends to your OpenTelemetry collector about the install of an EDR sensor in Claude's virtual machine

If you [run an EDR sensor in Claude's virtual machine](https://support.claude.com/en/articles/17828685-run-your-endpoint-detection-and-response-edr-sensor-in-claude-cowork), Claude Desktop reports the result of the install to [your collector](/docs/third-party/claude-desktop/telemetry-export) at each start of the virtual machine, on the `claude-desktop` stream.

## Events for each start

Claude Desktop sends at most one record for a start, either of these:

| Event | Severity | Sent when |
| - | - | - |
| `lam_vm_edr_extension_install_completed` | `info` | The VM reports that the package's `install.sh` exited with code 0, and Claude Desktop accepts the report. |
| `lam_vm_edr_extension_install_failed` | `error` | The run ended any other way. A cause that lasts is reported again at every start. |

Your collector receives both at every [`otlpDesktopLogLevel`](/docs/third-party/claude-desktop/configuration#otlpdesktoploglevel) except `off`, including the default, `error`. A collector pipeline that keeps only `error` records drops the completed event, so filter on the event name instead.

Before Claude Desktop 5.1231.0, the completed event needs `info` or `debug`.

## Limits of EDR install events

Read these events as a report from the VM, not as proof that a sensor is protecting a device:

* A completed event means only that the script exited 0 at that start. It says nothing about what the script did or whether the sensor still runs.
* The VM reports most of the [event attributes](#event-attributes) about itself, and root in the VM can report anything.
* A missing record proves nothing. Claude Desktop sends each batch once and drops it if your collector doesn't accept it, and a record can be lost when the app quits.
* Claude Desktop sends no record if the VM fails to start, if `workspaceVmEdrPackagePath` (`coworkEDRIntegration` before Claude Desktop 19.28495.0) isn't set, or if its name is misspelled in the managed configuration.

## Event attributes

Each record carries the identity described in [User attribution](/docs/third-party/claude-desktop/telemetry-export#user-attribution), plus these attributes where they apply:

| Attribute | Events | Description |
| - | - | - |
| `edr_outcome_kind` | Failed | How the run ended. See [Failure kinds and reasons](#failure-kinds-and-reasons). |
| `edr_outcome_reason` | Failed | Why, within that kind. It is absent when Anthropic switched the integration off for every vendor. |
| `edr_vendor_id` | Both | The vendor the VM says signed the package. For `switched_off` with reason `vendor_blocked`, the vendor you named in `workspaceVmEdrVendorId` (`coworkEDRIntegrationVendor` before Claude Desktop 19.28495.0). |
| `edr_vendor_verified` | Both | Whether the VM says a signature check backs `edr_vendor_id`. |
| `edr_package_sha256` | Both | The SHA-256 of the VM's copy of the package, as the VM reports it. |
| `edr_root_kind` | Both | Which of the VM's key lists matched the signature: `production` or `test`. |
| `edr_signature_expires_epoch_s` | Completed | When the VM says the signature expires, in Unix seconds. |
| `exit_code` | Failed | The script's exit code, for `script_exit_nonzero` and `script_not_started`. |
| `edr_last_observed` | Failed | For a run that was cut off, the last state Claude Desktop saw. |
| `edr_malformed_check` | Failed | For `malformed_status`, which check the VM's answer failed. |
| `duration_ms` | Both | How long the run took, in milliseconds. A failed event has it only for `script_failed` and `unknown`. |
| `guest_reported` | Both | `false` for `switched_off` and `refused_host`, which Claude Desktop or its Windows VM service decides. `true` for every other result, including `unknown` when the VM never answered. |
| `test_hooks_latched` | Both | Should be `false`. If it is `true` on a completed event from a released build, treat that install as unconfirmed and check how the app was started. |

## Failure kinds and reasons

`edr_outcome_kind` has these values:

| Kind | Meaning | Common reasons |
| - | - | - |
| `switched_off` | Anthropic switched the integration off. A fully third-party deployment has no such switch. | `vendor_blocked` |
| `refused_host` | Claude Desktop or its Windows VM service declined, and the script didn't run. Check your device management settings and the package's location. `flag_state_unknown` means that the app couldn't recently check Anthropic's switch, and doesn't occur in a fully third-party deployment. | `not_machine_managed`, `config_invalid`, `vendor_not_named`, `path_unresolvable`, `path_unreadable`, `path_bad_size`, `flag_state_unknown` |
| `refused_guest` | The VM declined, and the script didn't run. Check the package and its signature with your vendor. | `signature_file_missing`, `signature_invalid`, `signature_expired`, `vendor_unknown`, `script_missing` |
| `script_failed` | The script ran and failed, or the VM couldn't start it or lost track of it. | `script_exit_nonzero`, `script_timeout`, `script_signaled`, `script_not_started`, `script_outcome_unknown` |
| `unknown` | Claude Desktop couldn't learn the result: the VM didn't answer in time, stopped or restarted, or gave an answer that the app doesn't accept. The script may or may not have run. | `deadline_exceeded`, `vm_stopped`, `malformed_status` |

These two events are the only ones for this feature, and their reason values can grow as Claude Desktop changes. Treat a value you don't recognize as a failed install.