# Export telemetry to your collector
Source: https://claude.com/docs/third-party/claude-desktop/telemetry-export

Send session activity from Claude Desktop on 3P to your own OpenTelemetry collector, and choose which content, identity, and traces the export carries

Claude Desktop on third-party (3P) can export session activity to your own OpenTelemetry collector, independently of [what's sent to Anthropic](/docs/third-party/claude-desktop/telemetry). This is the recommended way to retain an audit trail in environments that disable Anthropic-bound telemetry. The export isn't a complete record of a session. See [Content capture](#content-capture).

## Set up the export

Set the keys in these steps where your devices [get their configuration](/docs/third-party/claude-desktop/configuration-format#which-configuration-source-applies-on-a-device). Before you start, check [what the export carries](#what-the-export-carries), which includes each user's identity.

**1. Prepare a collector**

Run a receiver that implements the OpenTelemetry protocol (OTLP) over HTTP in both its protobuf and JSON encodings, as an OpenTelemetry Collector does by default.

* **A logging or SIEM platform that accepts only its own HTTP ingestion format**: run an OpenTelemetry Collector that receives OTLP and forwards to that platform, and set `otlpEndpoint` to the collector's address
* **An `https://` endpoint**: each device opens its own connection to the collector, so the collector must present a TLS certificate the operating system trusts. See [TLS-intercepting proxies](/docs/third-party/claude-desktop/network-proxy#tls-intercepting-proxies) if a TLS-intercepting proxy sits in between.

**2. Allow the collector's host**

Allow the collector's host on your [perimeter firewall](/docs/third-party/claude-desktop/firewall). The export isn't checked against the agent egress allowlist, so `otlpEndpoint` doesn't need an entry in `allowedEgressHosts`.

**3. Set the endpoint**

Set [`otlpEndpoint`](/docs/third-party/claude-desktop/configuration#otlpendpoint) to the base address of your collector's OTLP/HTTP receiver:

```json theme={null}
{
  "otlpEndpoint": "https://otel-collector.example.com:4318"
}
```

The app appends the OpenTelemetry request paths itself (`/v1/logs`, `/v1/metrics`, and `/v1/traces` when [traces](#traces-beta) are enabled), so enter the address without those suffixes. A path prefix in front of them, such as `https://observability.example.com/otlp`, is kept. Before you change `otlpProtocol` from its default, read [Exporter protocol](#exporter-protocol).

> [!NOTE]
>
> With `otlpEndpoint` set, all signals go to this one address. Sessions in the Claude and Code tabs ignore Claude Code's per-signal endpoint variables (`OTEL_EXPORTER_OTLP_LOGS_ENDPOINT`, `OTEL_EXPORTER_OTLP_METRICS_ENDPOINT`, and `OTEL_EXPORTER_OTLP_TRACES_ENDPOINT`) in Claude Code's own settings on the device, including managed settings. To send signals to different places, route them in your collector.

**4. Add a credential or headers, if your collector needs them**

To send a credential to your collector, use one of these keys:

* **[`otlpHeadersHelper`](/docs/third-party/claude-desktop/configuration#otlpheadershelper)**: set it to the full path of a script on the device that prints the headers as a JSON object, for example `{"Authorization":"Bearer <token>"}`
* **[`otlpAuthMode`](/docs/third-party/claude-desktop/configuration#otlpauthmode)**: set it to `inference-credential` to send the user's own inference bearer token, which suits only a collector you operate

For routing headers, set [`otlpHeaders`](/docs/third-party/claude-desktop/configuration#otlpheaders) to a JSON object that maps each header name to its value, for example `{"X-Scope-OrgID":"tenant-a","X-Tenant":"agency"}`. Write the object as a JSON string, as described under [Value types](/docs/third-party/claude-desktop/configuration-format#value-types).

> [!WARNING]
>
> If you set a credential in `otlpHeaders` from an MDM profile, the local configuration file, or your own [bootstrap server](/docs/third-party/claude-desktop/bootstrap), the app sends it to the collector. The app treats the value of `otlpHeaders` as routing settings, not a credential, and doesn't encrypt that value on the device. The [Enterprise Admin Console](/docs/third-party/claude-desktop/admin-console#keep-secrets-out-of-the-console) refuses to save a credential that it recognizes in `otlpHeaders`, such as an `Authorization` header.

**5. Restart the app and check the collector**

The app reads `otlpEndpoint` and `otlpHeaders` at launch, so users must restart the app after a change. Then send a message in the app, and check the collector's own request logs to confirm data is arriving. If the collector refuses requests or can't be reached, the app keeps working and drops the affected telemetry batches. The app shows no error, except to a user who sends a [rating of a reply](#what-the-export-carries), because the rating fails.

## What the export carries

For third-party deployments, the export includes session metadata (event names, durations, token counts, result counts, errors) by default, but not message content. It also identifies the signed-in user, as [User attribution](#user-attribution) describes. In Claude Desktop 20.12914.0 or later, it also carries a project ID, as [Cost by project](#cost-by-project) describes. See [Monitoring](/docs/cowork/monitoring) for the event schema and the [`otlp*` keys](/docs/third-party/claude-desktop/configuration#otlpendpoint) in the configuration reference. The export carries nothing about [incognito chats](/docs/third-party/claude-desktop/unified-claude#let-users-start-incognito-chats).

> [!NOTE]
>
> Two kinds of records can carry text from the user even when [content capture](#content-capture) (`otlpContentCapture`) is off:
>
> * **Skill scans**: if you turn on [skill scanning](/docs/third-party/claude-desktop/extensions#skill-scanning), the export also carries `custom3p_skill_scan_completed` records of scan results. In Claude Desktop 20.10192.0 or later, it also carries `custom3p_plugin_scan_completed` records for uploaded plugins. A record's summary can quote the skill or plugin.
> * **Ratings of Claude's replies**: in Claude Desktop 20.3155.0 or later, users can rate a reply in the Claude tab with **Good response** or **Bad response**. For each rating, the export carries a `custom3p_reply_rated` record with the rating, the reason that the user picked, and the comment that the user typed, but not the conversation. Claude Desktop sends ratings to your collector, not to Anthropic. To remove the rating buttons, in Claude Desktop 20.10192.0 or later, set [`rateChatsEnabled`](/docs/third-party/claude-desktop/configuration#ratechatsenabled) to `false`. Update your devices first, because an [earlier version doesn't recognize the key](/docs/third-party/claude-desktop/mdm#keys-that-an-earlier-version-does-not-recognize). In any version, setting [`otlpDesktopLogLevel`](/docs/third-party/claude-desktop/configuration#otlpdesktoploglevel) to `off` also removes the buttons, and stops all of the [desktop application's own events](#streams-in-the-export).

### Streams in the export

The export carries logs and metrics, under these `service.name` values:

* **`cowork`**: chats and [tasks](/docs/third-party/claude-desktop/unified-claude#what-users-see-with-unified-claude)
* **`claude-code-desktop`**: Code sessions, unless [`otlpResourceAttributes`](/docs/third-party/claude-desktop/configuration#otlpresourceattributes) sets another `service.name`
* **`claude-desktop`**: the desktop application's own events
* **`claude-code`**, or the `service.name` that you set: signed-in terminals, if you [manage Claude Code in the terminal from the Enterprise Admin Console](/docs/third-party/claude-desktop/admin-console-claude-code)

Events on the `claude-desktop` stream include:

* **`desktop_ssh_sandbox_check_failed`**: see [Sandbox events in your collector](/docs/third-party/claude-desktop/ssh-policy#sandbox-events-in-your-collector)
* **`desktop_ssh_policy_check_failed`**: see [Policy events in your collector](/docs/third-party/claude-desktop/ssh-policy#policy-events-in-your-collector)
* **`desktop_local_policy_check_failed`**: see [Policy status on the device](/docs/third-party/claude-desktop/code-policy-status)
* **`builtin_m365_call`**: see [Audit local connector tool calls](/docs/third-party/claude-desktop/connectors-m365-local#audit-local-connector-tool-calls)
* **`custom3p_token_limit_reached`**: in Claude Desktop 20.12914.0 or later, a user reached the [token limit](/docs/third-party/claude-desktop/configuration#inferencemaxtokensperwindow) that you set. The event carries the tokens counted, the limit, and the minutes until the limit resets. A device can send the event again in the same window, for example after the app restarts, so count each user once in an alert.
* **`lam_vm_edr_extension_install_completed`** and **`lam_vm_edr_extension_install_failed`**: see [EDR install events](/docs/third-party/claude-desktop/telemetry-edr-events)

[`otlpDesktopLogLevel`](/docs/third-party/claude-desktop/configuration#otlpdesktoploglevel) sets this stream's log level. To add attributes, use [`otlpResourceAttributes`](/docs/third-party/claude-desktop/configuration#otlpresourceattributes), or [define tags](/docs/third-party/claude-desktop/usage-tags) that users fill in.

In Claude Desktop 20.10192.0 or later, a value in `otlpResourceAttributes` can also be a number, `true`, or `false` without quotes, such as `{"cost.center": 4711}`. Before Claude Desktop 20.10192.0, one such value makes the app ignore all of the attributes. Keep the quotes around an ID whose digits must arrive unchanged, such as an ID with leading zeros or more than 15 digits.

### Cost by project

In Claude Desktop 20.12914.0 or later, the telemetry of a chat or task in a project, and of a Code session in a project's folder on the user's computer, carries the project's ID as `claude.project.id`. To see what each project costs, sum the `claude_code.cost.usage` metric by that attribute.

The ID says nothing about the project. The project's name comes as `claude.project.name` only in these cases:

* **Projects that you publish with [`managedProjects`](/docs/third-party/claude-desktop/configuration#managedprojects)**: in chats and tasks, always, with the name that you gave the project. Code sessions carry only the ID.
* **Projects that users create**: only if `otlpContentCapture` includes `userPrompts`

To see costs by a label that you define, such as a client, use [tags](/docs/third-party/claude-desktop/usage-tags).

### User attribution

Every record sent to your collector carries the user's identity as two resource attributes, on the streams from the Claude tab, Code sessions, and the app. For signed-in terminals, see [Where data goes](/docs/third-party/claude-desktop/admin-console-claude-code-reference#where-data-goes).

`process.owner` is the operating-system login name. `enduser.id` is the signed-in user's identity, the same identity the app shows in the account menu, and its value depends on the sign-in:

| Sign-in | Value of `enduser.id` |
| - | - |
| A sign-in that carries identity claims, for example Workforce Identity Federation or Google sign-in on Google Cloud's Agent Platform | The identity from the provider's claims, normally the user's email address |
| A credential method with no identity claims, on a device managed from the [Enterprise Admin Console](/docs/third-party/claude-desktop/admin-console) | The email address of the user's Claude account |
| A credential method with no identity claims, on other devices | The operating-system login name |

Credential methods that carry no identity claims include a static key, a credential helper, an application default credentials file, [in-app AWS sign-in](/docs/third-party/claude-desktop/bedrock#in-app-aws-sign-in), and a [named AWS profile](/docs/third-party/claude-desktop/bedrock#named-profile).

These keys change the two attributes:

* **[`endUserAttribution`](/docs/third-party/claude-desktop/configuration#enduserattribution)**: set it to `false` to remove the `enduser.id` identity from both the app and the export. `process.owner` is not controlled by that key and is always present.
* **[`otlpResourceAttributes`](/docs/third-party/claude-desktop/configuration#otlpresourceattributes)**: a static value overrides either attribute. A static `enduser.id` takes precedence over the signed-in identity and is still sent when `endUserAttribution` is `false`. A static `process.owner` replaces the login name.

These attributes are attached only to the OpenTelemetry export. The Anthropic-bound telemetry does not carry them.

## Content capture

Content is exported only to your configured `otlpEndpoint`. Anthropic does not receive it. To include content in the export, set [`otlpContentCapture`](/docs/third-party/claude-desktop/configuration#otlpcontentcapture) to an array of categories:

| Category | Captures |
| - | - |
| `userPrompts` | User message text, conversation titles, [names of users' projects](#cost-by-project), and, by default, model responses |
| `assistantResponses` | Model response text, up to the [content length limit](#content-length-limit) |
| `toolDetails` | Tool input arguments (for example, the web-search query string) |
| `toolContent` | Tool output content, up to the [content length limit](#content-length-limit). Requires [traces](#traces-beta). |
| `rawApiBodies` | Inference request and response bodies, up to the [content length limit](#content-length-limit) |

Check what these categories include before you list them:

* **Model responses with `userPrompts`**: listing `userPrompts` also captures model responses by default, even if `assistantResponses` isn't listed. Model responses include the messages that Claude sends in the middle of a task. See [Redact model responses](#redact-model-responses).
* **Missing prompts**: your collector doesn't get a [`user_prompt`](/docs/cowork/monitoring#user-prompt-event) event for some messages that people send. On Claude Desktop 5.11492.5 and later, your collector gets the event for more of these messages. Don't rely on content capture alone to keep what people type.
* **Missing tool content**: in Claude Desktop 20.24353.0 or later, the call with which Claude saves to a project's memory from the [project's chat](/docs/third-party/claude-desktop/data-storage#project-chats) arrives without its text. If you don't capture model responses, so do the results of Claude's tools that read other chats and sessions. The same text can still arrive in other events.
* **Conversation titles**: titles arrive on the desktop application's own stream (`claude-desktop`) as a `desktop_session_title_set` event that carries the title of each task and Code session and the Claude Code `session.id` to join on. The event is exported only when [`otlpDesktopLogLevel`](/docs/third-party/claude-desktop/configuration#otlpdesktoploglevel) is `info` or `debug`, and the title text is included only when `otlpContentCapture` includes `userPrompts`.
* **Time zone**: with `userPrompts`, a prompt from the Claude tab can also carry the user's time zone and local time, unless the **Location metadata** switch is off.
* **Extended thinking**: with `rawApiBodies`, Claude Code always redacts Claude's extended-thinking content. See [API request body event](https://code.claude.com/docs/en/monitoring-usage#api-request-body-event) in the Claude Code documentation.

### Redact model responses

To capture user prompts and redact model response text, set `OTEL_LOG_ASSISTANT_RESPONSES` to `0` in the `env` block of [Claude Code's own managed settings](/docs/third-party/claude-desktop/code#interaction-with-claude-code%E2%80%99s-own-managed-settings), and leave `rawApiBodies` out of `otlpContentCapture`. Your collector still receives [`assistant_response`](/docs/cowork/monitoring#model-response-event) events, with `<REDACTED>` in place of the text. Requires Claude Desktop 2.37337.1 or later.

Check these points before you deploy the setting:

* **Where to set it**: in the highest-priority Claude Code managed settings on the device, not in a per-user Windows registry policy. See **More detail** under [`otlpContentCapture`](/docs/third-party/claude-desktop/configuration#otlpcontentcapture).
* **Your Claude Desktop policy**: new managed settings can replace Claude Desktop's policy, including the sandbox, so follow [Add a key to Claude Code managed settings](/docs/third-party/claude-desktop/code-managed-settings)
* **Background agents**: when an agent that Claude runs in the background finishes, Claude Code passes the agent's final response back to the conversation as a prompt. With the variable set to `0`, the `user_prompt` event for that prompt holds `<REDACTED>` in place of the text. The prompt's trace span does the same when [traces](#traces-beta) are on. Before Claude Desktop 5.11492.5, your collector can receive the text in the event and on the span.
* **Agents in Auto mode**: in [**Auto mode**](/docs/third-party/claude-desktop/configuration#automodeenabled), an agent passes its final response back as a tool input, whether it runs in the foreground or the background. With `toolDetails` listed, the [`tool_result`](/docs/cowork/monitoring#tool-result-event) event for that call holds the response, whole or in part, even with the variable set to `0`. New Code sessions start in **Auto mode** by default.
* **Other text that Claude writes**: the variable doesn't redact other text from Claude. For example, with `toolDetails` listed, a `tool_result` event holds the input that Claude wrote for the tool, whole or in part. Some of Claude's text also arrives as a prompt in a `user_prompt` event, such as a message that Claude sends from one Code session to another.

### Content length limit

In the Claude and Code tabs, the OpenTelemetry export by default cuts [captured](#content-capture) model responses, tool content, and request and response bodies at 61,440 characters each. User prompts are not cut. When a request or response body is cut, the [body event](https://code.claude.com/docs/en/monitoring-usage#api-request-body-event) carries `body_truncated` set to `"true"`, and `body_length` holds the full length in characters.

To change the limit, set [`otlpAttrMaxChars`](/docs/third-party/claude-desktop/configuration#otlpattrmaxchars) to a number of characters from 256 to 15,000,000. The key doesn't change the smaller limits of `tool_input`, an attribute of the `toolDetails` category. To capture whole bodies, find the largest `body_length` on the events where `body_truncated` is `"true"`, and set `otlpAttrMaxChars` slightly above it.

Before you raise the limit, make sure that both of these are true:

* **Collector**: your collector's request size limit is a few times the size of your longest body, since one export request can carry several bodies. The key counts characters and the collector counts bytes, and one character can use more than one byte.
* **Backend**: your backend accepts attribute values of the new length.

## Traces (beta)

The export doesn't include traces unless you set `otlpTracesEnabled` to `true`. Chats, [tasks](/docs/third-party/claude-desktop/unified-claude#what-users-see-with-unified-claude), and Code sessions then record a trace for each user interaction, with spans for model requests and tool executions, and every event emitted during a span carries that span's `trace_id` and `span_id`.

Traces use the same `otlpEndpoint` and `otlpProtocol` as the rest of the export, including the gRPC fallbacks described in [Exporter protocol](#exporter-protocol). Span and span-event content is controlled by the same `otlpContentCapture` categories as events: with no categories enabled, traces carry metadata only (timing, tool names, durations, token counts).

Trace export has these limits:

* The metrics in this export don't carry trace context, so trace-based correlation covers traces and events. Correlate metrics with a session via the `session.id` attribute.
* Trace export uses Claude Code's session-tracing beta, and the span structure may change while the feature is in beta.

With `otlpEndpoint` set, `otlpTracesEnabled` alone decides whether chats, tasks, and Code sessions export traces. Leaving it unset or `false` keeps traces off even when Claude Code's own settings on the device, including managed settings, turn tracing on (Claude Desktop 1.52386.0 or later).

## Exporter protocol

The [`otlpProtocol`](/docs/third-party/claude-desktop/configuration#otlpprotocol) key selects the transport for the telemetry export to your collector: `http/protobuf` (the default), `http/json`, or `grpc`. To receive the streams from the Claude tab, Code sessions, and the app with one collector, set `otlpProtocol` to `http/protobuf` and set `otlpEndpoint` to the address of the collector's OTLP/HTTP receiver (conventionally port 4318).

The protocol applies per session type:

* **[Code](/docs/third-party/claude-desktop/code) sessions**: export over the protocol as configured, including `grpc`
* **Sessions in the Claude tab**: export over the protocol as configured, except that when `otlpProtocol` is `grpc` they export over `http/protobuf` instead in these cases:
  * On Windows
  * On other platforms, whenever the Claude Code engine is given an HTTP proxy (from the operating system's proxy settings, a [pinned proxy](/docs/third-party/claude-desktop/network-proxy#pin-a-proxy-from-managed-configuration), or `HTTPS_PROXY`/`HTTP_PROXY` in a Claude Code settings file)
* **The desktop application's own event stream (`claude-desktop`)**: always exports over `http/json`, whatever `otlpProtocol` is set to

These substitutions change the protocol only, not the endpoint. If `otlpProtocol` is `grpc` and `otlpEndpoint` is your collector's OTLP/gRPC receiver (conventionally port 4317), a stream that exports over HTTP never reaches the collector.

## Store the OpenTelemetry logs in files

To analyze usage later, have your OpenTelemetry Collector write the export's logs to files.

Claude Desktop's records [identify the user](#user-attribution). With [content capture](#content-capture) on, the records also hold content such as what people type and what Claude answers. The other exporters in your logs pipeline also receive that content.

In your collector's configuration, add one of these exporters to the logs pipeline. The files then hold every log that the pipeline receives, including logs from other applications. The [file exporter](https://github.com/open-telemetry/opentelemetry-collector-contrib/tree/main/exporter/fileexporter) and the S3 exporter are part of the OpenTelemetry Collector's contrib distribution.

> [tab] Folder
>
> Before you restart the collector, create the folder `/var/log/claude-otlp`. Let the collector's account write to the folder, and let only that account and the people who analyze the files open the folder. If the collector runs in a container, put the folder on a volume that outlives the container.
>
> ```yaml theme={null}
> exporters:
>   file/claude:
>     path: /var/log/claude-otlp/logs.jsonl
>     # Without rotation, the collector empties the file each time it starts.
>     rotation:
>       max_megabytes: 100  # start a new file at this size
>       max_backups: 0      # no limit on the number of earlier files
>       max_days: <days>    # delete earlier files after this many days
> service:
>   pipelines:
>     logs:
>       receivers: [otlp]
>       exporters: [file/claude]  # plus your existing exporters
> ```
>
> Restart the collector. After someone runs a task or a Code session, `logs.jsonl` gains lines of OTLP JSON.

> [tab] S3 bucket
>
> Give the collector credentials that can write to the bucket, as the [S3 exporter](https://github.com/open-telemetry/opentelemetry-collector-contrib/tree/main/exporter/awss3exporter) documentation describes. Let only the people who analyze the files read the bucket.
>
> ```yaml theme={null}
> exporters:
>   awss3/claude:
>     s3uploader:
>       region: <region>
>       s3_bucket: <bucket-name>
>       s3_prefix: desktop
>       unique_key_func_name: uuidv7  # no two files get the same name
>     marshaler: otlp_json
> service:
>   pipelines:
>     logs:
>       receivers: [otlp]
>       exporters: [awss3/claude]  # plus your existing exporters
> ```
>
> Restart the collector. After someone runs a task or a Code session, OTLP JSON files appear in the bucket under `desktop/year=<YYYY>/month=<MM>/day=<DD>/hour=<HH>/minute=<mm>/`.

### Check content capture on a device

To check whether a device sends what people type and the inputs of Claude's tools, search the [stored files](#store-the-opentelemetry-logs-in-files) for a test prompt.

**1. Send a test prompt**

On the device, send the prompt `Run this command: echo laptop1-capture-check` in a new task or a new [Code](/docs/third-party/claude-desktop/code) session, and approve the command if Claude asks. For each check, replace `laptop1` in the prompt and in the search with a new name of letters, digits, and hyphens, so that the search finds only this check's lines.

**2. Search the files**

About ten seconds after Claude replies, run this search in a terminal on the collector's host:

```bash wrap theme={null}
grep -rohE '(prompt|tool_input)"[^}]*laptop1-capture-check' \
  /var/log/claude-otlp | sort -u
```

For an S3 bucket, create an empty folder and download into it the files written since you sent the prompt. Search that folder instead, and then delete it.

A line that starts with `prompt` shows that `userPrompts` is on. A line that starts with `tool_input` shows that `toolDetails` is on.

* **The line for a category that you set is missing**: check [`otlpContentCapture`](/docs/third-party/claude-desktop/configuration#otlpcontentcapture), restart Claude Desktop, and run the check again.
* **The files gained no records**: check [`otlpEndpoint`](#set-up-the-export) and the collector's own log.