# Unified Claude in Claude Desktop on 3P
Source: https://claude.com/docs/third-party/claude-desktop/unified-claude

Unified Claude brings quick chats and longer agentic tasks together in the Claude tab of Claude Desktop on third-party platforms.

With Unified Claude, users of Claude Desktop on third-party (3P) get a single **Claude** tab for both quick chats and longer agentic tasks. [Code](/docs/third-party/claude-desktop/code) stays separate. Unified Claude is [on by default](#enabling-unified-claude) in current versions of Claude Desktop.

## What users see with Unified Claude

With Unified Claude on, users type into the message box on the home screen without first choosing between a chat and a task. Each message sent from the home screen starts a task. On a device without Claude's virtual machine, the user gets [tasks without shell commands](/docs/third-party/claude-desktop/installation#tasks-without-the-virtual-machine).

Earlier versions of Claude Desktop start a [chat](/docs/third-party/claude-desktop/chat) instead of a task on these devices:

* **Before Claude Desktop 20.3155.0**: a device where the app finds that the virtual machine can't run
* **Before Claude Desktop 20.10192.0**: a Windows device with the legacy `.exe` install

A task is a conversation in the Claude tab in which Claude has more tools than in a chat. For example, Claude can create and change files in folders the user attaches, and create scheduled tasks.

In Claude Desktop 20.10192.0 or later, if a user attaches a text file without saying what to do with it, and the file contains instructions, Claude usually asks the user before it follows them. To have Claude follow the instructions right away, the user says so in the message.

Users keep their earlier chats and tasks, and the sidebar lists them together.

### Research

In Claude Desktop 20.24353.0 or later, a user can turn on **Research** in the **+** menu of the message box. Claude then searches the web and the user's connectors, and writes a report with sources. A message with **Research** on can take dozens of requests to your inference provider, which count toward the user's [token limit](/docs/third-party/claude-desktop/configuration#inferencemaxtokensperwindow).

Research has no configuration key of its own. If you [turn off web search](/docs/third-party/claude-desktop/web-tools#disabling-web-tools), or your provider [has none](/docs/third-party/claude-desktop/web-tools#web-search) and you configure none, Claude searches only the user's connectors, and the menu doesn't offer **Research** to a user who has no connector.

### First start for a new user

In Claude Desktop 20.3155.0 or later, the app asks a new user what kind of work they do before it shows the home screen. A user counts as new when the app's [data folder](/docs/third-party/claude-desktop/data-storage#where-data-lives) for the user's account on the device holds nothing from earlier use, so an update of the app doesn't bring up the question. The app also doesn't ask on a Windows virtual desktop if it recognizes the desktop as one that [resets when users sign out](/docs/third-party/claude-desktop/data-storage#virtual-desktops). While [product analytics](/docs/third-party/claude-desktop/telemetry#non-essential-telemetry) are on, they can include the answer.

If the user has a connector, a plugin, or a plugin marketplace from your configuration, Claude can then start a guided setup as the user's first task. In that task, Claude shows the user the plugins and connectors that your organization set up. The task sends requests to your inference provider, as any other task does.

In Claude Desktop 20.10192.0 or later, you can skip both the question and the guided setup by setting [`disableFeatureDiscovery`](/docs/third-party/claude-desktop/configuration#disablefeaturediscovery) to `true`. That key also hides the app's announcements of new features. Users can still start the guided setup themselves by entering `/setup-claude` in the message box.

## Enabling Unified Claude

When a current version of Claude Desktop starts, it reads an unset [`desktopHome`](/docs/third-party/claude-desktop/configuration#desktophome) as `standard`, the value that turns on Unified Claude. The [configuration changelog](/docs/third-party/claude-desktop/configuration-changelog) lists the releases that changed this default.

> [!WARNING]
>
> The default turns on chats and tasks even if [`chatTabEnabled`](/docs/third-party/claude-desktop/configuration#chattabenabled), `chatAdvancedFileAnalysisEnabled`, or [`coworkTabEnabled`](/docs/third-party/claude-desktop/configuration#coworktabenabled) is `false`. Since December 17, 2026, this includes a configuration that used those keys to leave only Code on.
>
> To keep only Code, set `desktopHome` to `off`.
>
> * **Enterprise Admin Console**: If your settings left only Code on, the [console](/docs/third-party/claude-desktop/admin-console#unified-claude-in-the-admin-console) does this for you.
> * **A bootstrap server**: Set `desktopHome` in your [bootstrap response](/docs/third-party/claude-desktop/bootstrap). Once Claude Desktop gets a bootstrap response, it ignores `desktopHome` in your [MDM profile](/docs/third-party/claude-desktop/mdm), even if the response leaves the key out.

If you use [`chatSessionRetentionDays`](/docs/third-party/claude-desktop/configuration#chatsessionretentiondays), set [`taskSessionRetentionDays`](/docs/third-party/claude-desktop/configuration#tasksessionretentiondays) as well. On a [Claude apps gateway](https://code.claude.com/docs/en/claude-apps-gateway), and before Claude Desktop 19.28495.0, use that key's [earlier name](/docs/third-party/claude-desktop/configuration#earlier-names-of-six-keys), `coworkSessionRetentionDays`. `taskSessionRetentionDays` covers every task, including new conversations that start as tasks, as described under [Automatic deletion of idle sessions](/docs/third-party/claude-desktop/data-storage#automatic-deletion-of-idle-sessions).

With Unified Claude on, a device that can run Claude's virtual machine needs the VM workspace bundle. A device that doesn't have the bundle downloads it (more than 1 GB) from `downloads.claude.ai` when the user starts their first new conversation. If a proxy or firewall limits downloads on your network, make the changes under [Workspace or Claude CLI fails to download](/docs/third-party/claude-desktop/installation-troubleshooting#workspace-or-claude-cli-fails-to-download).

To control Unified Claude, use the setting for your deployment:

* **Enterprise Admin Console**: In **Organization settings**, go to the **Capabilities** page under **Desktop 3P** and find the **Unified Claude** switch under **Allowed surfaces**, as described under [Unified Claude in the admin console](/docs/third-party/claude-desktop/admin-console#unified-claude-in-the-admin-console).
* **MDM or a bootstrap server**: Set [`desktopHome`](/docs/third-party/claude-desktop/configuration#desktophome):
  * **`standard`**: Unified Claude is on. Use this value to turn on Unified Claude in earlier versions of Claude Desktop.
  * **`off`**: the Claude tab is off.
  * **A value that Claude Desktop doesn't recognize**, such as `Standard`: Claude Desktop reads it as `off`.

## How Unified Claude interacts with other settings

Claude Desktop ignores [`chatTabEnabled`](/docs/third-party/claude-desktop/configuration#chattabenabled), `chatAdvancedFileAnalysisEnabled`, and [`coworkTabEnabled`](/docs/third-party/claude-desktop/configuration#coworktabenabled) when your configuration sets `desktopHome`, whether to `standard` or to `off`. It also ignores them while Unified Claude is on by default.

Your other settings still apply, including [`isClaudeCodeForDesktopEnabled`](/docs/third-party/claude-desktop/configuration#isclaudecodefordesktopenabled), which controls Code.

To limit what Claude can do in a task, use settings such as [`disabledBuiltinTools`](/docs/third-party/claude-desktop/configuration#disabledbuiltintools), [`builtinToolPolicy`](/docs/third-party/claude-desktop/configuration#builtintoolpolicy), [`allowedWorkspaceFolders`](/docs/third-party/claude-desktop/configuration#allowedworkspacefolders), and [`scheduledTasksEnabled`](/docs/third-party/claude-desktop/configuration#scheduledtasksenabled). For example, to stop Claude from running shell commands, add `"Bash"` to `disabledBuiltinTools`. That entry applies in Code sessions too, as described under [Sandbox network access](/docs/third-party/claude-desktop/chat#sandbox-network-access).

## Give users ready-made projects

In Claude Desktop 20.10192.0 or later, you can add projects that you prepare, with instructions for Claude, to every user's projects. Update your devices first, because an [earlier version doesn't recognize the key](/docs/third-party/claude-desktop/mdm#keys-that-an-earlier-version-does-not-recognize). Then list the projects in [`managedProjects`](/docs/third-party/claude-desktop/configuration#managedprojects):

```json theme={null}
{
  "managedProjects": [
    {
      "id": "release-notes",
      "name": "Release notes",
      "description": "Draft release notes in the company's format",
      "instructions": "Write one short paragraph for each change, and name the team that made it."
    }
  ]
}
```

Each user gets their own copy of the project on the device, under **Projects**. Claude gets the project's instructions in every task in the project. In the [in-app configuration window](/docs/third-party/claude-desktop/in-app-configuration), the **Add** menu of **Managed projects** also offers **Ask your org**, a project in which Claude answers questions about your organization from the connectors that the user has on.

* **If you change an entry**: the change reaches only the copies whose name, description, and instructions the user hasn't changed
* **If a user deletes their copy**: the project doesn't come back for that user. An entry with a new `id` makes a new project for everyone.
* **If you remove an entry**: users keep their copy

## Let users start incognito chats

In Claude Desktop 20.10192.0 or later, you can let users start incognito chats. An incognito chat stays out of the user's history and search, and Claude doesn't use [memory](/docs/third-party/claude-desktop/data-storage#memory) in it. Update your devices first, because an [earlier version doesn't recognize the key](/docs/third-party/claude-desktop/mdm#keys-that-an-earlier-version-does-not-recognize). Then set [`incognitoChatsEnabled`](/docs/third-party/claude-desktop/configuration#incognitochatsenabled) to `true`. The key is off by default.

Users then start an incognito chat with **Use incognito**, the ghost icon at the top right of the home screen.

* **When the app deletes the chat**: Claude Desktop deletes an incognito chat from the device when the app quits or restarts, or when the user signs out. After a crash, the app deletes the chat the next time that the user starts the app. While the app stays open, it deletes an incognito chat that nobody has used for 30 days, or for the number of days in [`chatSessionRetentionDays`](/docs/third-party/claude-desktop/configuration#chatsessionretentiondays) if you set that key. Deleted chats can't be recovered, so leave `incognitoChatsEnabled` unset if your organization must keep users' conversations.
* **Who gets the content**: your inference provider gets what any chat sends, and a connector gets the calls that Claude makes to it. Your [OpenTelemetry collector](/docs/third-party/claude-desktop/telemetry-export) gets nothing about incognito chats.
* **What Claude can't do**: Claude can read the files that the user attaches, but can't create or change files or artifacts, and can't run code
* **Plugins**: plugins that the user uploaded, or installed from a marketplace that isn't your organization's, don't load. Your organization's plugins load, and so do plugins from its marketplaces. Their [hooks](/docs/third-party/claude-desktop/hooks#plugin-hooks) receive prompts and tool results, as in any chat.

If you turn the key off again, users can't start new incognito chats. The ones that are open continue, and the app still deletes them.

## Location metadata in Claude Desktop

Claude is told each user's time zone, so that it can work with the user's dates and times. In Claude Desktop 20.10192.0 or later, you can keep the time zone from Claude:

* **For one user**: the user turns off the **Location metadata** switch in **Settings > Privacy**
* **For everyone**: set [`locationMetadataEnabled`](/docs/third-party/claude-desktop/configuration#locationmetadataenabled) to `false`. Users then see the switch off and can't turn it on. Update your devices first, because an [earlier version doesn't recognize the key](/docs/third-party/claude-desktop/mdm#keys-that-an-earlier-version-does-not-recognize).

With the switch off, Claude Desktop doesn't tell Claude the time zone, except in Code sessions on an SSH host that the user started before the change. In a task or a Code session on the user's computer, Claude can still find out the time zone from that computer's clock. Claude Desktop doesn't tell Claude the user's city or region, whether the switch is on or off.