# Manage Claude Desktop updates
Source: https://claude.com/docs/third-party/claude-desktop/updates

Control when Claude Desktop on 3P installs updates, switch to a slower release channel, or disable auto-update and distribute each version yourself.

By default, on macOS and Windows, Claude Desktop downloads updates from Anthropic's update server automatically. On Linux, new versions of the standard package arrive [through apt](/docs/third-party/claude-desktop/telemetry#auto-updates), whatever the value of `disableAutoUpdates`.

In third-party (3P) deployments you can:

* **[Leave auto-update enabled](#when-automatic-updates-install)** (recommended) so fixes reach users without IT intervention
* **[Switch to a slower release channel](#switch-to-a-slower-release-channel)** so devices get releases later
* **[Disable auto-update](#disable-auto-update)** and distribute new versions through your MDM on your own schedule

See [Auto-update hosts](/docs/third-party/claude-desktop/firewall#auto-update-hosts) for the network paths the updater uses.

## When automatic updates install

Once Claude Desktop has downloaded an update, it restarts itself to install the update after 10 minutes with no Claude window in use and no task running. It also waits while an export or import that someone started is still running. On macOS it reopens by itself; on Windows, it may stay closed until someone opens it.

If the update still isn't installed 72 hours after the download, the app restarts itself, waiting for 10 minutes of user inactivity before doing so. A notification appears one minute before that restart. This enforcement is always on. The hours count only while the app is open and the computer is awake.

To install updates sooner, set either of these keys:

* [`autoUpdaterEnforcementHours`](/docs/third-party/claude-desktop/configuration#autoupdaterenforcementhours): shortens the 72-hour enforcement window (1 to 72 hours; values above 72 are rejected). The key doesn't delay an update, which usually installs sooner. Setting the key also has these effects:
  * The restart happens as soon as the window ends, without waiting for a pause in user activity.
  * An automatic update skips the wait of up to 12 hours that it otherwise makes on a Low Data or metered network.
* [`autoUpdaterIdleRestartHours`](/docs/third-party/claude-desktop/configuration#autoupdateridlerestarthours): lets an update install sooner on an idle device where a Claude window stays in front. Set it to a number of hours below the enforcement window.

With or without `autoUpdaterEnforcementHours`, the enforced restart waits while Claude is working on a task or the update server gives no answer.

## Switch to a slower release channel

To switch, set [`releaseChannel`](/docs/third-party/claude-desktop/configuration#releasechannel) to `staggered`. `releaseChannel` has no effect on Linux or on installs from the Microsoft Store.

* **`stable`** (default): devices take each release as it rolls out.
* **`staggered`**: devices typically trail `stable` by 7-14 days. Usually once a week, Anthropic marks a tested release from `stable` as the new `staggered` release. Urgent fixes may be released sooner. Features and fixes, including security fixes, reach `staggered` devices later.

> [!WARNING]
>
> `stable` is the default. Moving a device from `staggered` to `stable` updates it to a newer release, and setting `staggered` again doesn't move it back to the older one. Removing `releaseChannel`, or setting it only where the device doesn't read it, does the same. A device on `staggered` that's ahead of the `staggered` release gets no updates until `staggered` passes its version.

### See which release is next

You can usually tell a week ahead which release devices on `staggered` get next, so you have time to tell your users. Anthropic aims to move `staggered` every Thursday, to the newest `stable` release that has been out for at least a week. That's usually the release that the [changelog](/docs/cowork/changelog) dates to the Thursday before.

If Anthropic has fixed something in that release since, `staggered` gets the fixed version, and only the last part of the version number differs. For example, v19.9903.0 and its fix v19.9903.1 came out on a Thursday, and Anthropic moved `staggered` to v19.9903.1 on the next Thursday.

Use this weekly pattern as a guide. Anthropic may choose another day or another release, for example because of a critical security fix. To hear about each release when it comes out, subscribe to the changelog's [RSS feed](https://claude.com/docs/cowork/changelog/rss.xml).

### Where to set the release channel

App versions from before `releaseChannel` existed may reject a Windows or Linux machine policy that names it, and then turn off local settings.

Set `releaseChannel` in:

* **An MDM profile that sets only [app-behavior keys](/docs/third-party/claude-desktop/mdm#update-keys-and-managed-precedence)**: put the key in that profile, even if the device also has a bootstrap server or the admin console
* **A [bootstrap server](/docs/third-party/claude-desktop/bootstrap)**: return the key from the server, because [its response replaces the value in the profile that sets `bootstrapUrl`](/docs/third-party/claude-desktop/configuration-format#which-configuration-source-applies-on-a-device)
* **The [admin console](/docs/third-party/claude-desktop/admin-console)**: open **Organization settings**, go to the **Telemetry & updates** page, and set the **Release channel**
* **Any other configuration, with no bootstrap server and no admin console**, such as an MDM profile that sets the inference provider: put the key with the rest of that configuration

## Disable auto-update

To stop automatic updates, set [`disableAutoUpdates`](/docs/third-party/claude-desktop/configuration#disableautoupdates) to `true` where you would set [`releaseChannel`](#where-to-set-the-release-channel). In the admin console, turn on the **Block auto-updates** switch on the **Telemetry & updates** page. On Linux, `disableAutoUpdates` doesn't stop updates of the standard package, so [turn off Anthropic's apt repository](/docs/third-party/claude-desktop/telemetry#auto-updates).

Your IT team then distributes each new version. Disabling auto-update is required for [air-gapped environments](/docs/third-party/claude-desktop/offline-installation).

## Restart open apps after you install a new version

When you install new versions with your own tools, an install can land while Claude Desktop is open. If you set [`disableAutoUpdates`](/docs/third-party/claude-desktop/configuration#disableautoupdates), the open app finds the newer version on the device and shows **Relaunch to update** in the sidebar. Clicking **Relaunch to update** moves the person to the newer version.

* **macOS**: install while Claude Desktop isn't running. Otherwise have people quit and reopen Claude Desktop, or click **Relaunch to update** where it shows, soon after the install. Until they do, new windows and some features may fail even while the open window still works.
* **Windows**: with `disableAutoUpdates` set, the app shows **Relaunch to update** for installs from the `.msix` package. Clicking it closes Claude Desktop, and Windows may then open the newer version. If Claude Desktop stays closed, open it again to get the newer version. Quitting and reopening Claude Desktop without the click can start the earlier version again, while signing out of Windows and back in moves the person to the newer version.
* **Linux**: the open app shows **Relaunch to update** after `apt` installs the newer version.

### Restart open apps automatically

With `disableAutoUpdates` set, you can also have Claude Desktop restart itself when nobody clicks **Relaunch to update**. Two keys control the restart:

* [`installedUpdateEnforcementEnabled`](/docs/third-party/claude-desktop/configuration#installedupdateenforcementenabled): set it to `true` to turn on the restart, which is off by default
* [`installedUpdateEnforcementHours`](/docs/third-party/claude-desktop/configuration#installedupdateenforcementhours): how long the app waits after it finds the newer version. With a number from 1 to 72, the app restarts when those hours end, even while someone is using the computer. With the key unset, the app waits 72 hours and then until the computer has been idle for 10 minutes.

The hours count only while the app is open and the computer is awake, and they start again from zero each time the app starts. The restart also waits while Claude is working on a task, except a task on an SSH host that the app expects to pick up again afterward.

On Windows, the restart covers installs from the `.msix` package. Claude Desktop closes and switches to the newest version on the device, and Windows may then open it. If the configuration that turns on the restart also reaches Windows devices, plan for the following:

* **Claude Desktop can stay closed**: if Windows doesn't open Claude Desktop, scheduled tasks and other background work stop until someone opens it.
* **Windows can refuse the switch**: Claude Desktop comes back on the version it had and shows **Relaunch to update** again. Claude Desktop doesn't try the switch again by itself until it next starts, such as after someone quits and reopens it, or until you install a newer version.
* **Other people use the same computer**: the switch can end the tasks of anyone else signed in to it, and the newest version on the device can be one that was installed for someone else.

Set the restart keys in the same place as `disableAutoUpdates`, such as the same MDM profile or configuration file. If an MDM profile that sets only [app-behavior keys](/docs/third-party/claude-desktop/mdm#update-keys-and-managed-precedence) sets `installedUpdateEnforcementHours`, the device ignores `installedUpdateEnforcementEnabled` from every other source, such as a configuration file or a bootstrap server, so set `installedUpdateEnforcementEnabled` in that profile too.

> [!NOTE]
>
> Add the restart keys after your devices have a version that supports them. An earlier version can show people a configuration warning at every launch, or reject the managed configuration that holds the keys and ignore the device's own configuration too.

## Update Claude Desktop on Macs with standard user accounts

On a Mac where you installed the `.pkg` of Claude Desktop 7.37095.0 or later, a user with a standard account gets automatic updates with no administrator prompt.

macOS asks a standard user for an administrator's name and password before an update installs in these cases:

* **Macs where the app came from an earlier `.pkg`, or is in `/Applications` from the `.dmg`**: [deploy the `.pkg` of Claude Desktop 7.37095.0 or later](#deploy-the-pkg-over-an-earlier-install).
* **Macs that several people use**: after an update installs for one standard user, macOS asks the Mac's other standard users before the next update installs. After an update installs for an administrator, or after an administrator enters their name and password at that prompt, macOS asks every standard user. To avoid the prompt on such a Mac, [stop automatic updates](#disable-auto-update) and deploy each version yourself.
* **Macs with a [bootstrap server](/docs/third-party/claude-desktop/bootstrap) or the [admin console](/docs/third-party/claude-desktop/admin-console)**: until the app has downloaded the server's or console's configuration once for a user, macOS can ask that user. For example, macOS can ask before the user's first sign-in.

### Deploy the PKG over an earlier install

The `.pkg` must be at least as new as the app on the Mac, because macOS leaves a newer app unchanged and still reports that the install succeeded. The [`.pkg` download link](https://claude.ai/api/desktop/darwin/universal/pkg/latest/redirect) serves the newest version whose rollout has completed.

1. Send a `GET` request to the download link without following the redirect, and read the version number in the `Location` header.
2. Wait until that version is 7.37095.0 or later and at least as new as the app on the Mac.
3. Deploy the `.pkg` with your MDM, without repackaging it, while Claude Desktop isn't running.