# Track usage with tags (beta)
Source: https://claude.com/docs/third-party/claude-desktop/usage-tags

Define tags that users fill in on projects, chats, and sessions in Claude Desktop on 3P, and see what work costs in your collector or at your gateway

A tag is a label that you define and users fill in, so that you can see what work costs. For example, an organization that bills its work to clients can define a `client` tag. Users fill in the tag on a project and, if you allow it, on a single chat or session. Your [collector](/docs/third-party/claude-desktop/telemetry-export) receives the value with the usage of that work, and you can also send the value to your model provider in a request header.

Tags require Claude Desktop 18.57950.1 or later. Tags on chats, sessions, and scheduled tasks require Claude Desktop 19.28495.1 or later. Tags on Code sessions over SSH or in WSL, and `header`, do too. Earlier versions ignore `chatsAndSessions` and `header`.

## Define tags

Define the tags in the [`usageTags`](/docs/third-party/claude-desktop/configuration#usagetags) setting:

```json theme={null}
{
  "usageTags": [
    {
      "name": "client",
      "required": true,
      "chatsAndSessions": "required",
      "header": "X-Client"
    },
    {
      "name": "team",
      "values": ["Audit", "Tax"],
      "chatsAndSessions": "optional"
    }
  ]
}
```

Each tag takes these fields:

| Field | Description |
| - | - |
| `name` | The tag's name: up to 64 letters, digits, dots, hyphens, and underscores. |
| `values` | Optional. The values that users can choose from. Without this field, users type any text. |
| `required` | Optional. When `true`, users must fill in the tag to create a project. |
| `chatsAndSessions` | Optional. Whether users can add the tag to chats, sessions, and scheduled tasks that aren't in a project: `off` (the default), `optional`, or `required`. |
| `header` | Optional. The name of a request header that carries the tag's value to your model provider: up to 64 letters, digits, hyphens, and underscores. Claude Desktop ignores a tag whose `header` has any other character. [Don't name a header that carries a credential](#see-cost-by-tag-at-your-gateway-or-provider). |

A tag can have up to 1,000 values of up to 80 characters each. In Claude Desktop 20.10192.0 or later, you can type the values in the [in-app configuration window](/docs/third-party/claude-desktop/in-app-configuration), one per line, or add them from a file with **Import CSV**.

With `chatsAndSessions` set to `required`, the first message waits until the tag has a value, and so does the creation of a scheduled task. That setting isn't a guarantee: for example, a scheduled task that already exists doesn't ask, so usage without the tag can still reach your collector.

## Where users fill in tags

Users fill in tags in these places:

* **A project**: when they create it, and in the **Tags** section of [the project's page](/docs/third-party/claude-desktop/import#open-the-page-of-a-project). Everything in the project gets the project's tags, and can't have others.
* **A chat or session**: in the **+** menu, under **Tags**. To change a tag later, users select it in the title bar. The change applies from their next message, or from a later one if Claude is still working. The tags of a Code session can't be changed after it starts.
* **A scheduled task**: in its form. Each run gets the task's tags. A task that Claude schedules gets the tags of the chat or session that made it.

A new chat, session, or scheduled task starts with the values that the user last chose on that computer. Quick Entry uses the same values and doesn't show them.

## See cost by tag in your collector

After you [set up the export](/docs/third-party/claude-desktop/telemetry-export#set-up-the-export), your collector receives each value as an attribute named `claude.project.` followed by the tag's name, for example `claude.project.client`, whether the tag is on a project, a chat, or a session. To see the cost by client, sum the `claude_code.cost.usage` metric by `claude.project.client`.

A Code session can also get tags from a project, depending on where it runs:

* **On the user's computer, in a folder that belongs to one project with tags**: the attribute is also on the session's telemetry. An archived project gives none.
* **In a folder that belongs to two projects**: in Claude Desktop 20.12914.0 or later, the session gets the tags of the project whose folder is nearest, or neither project's tags if both projects have the same folder. In earlier versions, the session gets neither project's tags.
* **Over SSH or in WSL**: the session gets only its own tags

## See cost by tag at your gateway or provider

Give the tag a `header`. Each model request of a tagged chat, task, or Code session then carries the value, for example `X-Client: Acme`, with or without a collector.

* **Encoding**: Claude Desktop percent-encodes characters outside printable ASCII, so `Zürich` arrives as `Z%C3%BCrich`.
* **Same name elsewhere**: the tag's header replaces a header of the same name from [`inferenceCustomHeaders`](/docs/third-party/claude-desktop/configuration#inferencecustomheaders) or a credential helper. A request without the tag keeps that header.
* **No header**: a Code session that a [launcher](/docs/third-party/claude-desktop/code-launcher) starts doesn't send the header.
* **Trust**: the header holds what the user chose, so don't grant access by it, and don't name a header that carries a credential, such as `Authorization`.