# Deploy Claude Desktop on 3P with Google Cloud's Agent Platform
Source: https://claude.com/docs/third-party/claude-desktop/vertex

Set up Google Cloud, choose an authentication path for your organization, and configure Claude Desktop on 3P to use Claude models on Google Cloud's Agent Platform

This page is for IT administrators who deploy Claude Desktop on 3P with Google Cloud's Agent Platform (formerly Vertex AI). If you only need the list of configuration keys, skip to [Configuration keys](#configuration-keys).

> [!NOTE]
>
> If your organization uses the Google Cloud offering that Anthropic operates, see [Deploy with Claude Models on Google Cloud (Anthropic managed)](/docs/third-party/claude-desktop/google-cloud-anthropic-managed).

## Choose an authentication approach

Claude Desktop can authenticate to Google Cloud's Agent Platform in several ways. The right way depends on whether your users have Google identities and whether you need per-user attribution in Cloud Audit Logs.

| Scenario | Use | Per-device prerequisite | Per-user Cloud Audit Logs identity | Notes |
| - | - | - | - | - |
| Proof of concept, single team | [Service-account key](#credentials-file) (`inferenceVertexCredentialsFile`) | The key file on each device | No (shared service account) | A long-lived secret distributed to every device. Simplest to start; not recommended for broad rollout. |
| Users have Google Workspace or Cloud Identity accounts | [In-app Google sign-in](#in-app-google-sign-in) (`inferenceVertexOAuth*`) | None | Yes | Users sign in with their Google account inside the app. |
| Users authenticate with a third-party IdP (Entra ID, Okta, Ping, …) and you don't want to provision Google identities | [In-app Workforce Identity sign-in](#in-app-workforce-identity-sign-in) (`inferenceVertexWorkforce*`) | None | Yes (workforce-pool principal) | Users sign in with their corporate identity inside the app. The app runs PKCE against your IdP and exchanges the ID token at Google STS. |
| Your organization already has tooling that obtains a bearer token accepted by Google Cloud's Agent Platform | [Credential helper](/docs/third-party/claude-desktop/configuration#inferencecredentialhelper) (`inferenceCredentialHelper`) | The helper executable on each device | Depends on what the helper obtains | The helper prints a token, and the app sends that token as the bearer token on each inference request. |
| You already operate an LLM proxy | [Gateway provider](/docs/third-party/claude-desktop/gateway) instead of Google Cloud's Agent Platform | None | At your gateway | The proxy holds the Google Cloud credentials; the app authenticates only to the proxy. |

> [!WARNING]
>
> If your Google Workspace or Cloud Identity organization enforces a **Google Cloud session length** of a few hours or less (in the Google Admin console, under **Security > Google Cloud session control**), the in-app Google sign-in stores a refresh token that is subject to that policy, and users will be prompted to sign in again each time the refresh token expires. For short session policies, either mark your OAuth client as a [trusted app exempt from reauthentication](https://support.google.com/a/answer/9368756), or use a service-account key, Workforce Identity sign-in, or the gateway provider instead.

## Set up Google Cloud

Complete these steps once per Google Cloud project, regardless of which authentication approach you chose. You need a project with Owner or Editor access.

**1. Enable the Vertex AI API**

In the [Google Cloud console](https://console.cloud.google.com/apis/library/aiplatform.googleapis.com), enable the **Vertex AI API** for your project.

**2. Enable Claude models in Model Garden**

In the [Model Garden](https://console.cloud.google.com/vertex-ai/model-garden), locate the Claude models you intend to deploy and click **Enable** on each. Model availability varies by region; enable them in the region you will set as `inferenceVertexRegion`.

**3. Grant users access to Google Cloud's Agent Platform**

Each authenticated principal needs permission to call the model. On the project's **IAM** page, grant the **Vertex AI User** role (`roles/aiplatform.user`) to:

* the service account, if using a service-account key file
* the Google group containing your users, if using in-app Google sign-in

If your organization uses a narrower custom role, it must include at minimum `aiplatform.endpoints.predict`.

**4. Federate to your IdP (optional)**

If your users sign in with Microsoft Entra ID, Okta, or another identity provider and don't have Google accounts, use [in-app Workforce Identity sign-in](#in-app-workforce-identity-sign-in) (recommended). Or give them Google identities that your identity provider backs, as [Federate to a third-party identity provider](#federate-to-a-third-party-identity-provider) describes, and use in-app Google sign-in.

## Prepare devices

### Credentials file

Create a service account in your project, grant it the **Vertex AI User** role, and download its JSON key. Distribute the key file to a fixed path on each device through your device-management tooling and set `inferenceVertexCredentialsFile` to that path.

`inferenceVertexCredentialsFile` accepts any Application Default Credentials JSON format, so if your environment already produces an `authorized_user` file (from `gcloud auth application-default login`) or an `external_account` Workforce Identity Federation configuration, you can set the key to that file's path instead. For `external_account` files, the `credential_source` must be of type `file` or `url` (`executable` sources are not supported), and separate tooling on the device must obtain the IdP token and write it to the configured location; Claude Desktop does not perform that step.

If your file's `token_url` or `service_account_impersonation_url` is outside Google's own services, or its `universe_domain` isn't `googleapis.com`, see [Credentials files that Claude refuses](#credentials-files-that-claude-refuses).

### In-app Google sign-in

No per-device preparation is required. The sign-in experience uses a Google OAuth client that **you create in your own Google Cloud project**; Anthropic does not provide or operate an OAuth client for this flow. Distribute the OAuth client ID and secret in the managed configuration (see [Configure the app](#configure-the-app)).

For token storage and the limits of this approach, see [How in-app Google sign-in works](#how-in-app-google-sign-in-works).

#### Create the OAuth client

**1. Configure the OAuth consent screen**

In the Google Cloud Console, in the project where you enabled Claude models, open **APIs & Services → OAuth consent screen**.

If your project belongs to a Google Workspace organization, select the **Internal** user type. Internal apps are limited to users in your Workspace and do not require Google verification, regardless of which scopes they request.

If the project is not in a Workspace organization, you must use the **External** user type. Because this flow requests the `https://www.googleapis.com/auth/cloud-platform` scope, Google classifies the app as using a sensitive scope, and publishing it beyond test users requires Google's OAuth verification process. For that reason, Internal is strongly recommended for enterprise deployments.

**2. Create a Desktop OAuth client**

In **APIs & Services → Credentials**, choose **Create credentials → OAuth client ID**, and select **Desktop app** as the application type.

Record the generated **Client ID** (ending in `.apps.googleusercontent.com`) and **Client secret**. For installed applications, Google does not treat the client secret as confidential; the flow is protected by PKCE and by the loopback redirect, so it is safe to distribute the secret in a managed configuration profile.

You do not need to add redirect URIs. Desktop-app clients permit loopback (`http://127.0.0.1:<port>`) redirects automatically.

#### Federate to a third-party identity provider

The in-app sign-in always opens Google's authorization endpoint, because Google Cloud's Agent Platform only accepts Google-issued access tokens. To have users authenticate with your organization's own identity provider (Microsoft Entra ID, Okta, Ping, or an in-house SAML IdP) instead of a Google password, configure Cloud Identity as a broker:

1. In the Google Admin console, set up [SSO with a third-party IdP](https://support.google.com/cloudidentity/answer/12032922) and assign the SSO profile to your Claude Desktop users' organizational unit.
2. Provision those users into Cloud Identity (via SCIM from your IdP, or Google Cloud Directory Sync) so IAM grants resolve.
3. Optionally set `inferenceVertexOAuthLoginHint` so Google skips its own account chooser and routes straight to your IdP with the user's identity pre-filled.

### In-app Workforce Identity sign-in

No per-device preparation is required, and users need no `gcloud` CLI, helper script, or Google identity.

**1. Create a workforce pool**

In Google Cloud, create a [workforce pool](https://cloud.google.com/iam/docs/workforce-identity-federation) with an OIDC provider pointing at your organization's IdP, and grant the pool's principals the **Vertex AI User** role on the project.

**2. Register an OAuth client in your IdP**

In your IdP, register a native OAuth client for the app. The app does not send a client secret in this flow, so the client must be public (no client authentication) with PKCE required. The sign-in redirect lands on `http://127.0.0.1:<port>/callback`, where the operating system chooses `<port>` on each sign-in:

* If your IdP permits loopback redirect URIs on any port (the [RFC 8252](https://datatracker.ietf.org/doc/html/rfc8252#section-7.3) native-app pattern, supported by Microsoft Entra ID under the **Mobile and desktop applications** platform), register `http://127.0.0.1/callback` and leave `redirectPort` unset.
* If your IdP requires an exact registered redirect URI (such as Okta or PingFederate), set the `redirectPort` field of `inferenceVertexWorkforceOidc` to a fixed port and register the resulting URI exactly, for example `http://127.0.0.1:53180/callback`.

Register the redirect URI with `127.0.0.1` rather than `localhost`, because the app uses `127.0.0.1` by default and most IdPs do not treat the two as interchangeable. If your IdP accepts only `localhost` in a registered redirect URI, set the `redirectHost` field of [`inferenceVertexWorkforceOidc`](/docs/third-party/claude-desktop/configuration#inferencevertexworkforceoidc) to `localhost` and register `http://localhost/callback` instead, or `http://localhost:<port>/callback` when you set `redirectPort`.

> [!NOTE]
>
> If you manage this configuration from the Enterprise Admin Console, and developers sign in to your organization from Claude Code in the terminal, add a second redirect URI before they use Claude Code 2.1.345 or later. See [Register the redirect URI for the terminal](/docs/third-party/claude-desktop/admin-console-claude-code#register-the-redirect-uri-for-the-terminal). If `inferenceVertexWorkforceAuthFlow` is `broker`, developers keep using their own Google Cloud credentials in the terminal, and you need the second URI only if you [allow browser sign-in](/docs/third-party/claude-desktop/entra-broker#allow-browser-sign-in-where-your-gateway-uses-the-entra-broker).

**3. Distribute the configuration**

Set these keys in the [managed configuration](#configure-the-app):

* **`inferenceVertexWorkforceAudience`**: the audience of the workforce pool's provider, in the form `//iam.googleapis.com/locations/global/workforcePools/POOL/providers/PROVIDER`
* **`inferenceVertexWorkforceOidc`**: the OIDC client that you registered in your IdP

The app then shows a **Sign in with Google Cloud** page on first launch.

#### Workforce Identity tokens and renewal

For the sign-in, the app runs an authorization-code-with-PKCE flow against your IdP in the system browser, exchanges the returned ID token for a Google Cloud access token at `sts.googleapis.com`, and stores the IdP refresh token encrypted with the operating system's secure storage.

The app always requests the `offline_access` scope so that the IdP returns a refresh token for silent renewal. If your IdP rejects `offline_access` on this client (for example, a PingFederate public client without the Refresh Token grant type enabled), set the `omitOfflineAccess` field of `inferenceVertexWorkforceOidc` to `true`. Without a refresh token the app cannot refresh silently, so users will be prompted to sign in again each time the IdP's ID token expires, typically about once an hour.

#### Workforce Identity sign-in through the OS identity broker

When your IdP is Microsoft Entra ID, you can run Workforce Identity sign-in through the [OS identity broker](/docs/third-party/claude-desktop/entra-broker) on Windows and macOS instead of the system browser by setting `inferenceVertexWorkforceAuthFlow` to `broker`. The `issuer` in `inferenceVertexWorkforceOidc` must then be `https://login.microsoftonline.com/TENANT_ID/v2.0`, and no loopback redirect URI is needed. The token exchange at `sts.googleapis.com` is unchanged.

## Configure the app

1. On an evaluation device, open the [in-app configuration window](/docs/third-party/claude-desktop/in-app-configuration#open-the-configuration-window) (**Developer > Configure Third-Party Inference…**).
2. In the **Connection** section, set **Inference provider** to **Vertex AI**.
3. In the **Vertex AI credentials** card, fill in the [connection fields](#connection-fields).
4. Under **Models**, add at least one **Model list** entry using the publisher model ID, for example `claude-sonnet-5`.
5. Click **Export** to produce a `.mobileconfig` (macOS) or `.reg` (Windows) file, and [deploy the file with MDM](/docs/third-party/claude-desktop/mdm).

### Connection fields

Enter the values for the authentication approach that you chose:

| Field | Service-account key | In-app Google sign-in |
| - | - | - |
| Credential kind | **Cloud vendor profile** | **Interactive sign-in** |
| GCP project ID | `your-gcp-project` | `your-gcp-project` |
| GCP region | for example, `us-east5` | for example, `us-east5` |
| GCP credentials file path | `/path/to/sa-key.json` | *field hidden* |
| Google OAuth client ID | *field hidden* | `1234567890-abc123.apps.googleusercontent.com` |
| Google OAuth client secret | *field hidden* | `GOCSPX-xxxxxxxxxxxxxxxxxxxx` |
| Google OAuth scopes | *field hidden* | *leave empty for the default* |
| Vertex AI base URL | *optional* | *optional* |

Before Claude Desktop 19.28495.1, the names of the **Google OAuth** fields start with **Vertex OAuth**.

For the other authentication approaches, select a different **Credential kind**:

* **[In-app Workforce Identity sign-in](#in-app-workforce-identity-sign-in)**: select **Workforce Identity**
* **[Credential helper](/docs/third-party/claude-desktop/configuration#inferencecredentialhelper)**: select **Helper script**

### Check the connection to Google Cloud

With the **Vertex AI** provider selected in the [in-app configuration window](/docs/third-party/claude-desktop/in-app-configuration#open-the-configuration-window), what the **Test connection** button does depends on **Credential kind**:

* **Cloud vendor profile**: the button sends a short test request to a model from your **Model list** through the app's Claude Code runtime.
* **Any other credential kind**: the button doesn't send a test request to Google Cloud. If your credential helper fails, the result names the error. Otherwise, the result says that the app doesn't test this credential kind.

In earlier releases, the button sends no test request with any credential kind, and the result reads `Vertex auth cannot be probed from the main process.`

To check the connection with any credential kind, send a message through it:

1. In the in-app configuration window, click **Apply Changes**.
2. Click **Save & Restart**. If your changes are already saved, click **Relaunch now** instead.
3. If **Credential kind** is **Interactive sign-in** or **Workforce Identity**, click **Sign in with Google Cloud** after the app relaunches, and complete the sign-in.
4. Send a message. A reply from Claude confirms the connection.

### Configuration keys

Set `inferenceProvider` to `vertex`, supply a project and region, and provide exactly one credential source.

The region can be a single region such as `us-east5`, the `eu` or `us` multi-region, or `global`. The app routes inference to a different endpoint host for multi-regions and `global`; if you allowlist egress by hostname, see the [inference provider egress hosts](/docs/third-party/claude-desktop/firewall#inference-provider-hosts).

[Entry labels](/docs/third-party/claude-desktop/configuration#entry-labels) says what each label means.

#### `inferenceVertexProjectId`

string

Consent required (A value that a bootstrap server delivers applies only after the user approves it, unless machine-scoped device management set that server's address. The trustBootstrapDelivery key overrides that default. A value set in an MDM profile, the local configuration file or the Enterprise Admin Console needs no approval.)

Since 1.2581.0

**GCP project ID.** Google Cloud project ID for Vertex AI inference.

***

#### `inferenceVertexRegion`

stringSince 1.2581.0

**GCP region.** GCP region where your Vertex AI Claude models are deployed.

***

#### `inferenceVertexBaseUrl`

string

Consent required (A value that a bootstrap server delivers applies only after the user approves it, unless machine-scoped device management set that server's address. The trustBootstrapDelivery key overrides that default. A value set in an MDM profile, the local configuration file or the Enterprise Admin Console needs no approval.)

Origin-pinned (A URL that a bootstrap server delivers must share the origin of bootstrapUrl, or Claude Desktop drops it. The limit is lifted when bootstrapOidc is set, and it does not apply to a value set in an MDM profile, the local configuration file or the Enterprise Admin Console.)

Since 1.2581.0

**Vertex AI base URL.** Private Service Connect endpoint, if you use one.

***

#### `inferenceVertexOAuthClientId`

string

Consent required (A value that a bootstrap server delivers applies only after the user approves it, unless machine-scoped device management set that server's address. The trustBootstrapDelivery key overrides that default. A value set in an MDM profile, the local configuration file or the Enterprise Admin Console needs no approval.)

Since 1.2581.0

**Google OAuth client ID.** Desktop-app OAuth client ID. Enables Sign in with Google instead of a credentials file.

> [accordion] More detail
>
> With Claude Models on Google Cloud and its default scopes, Code sessions over SSH use this sign-in. On Vertex AI, or with wider scopes, its token stays on this computer. Each user then runs `gcloud auth application-default login --no-launch-browser` on each Linux or macOS host.

***

#### `inferenceVertexOAuthClientSecret`

stringSince 1.2581.0

**Google OAuth client secret.** Secret for the Desktop-app OAuth client above. Google does not treat such secrets as confidential, so the Admin Console can set it.

***

#### `inferenceVertexOAuthScopes`

stringSince 1.2581.0

**Google OAuth scopes.** Override the Google OAuth scopes (space-separated). The default uses claude.api, or cloud-platform on Vertex AI.

***

#### `inferenceVertexOAuthLoginHint`

stringSince 1.12603.0

**Google OAuth login hint.** Pre-fill Google's account chooser and forward to your federated IdP. \{username} expands to the OS login name.

***

#### `inferenceVertexWorkforceAudience`

string

Consent required (A value that a bootstrap server delivers applies only after the user approves it, unless machine-scoped device management set that server's address. The trustBootstrapDelivery key overrides that default. A value set in an MDM profile, the local configuration file or the Enterprise Admin Console needs no approval.)

Since 1.10628.0

**Workforce Identity audience.** Workforce-pool provider audience. When set, sign-in uses your own IdP plus a GCP STS exchange instead of a Google identity.

***

#### `inferenceVertexWorkforceUserProject`

string

Consent required (A value that a bootstrap server delivers applies only after the user approves it, unless machine-scoped device management set that server's address. The trustBootstrapDelivery key overrides that default. A value set in an MDM profile, the local configuration file or the Enterprise Admin Console needs no approval.)

Since 1.10628.0

**Workforce Identity billing project.** GCP project for STS billing and quota. Defaults to the Vertex project ID above.

***

#### `inferenceVertexWorkforceAuthFlow`

enumSince 1.25927.0

**Workforce Identity sign-in flow.** How the IdP sign-in runs: system browser (default) or the OS Microsoft Entra broker.

One of: `browser`, `broker`

> [accordion] More detail
>
> * **`browser`:** register the redirect URI `http://127.0.0.1:<port>/callback` with your identity provider (for Entra, `http://127.0.0.1/callback`).
> * **`broker`:** uses Web Account Manager on Windows or Company Portal on macOS, and does not work on Linux. It can satisfy Conditional Access device and token-protection policies.
>
> `broker` needs Microsoft Entra ID, with the `issuer` in `inferenceVertexWorkforceOidc` set to `https://login.microsoftonline.com/{tenant-id}/v2.0`. Add the redirect URIs from [Register the Entra ID application](https://claude.com/docs/third-party/claude-desktop/entra-broker#register-the-entra-id-application).

***

#### `inferenceVertexWorkforceOidc`

object

Consent required (A value that a bootstrap server delivers applies only after the user approves it, unless machine-scoped device management set that server's address. The trustBootstrapDelivery key overrides that default. A value set in an MDM profile, the local configuration file or the Enterprise Admin Console needs no approval.)

Since 1.10628.0

**Workforce Identity IdP (OIDC).** Your organization’s OpenID Connect identity provider. Users sign in there, and the app exchanges their ID token at GCP STS.

> [accordion] Child attributes (9)
>
> **clientId** `string` *required*
>
> OAuth client ID of the desktop app registration at your identity provider (public client, PKCE).
>
> **issuer** `string`
>
> HTTPS issuer with OIDC discovery. Set this, or set the authorization and token URLs instead.
>
> > [accordion] More detail
> >
> > Enter your identity provider's discovery URL without `/.well-known/openid-configuration`. End it with a slash if the `issuer` value in the discovery document ends with a slash.
>
> **authorizationUrl** `string`
>
> HTTPS authorization endpoint. Used with the token URL when no issuer is set.
>
> **tokenUrl** `string`
>
> HTTPS token endpoint. Used with the authorization URL when no issuer is set.
>
> **scopes** `string`
>
> Space-separated scopes. Defaults to openid profile email offline_access.
>
> **redirectPort** `integer`
>
> Fixed loopback port for the sign-in redirect. Leave unset to use a free port each time.
>
> > [accordion] More detail
> >
> > Leave unset for Entra ID, which accepts any loopback port. Set it for an identity provider that requires an exact port match, such as Okta. Register `http://127.0.0.1:<port>/callback` there, or `http://localhost:<port>/callback` if `redirectHost` is `localhost`.
>
> **redirectHost** `enum`
>
> Use localhost only if your IdP’s registered redirect URI specifies it.
>
> One of: `127.0.0.1`, `localhost`
>
> **omitOfflineAccess** `boolean`
>
> Turn on only if your identity provider rejects offline_access on this client. Users then sign in again each time the token expires.
>
> **additionalRedirectReferrerHosts** `string`
>
> Space-separated hostnames also accepted as the referrer of the sign-in callback, besides the authorization URL’s host.
>
> > [accordion] More detail
> >
> > If the app rejects the sign-in callback because of its referrer, the app log names the rejected host. Add that hostname here.

***

#### `inferenceVertexCredentialsFile`

string

Consent required (A value that a bootstrap server delivers applies only after the user approves it, unless machine-scoped device management set that server's address. The trustBootstrapDelivery key overrides that default. A value set in an MDM profile, the local configuration file or the Enterprise Admin Console needs no approval.)

Since 1.2581.0

**GCP credentials file path.** Full path to a service-account JSON file. Unset: Application Default Credentials.

> [accordion] More detail
>
> Code sessions over SSH to a Linux or macOS host use the file at the same place under the user's home folder there. If it is not inside the home folder on this computer, they need a launcher. Unset, they use the file that `gcloud auth application-default login` leaves there.

***

If none of `inferenceVertexCredentialsFile`, the OAuth client keys, the Workforce Identity keys, or `inferenceCredentialHelper` is set, the Google client library falls back to the standard Application Default Credentials search path on the device (`~/.config/gcloud/application_default_credentials.json`, then the environment's metadata server).

You must also set `inferenceModels` to a list of publisher model IDs, for example `claude-sonnet-5`. See the [Configuration reference](/docs/third-party/claude-desktop/configuration#inferencemodels).

### Keep Auto mode working after the built-in safety check ends

In [**Auto mode**](/docs/third-party/claude-desktop/configuration#automodeenabled), a safety check reviews Claude's actions and blocks the ones it judges risky. Sessions ask your model provider for the review. Each request that asks for the review describes the session to the provider, with details such as folder paths and a user name.

Claude Code, which runs Claude Desktop's sessions, has a built-in safety check that reviews actions when your provider doesn't. The built-in safety check ends on February 16, 2027, at 10 AM Pacific Time (18:00 UTC), for all organizations. In announcements about this change, "client-side checks" means the built-in safety check, and "server-side checks" means the provider's review.

After the built-in safety check ends, sessions that get the provider's review work as before. An action that needs a review and doesn't get one [waits for a user's approval or doesn't run](/docs/third-party/claude-desktop/gateway-auto-mode#what-users-see-after-the-built-in-safety-check-ends). To keep Auto mode working, do the following before the check ends:

1. **Confirm that your provider reviews actions.** For each model that your users can select, follow [Test Auto mode checks on one device](/docs/third-party/claude-desktop/gateway-auto-mode#test-auto-mode-checks-on-one-device), starting at the step **Start a Code session in Auto mode**. Skip any instruction about the **Server-side Auto mode checks** setting, which has no effect with this provider. The test passes when the diagnostic report shows a `verdict` line and doesn't show a `no_verdict` line.

   Where the [results table](/docs/third-party/claude-desktop/gateway-auto-mode#auto-mode-check-results-in-the-diagnostic-report) tells you to check a gateway, check the proxy that you set with a base URL key, if you use one.

2. **Update Claude Desktop to 19.9903.1 or later on every device.** After the check ends, turns in Auto mode can fail on earlier versions. If you install Claude Code on SSH hosts yourself, [update those hosts first](/docs/third-party/claude-desktop/ssh-remote-sessions#install-new-versions-before-devices-update).

If, by the time the built-in safety check ends, your provider doesn't review actions for a model that your users need, turn off **Allow Auto mode** ([`autoModeEnabled`](/docs/third-party/claude-desktop/configuration#automodeenabled)). This removes Auto mode from the Claude tab and the Code tab once each user [quits and reopens Claude Desktop](/docs/third-party/claude-desktop/configuration-format#when-a-configuration-change-on-a-device-takes-effect).

After the built-in safety check ends, sessions ask your provider for the review even if the `CLAUDE_CODE_AUTO_MODE_SERVER` variable is `0`. If you rely on that variable to stop Code sessions from sending session details to your provider, turn off **Allow Auto mode** before the check ends.

### Review of shell commands in Manual mode

In Claude Desktop 19.39161.1 or later, a session in the Claude tab in **Manual** mode asks your inference provider to review Claude's shell commands and the sub-agents that Claude starts, even where [`autoModeEnabled`](/docs/third-party/claude-desktop/configuration#automodeenabled) is `false`. That includes a scheduled task's runs, and a chat where [advanced file analysis](/docs/third-party/claude-desktop/chat#advanced-file-analysis) is on. No Claude Desktop setting turns this review off.

* **What the provider receives**: each request of such a session describes the session, with details such as folder paths and a user name.
* **If the review flags a command**: the command doesn't run, and Claude doesn't ask the user.
* **If a command gets no verdict**: your [`builtinToolPolicy`](/docs/third-party/claude-desktop/configuration#builtintoolpolicy) decides. By default, the command runs, but Claude can refuse it if the request's content prevented the review, for example because the request was too long. With `Bash` set to `"ask"`, Claude asks the user first.
* **If you send requests through your own proxy**: have the proxy pass each request through unchanged. If the proxy refuses requests that ask for the review, turns in the Claude tab can fail.

## What users experience

With in-app Google sign-in, users can sign out by revoking the app from their Google Account's [third-party connections page](https://myaccount.google.com/connections); the app detects the revoked token and shows a **Sign in again** prompt.

## How in-app Google sign-in works

When `inferenceVertexOAuthClientId` and `inferenceVertexOAuthClientSecret` are both set, the app shows a **Sign in with Google Cloud** page at first launch. Clicking the button opens the system browser for a standard Google consent flow, and the app listens on a loopback address for the redirect. By default, the app requests the `openid`, `email`, `profile`, and `https://www.googleapis.com/auth/cloud-platform` scopes. On success, the app stores the user's Google refresh token encrypted with the operating system's secure storage (Keychain on macOS, DPAPI on Windows) and closes the sign-in page.

The refresh token stays in the app. For each session, the app exchanges it at Google for a short-lived access token, gives the session that token, and renews it in the background. The app writes no credentials file and doesn't set `GOOGLE_APPLICATION_CREDENTIALS`. Hooks and MCP servers that run on the device, and commands in Code sessions, use the user's own `gcloud` credentials, if there are any, and not this sign-in. Before Claude Desktop 5.1231.0, the app wrote the refresh token to a `.gcp-credentials.json` file in each session's folder, and from that version on it deletes those files at launch.

If the stored refresh token is revoked or expires, the app shows a **Sign in again** prompt; clicking it reopens the Google consent flow in the browser. If you deploy a new OAuth client ID, the app clears the stored token and shows the sign-in page on next launch.

### Notes and limitations

* **Precedence.** When both `inferenceVertexOAuthClientId` and `inferenceVertexCredentialsFile` are set and `inferenceCredentialKind` is not, Google sign-in takes precedence and the credentials file is ignored (the app logs a multi-credential warning). To force the credentials file, set `inferenceCredentialKind` to `vendor-profile` or remove the OAuth client keys.
* **Both keys required.** Set `inferenceVertexOAuthClientId` and `inferenceVertexOAuthClientSecret` together. With only one of them set, the app shows no **Sign in with Google Cloud** page.

## Troubleshoot

To check each key's value and whether the provider settings are valid, see [Verifying the deployment](/docs/third-party/claude-desktop/installation#verifying-the-deployment). To find out why the app doesn't enter 3P mode, see [Troubleshoot installation and setup](/docs/third-party/claude-desktop/installation-troubleshooting#the-app-shows-the-claude-ai-sign-in-screen). Application log locations are listed in [User identity and local data](/docs/third-party/claude-desktop/data-storage#where-data-lives).

### Credentials files that Claude refuses

Claude Desktop 18.57950.2 and later check a credentials file before using it. Claude refuses a file whose `token_url` or `service_account_impersonation_url` is outside Google's own services, or whose `universe_domain` isn't `googleapis.com`. Requests then fail, and the error's details include `This Google credential was refused`.

Claude accepts the files that Google's own tools write, and the address in `credential_source.url` can be your identity provider's. On macOS and Linux, Claude doesn't check a file that only root can change, in folders that only root can write.

If your file's `token_url` or `service_account_impersonation_url` names your organization's own host, do one of the following:

* **List the host**: add the host to `CLAUDE_CODE_GOOGLE_CREDENTIAL_HOSTS`, in the `env` of the [Claude Code managed settings](/docs/third-party/claude-desktop/code#interaction-with-claude-code%E2%80%99s-own-managed-settings) on the device. Separate several hosts with commas, and write a port other than 443 as `host:port`. For another `universe_domain`, add `sts.` followed by the domain. New managed settings can replace Claude Desktop's policy, including the sandbox, so follow [Add a key to Claude Code managed settings](/docs/third-party/claude-desktop/code-managed-settings).
* **Use a credential helper**: set [`inferenceCredentialHelper`](/docs/third-party/claude-desktop/configuration#inferencecredentialhelper) in place of the file. Where [`inferenceCredentialKind`](/docs/third-party/claude-desktop/configuration#inferencecredentialkind) is set, change it to `helper-script`.