# Web search and web fetch
Source: https://claude.com/docs/third-party/claude-desktop/web-tools

How Claude Desktop on 3P reaches the internet, which providers support search, and how to control or disable web access

Claude Desktop includes two built-in tools for reaching the web:

* **Web Search** runs a search-engine query and returns ranked results.
* **Web Fetch** retrieves the contents of a specific URL.

In Claude Desktop on third-party (3P), both are subject to your configuration: search depends on your inference provider, and fetch depends on the egress allowlist you set, or on your own MCP server if you route Web Fetch through it.

## Web Search

Web Search is a **server-side tool** executed by your inference provider, not by the desktop app. Availability depends on which provider you've configured:

| Provider | Web Search |
| - | - |
| Google Cloud's Agent Platform | Available |
| Microsoft Foundry | Available on both [hosting options](https://platform.claude.com/docs/en/build-with-claude/claude-in-microsoft-foundry#hosting-options) |
| Amazon Bedrock | Not available natively; use the [built-in web search](#built-in-web-search) below |
| Anthropic API | Available |
| Claude Platform on AWS | Available |
| Claude Models on Google Cloud (Anthropic managed) | Available |
| Gateway | Available if your gateway implements Anthropic's `web_search` server tool, passes it through to a provider that does, or runs the search itself; see [Gateway-side search](#gateway-side-search) |

On any provider you can configure the [built-in web search](#built-in-web-search) to choose the search backend yourself. Once it is configured, the app stops offering provider-side search and routes the model's search calls to the built-in server. If you want no web search at all, add `"WebSearch"` to [`disabledBuiltinTools`](/docs/third-party/claude-desktop/configuration#disabledbuiltintools) instead. That entry also blocks the built-in web search tool, so do not combine the two.

With the [Claude apps gateway](https://code.claude.com/docs/en/claude-apps-gateway), Web Search depends on the gateway's upstream provider and settings:

* **Google Cloud's Agent Platform, Microsoft Foundry, or the Anthropic API**: Web Search works, unless a gateway policy holds settings under [`code`](https://code.claude.com/docs/en/claude-apps-gateway-config#apply-code-settings-in-the-code-tab). Such a policy turns Web Search off in the Claude and Code tabs.
* **Amazon Bedrock for any model**: configure the [built-in web search](#built-in-web-search), because Claude Desktop can't see which upstream the gateway routes to. To turn web search off instead, add `"WebSearch"` to `disabledBuiltinTools` in the gateway's [Claude Desktop overlay](https://code.claude.com/docs/en/claude-apps-gateway-config#claude-desktop-overlay).

> [!NOTE]
>
> `allowedEgressHosts` doesn't limit web search, whether your provider runs it or the built-in `websearch` server does. To let the agent fetch pages that it finds, add their hosts to `allowedEgressHosts`, or [open public pages to Web Fetch](#open-public-pages-or-package-sites). In your perimeter firewall and proxy, provider-side search needs no host beyond the inference endpoint. The built-in server needs its search provider's host: `api.search.brave.com`, `api.tavily.com`, `api.exa.ai`, or the host of your `customUrl`. [Image search with Brave](#image-search-with-brave) also needs `imgs.search.brave.com`. The **Egress** section of the in-app configuration window lists these hosts.

### Web search options

| Option | Best for | Where you configure it | Search backend |
| - | - | - | - |
| Provider-native | Google Cloud's Agent Platform, Microsoft Foundry, the Anthropic API, Claude Platform on AWS, Claude Models on Google Cloud (Anthropic managed) | With your provider, if it needs setup. Claude Desktop needs no setting | The provider's |
| [Built-in](#built-in-web-search) | Amazon Bedrock or a custom gateway; or any provider when you want to choose the search backend | `managedMcpServers` | Brave, Tavily, Exa, or your own server |
| [Gateway-side](#gateway-side-search) | A custom gateway you already run | Your gateway's configuration | Whatever your gateway is wired to |
| [Remote search MCP](#remote-search-mcp) | A search MCP you already run, or Amazon Bedrock AgentCore | `managedMcpServers` | Whatever that MCP exposes |

#### Built-in web search

Add the bundled `websearch` server to [`managedMcpServers`](/docs/third-party/claude-desktop/configuration#managedmcpservers). Search runs in the desktop app itself, so it works on every inference provider, including Amazon Bedrock.

You can add it from the [in-app configuration window](/docs/third-party/claude-desktop/in-app-configuration): under **Connectors**, add a **Web search** server, choose the search provider, and supply the vendor key through a headers helper script.

![Web search server card in the in-app configuration window with fields for name, tool policy, headers, and headers helper script, and a search provider menu offering brave, tavily, exa, and custom.](https://mintcdn.com/claude-ai/iVbkJluVpijKTo5a/images/third-party/config-window-web-search.png?fit=max\&auto=format\&n=iVbkJluVpijKTo5a\&q=85\&s=19cf4844972d9fd47addec8690db09c8)

The Web search server in the Connectors section of the in-app configuration window, with the search provider menu open.

In the exported configuration, set `provider` to a hosted search vendor (`brave`, `tavily`, or `exa`), which needs the least setup, or to `custom` with `customUrl` set to the address of a search server that you run.

Hosted vendor:

```json theme={null}
{
  "managedMcpServers": [
    {
      "name": "Web search",
      "server": "websearch",
      "provider": "tavily",
      "headersHelper": "/opt/org/bin/tavily-headers",
      "toolPolicy": { "web_search": "allow" }
    }
  ]
}
```

> [!NOTE]
>
> If `headersHelper` returns one shared hosted-vendor key, the same key is on every device, and a local user can extract it. Use a key from a vendor account or team that you keep for Claude Desktop alone, so that the exposure is limited to billing abuse on that key. For regulated environments, set spend caps and rotate the key on a schedule, or have `headersHelper` fetch a per-user key: Tavily and Exa support per-user or per-team keys; see their key-management docs.

Your own server:

```json theme={null}
{
  "managedMcpServers": [
    {
      "name": "Web search",
      "server": "websearch",
      "provider": "custom",
      "customUrl": "https://search.internal.example.com/v1/search",
      "headersHelper": "/opt/org/bin/search-headers",
      "toolPolicy": { "web_search": "allow" }
    }
  ]
}
```

The `headersHelper` paths in these examples are for macOS and Linux. [Short-lived credentials with a headers helper](/docs/third-party/claude-desktop/managed-mcp-servers#short-lived-credentials-with-a-headers-helper) says where to install the helper and how to write the path for Windows devices. The same steps apply to a `websearch` entry.

In the Claude tab, Claude runs each search without an approval prompt, so the entry needs no `toolPolicy` for that. To have Claude Desktop ask the user before every search, in Auto mode too, set `web_search` to `"ask"` in the entry's `toolPolicy`, or `WebSearch` to `"ask"` in [`builtinToolPolicy`](/docs/third-party/claude-desktop/configuration#builtintoolpolicy). Do so if your users must read each query before the query leaves the device.

Outside Auto mode, Claude Desktop also asks in these cases, unless the entry's `toolPolicy` sets `web_search` to `"allow"`:

* **Standing approvals are off**: [`mcpPersistentAlwaysAllowEnabled`](/docs/third-party/claude-desktop/configuration#mcppersistentalwaysallowenabled) is `false`. The user can then allow searches for the rest of the task
* **The user chose to be asked**: the user set the tool to **Needs approval** on the **Permissions** tab of the server's page, under **Plugins > Your plugins > Show all**

Before Claude Desktop 19.9903.0, users are prompted to approve each search unless the entry's `toolPolicy` sets `web_search` to `"allow"`. For Code sessions, see [Tool permissions for managed MCP servers](/docs/third-party/claude-desktop/configuration#tool-permissions-for-managed-mcp-servers).

`headersHelper` is an executable that prints the auth header as a flat JSON object to stdout, as described under [Short-lived credentials with a headers helper](/docs/third-party/claude-desktop/managed-mcp-servers#short-lived-credentials-with-a-headers-helper).

| Provider | Header your script should output |
| - | - |
| `brave` | `{"X-Subscription-Token": "<key>"}` |
| `tavily` | `{"Authorization": "Bearer <key>"}` |
| `exa` | `{"x-api-key": "<key>"}` |
| `custom` | Whatever your search server expects |

Don't put the key in the entry's `headers` object, which is for values that aren't secret.

With `provider: "custom"`, Claude Desktop sends each search as an HTTP `POST` to `customUrl` exactly as written (nothing is substituted into the URL), with `Content-Type: application/json`, any headers from `headers` and `headersHelper`, and the body `{"q": "<search terms>"}`. Your server must answer within 15 seconds with a 2xx status and a JSON body of the form `{"results": [{"title": "...", "url": "...", "snippet": "..."}]}`. Results without a `url` are dropped, at most 10 are used, and each `snippet` is truncated to 1,000 characters. In Claude Desktop 20.10192.0 or later, if your server doesn't answer in time, or answers with `429` or a 5xx status, Claude Desktop can send the same search up to two more times within 30 seconds. Before Claude Desktop 20.10192.0, each `snippet` is truncated to 600 characters.

#### Image search with Brave

In Claude Desktop 20.10192.0 or later, if `provider` is `brave`, Claude can also search for images on the web and show them in its answers in the Claude tab. Image search is off by default. To turn it on, set [`mcpAppWidgetsEnabled`](/docs/third-party/claude-desktop/configuration#mcpappwidgetsenabled) (**Interactive content**) to `true`. The key also turns on [ready-made cards](/docs/third-party/claude-desktop/telemetry#drawings-and-charts-in-conversations), which records of Claude's responses leave out.

* **Where requests go**: Claude Desktop sends the search terms to `api.search.brave.com` with your key. Claude Desktop then loads small copies of the images from `imgs.search.brave.com`, without your key.
* **What your inference provider gets**: the search terms and the titles of the images are part of the conversation, and the images aren't.
* **When Claude asks first**: Claude searches for images without asking, unless the user has set the search server to **Needs approval** or [`mcpPersistentAlwaysAllowEnabled`](/docs/third-party/claude-desktop/configuration#mcppersistentalwaysallowenabled) is `false`.
* **When image search is unavailable**: Claude can't search for images if you turn off web search or require approval for it, or if the user has blocked the search server. Claude also can't search for images in Code sessions.
* **How you turn off only image search**: set `image_search` to `"blocked"` in the entry's `toolPolicy`.

#### Gateway-side search

If your inference gateway can execute search itself, the search key stays server-side and never reaches end-user devices.

For LiteLLM proxy server, enable [`websearch_interception`](https://docs.litellm.ai/docs/tutorials/claude_code_websearch) in `callbacks` and configure a search backend in the proxy. The gateway intercepts the model's `web_search_20250305` request, runs the search, and returns results to Claude Desktop.

If your gateway translates between API formats (for example, Anthropic to OpenAI chat completions), note that `web_search_20250305` is an Anthropic server tool with no chat-completions equivalent. The translation layer needs to handle it explicitly: run the search when the model requests it and emit `server_tool_use` and `web_search_tool_result` blocks in the response. Ask your account team for a reference implementation.

#### Remote search MCP

Connect a search MCP server as a remote `managedMcpServers` entry: either one you host, or Amazon Bedrock AgentCore Gateway with the Web Search target enabled (configure AgentCore for JWT authentication through your identity provider). Whether this stays inside your boundary depends on where the server is hosted; AgentCore is available in commercial AWS regions.

In Claude Desktop 20.24353.0 or later, Web Search can use your server's search tool in place of your provider's search. Add `"replacesBuiltinTools": { "WebSearch": "search_web" }` to the server's entry, with your tool's own name. The tool receives the search terms in an argument named `query`. Web Search is off if `disabledBuiltinTools` lists `"WebSearch"`, or if you also configure the [built-in web search](#built-in-web-search). Earlier versions search through your provider.

#### Data handling

Search queries go to whichever backend you configure. In every option, the query is also visible to your inference provider as part of the conversation, because the model emits the search call. For Amazon Bedrock, Anthropic does not receive search queries in any of these options. For provider-side search on Google Cloud's Agent Platform, see [Google's web search page](https://docs.cloud.google.com/gemini-enterprise-agent-platform/models/partner-models/claude/web-search). For Microsoft Foundry, the Anthropic API, Claude Platform on AWS, Claude Models on Google Cloud (Anthropic managed), or a gateway, the query is part of the conversation content covered under [Data handling by provider](/docs/third-party/claude-desktop/overview#data-handling-by-provider). To keep the search backend itself inside your network, use `provider: "custom"` (or a self-hosted MCP) pointed at a search index that runs inside your boundary.

#### Audit web searches

Each search the model runs is recorded in the task or Code session telemetry sent to your [OTLP collector](/docs/third-party/claude-desktop/telemetry-export) as a `tool_result` event, whichever option you choose (a `WebSearch` event for provider-side or gateway-side search, an MCP tool event for the built-in or a remote search server). Add `toolDetails` to [`otlpContentCapture`](/docs/third-party/claude-desktop/telemetry-export#content-capture) to include the tool input, which carries the query text (long values are truncated).

The built-in `websearch` server also emits a `builtin_websearch_call` event on the desktop application's own stream with the search provider, query length, result count, duration, and status, never the query text. The app exports that event only when [`otlpDesktopLogLevel`](/docs/third-party/claude-desktop/configuration#otlpdesktoploglevel) is `info` or `debug`, not at the default `error` level.

## Web Fetch

In the Claude tab, Web Fetch runs in the Claude Desktop main process on the user's device. The model supplies only the target URL; it cannot set headers, a request body, or credentials. Each request carries the app's own browser-style `User-Agent` header, which includes `Claude/<app version>`.

### Set the egress allowlist

In the Claude tab, the app checks every fetch, including redirect targets, against `allowedEgressHosts` before it sends the request. For Code sessions, see [How the egress allowlist applies in Code sessions](#how-the-egress-allowlist-applies-in-code-sessions). If you [route Web Fetch through your own MCP server](#route-web-fetch-through-your-own-mcp-server), that server makes the requests instead, and `allowedEgressHosts` doesn't limit them.

Unless you route Web Fetch through your own MCP server, the Claude tab refuses every fetch while the key is unset or empty. On a [Claude apps gateway](https://code.claude.com/docs/en/claude-apps-gateway), and before Claude Desktop 19.28495.0, use the key's [earlier name](/docs/third-party/claude-desktop/configuration#earlier-names-of-six-keys), `coworkEgressAllowedHosts`, here and in the rest of this page.

To permit fetches:

| Goal | Set `allowedEgressHosts` to |
| - | - |
| Allow specific domains | `["docs.example.com", "*.example.corp"]` |
| Allow all hosts (no sandbox filtering) | `["*"]` |
| Allow Web Fetch to open public web pages in the Claude tab, and keep those hosts closed to shell commands | See [Open public pages or package sites](#open-public-pages-or-package-sites) |
| Allow shell commands to reach GitHub and package managers' sites | See [Open public pages or package sites](#open-public-pages-or-package-sites) |
| Block all fetches, in Code sessions too | `[]` and add `"WebFetch"` to `disabledBuiltinTools`. If you route Web Fetch through your own MCP server, also [stop that server's fetches](#route-web-fetch-through-your-own-mcp-server). |

Wildcards match one or more leading subdomain labels (`*.example.com` matches `a.example.com` and `a.b.example.com`, but not `example.com`). A listed host that many organizations share, such as a cloud provider's API endpoint, is reachable from the agent's shell with any account's credentials. A command can then send data to an account outside your organization. If the list has `"*"`, whatever Claude reads, including through connectors, can be sent to any public host. If you want Claude only to read public web pages, use the [entry for Web Fetch alone](#open-public-pages-or-package-sites) instead. The same section says when Claude asks before it opens a page.

> [!NOTE]
>
> Your perimeter firewall is a separate, outer layer from `allowedEgressHosts`, so a host allowed by this key still won't be reachable if your corporate network blocks it. See [Perimeter firewall versus agent egress allowlist](/docs/third-party/claude-desktop/firewall#perimeter-firewall-versus-agent-egress-allowlist) for the distinction.

#### Changes to the egress allowlist

In Claude Desktop 20.3155.0 or later, a running app applies a changed `allowedEgressHosts` without a restart, after its next [configuration check](/docs/third-party/claude-desktop/configuration-format#when-a-configuration-change-on-a-device-takes-effect). Open chats, tasks, and Code sessions use the new list from the next message, with these exceptions:

* **Code sessions over SSH, in WSL, or with background work**: they keep the old list until they start again. If you remove a host, the app therefore still asks the user to restart.
* **Another changed setting that needs a restart**: in a configuration from the Enterprise Admin Console or a bootstrap server, the new list then also waits for the restart, so a host that you removed stays open until then

Before Claude Desktop 20.3155.0, a change to the list from the Enterprise Admin Console or a bootstrap server waits for the restart.

### Open public pages or package sites

In Claude Desktop 20.3155.0 or later, an entry in `allowedEgressHosts` can be an object, which can open a host to Web Fetch alone, or in only the Claude tab or only Code sessions. This list opens public web pages to Web Fetch, and opens GitHub and the sites of common package managers, such as npm and PyPI, to shell commands and Web Fetch:

```json theme={null}
[
  { "host": "*", "tools": ["WebFetch"] },
  { "host": "$packageManagers", "surfaces": ["claude", "code"] }
]
```

This list doesn't limit the built-in browser, because each entry is an object. To keep the browser closed, and the other features that the points below name, also add the entry `"none.invalid"`, which matches no website, and leave [`builtinBrowserAllowedDomains`](/docs/third-party/claude-desktop/browser#restrict-which-sites-claude-can-open) empty.

To add these two entries in the [in-app configuration window](/docs/third-party/claude-desktop/in-app-configuration), go to **Capabilities** and, under **Allowed egress hosts**, click **Public web pages (web fetch)** or **Package managers**. The Enterprise Admin Console has the same two buttons on its **Capabilities** page, but not in a [permission policy](/docs/third-party/claude-desktop/admin-console#per-group-permission-policies). If the list already held a host or was set to empty, both add `none.invalid` for you when only objects are left.

An object holds `host` and at least one of these members:

* **`tools`**: set to `["WebFetch"]`, it opens the host to Web Fetch and not to shell commands. Without `tools`, the entry opens the host to both. In Code sessions, an entry for Web Fetch alone changes nothing, because the list [doesn't limit Web Fetch there](#how-the-egress-allowlist-applies-in-code-sessions).
* **`surfaces`**: `"claude"` stands for the Claude tab, and `"code"` stands for Code sessions. Without `surfaces`, the entry applies in both.

With the entry for public web pages, Web Fetch in the Claude tab opens a page without a question if the user gave the page's address, Web Search found the page, or a page that Claude already read on the same site links to it. For any other page, the session's permission mode decides:

* **Auto mode**: the safety classifier decides, and usually the user sees no question
* **[Skip all approvals](/docs/third-party/claude-desktop/configuration#tasks-that-skip-all-approvals)**: Claude opens the page without a question
* **Any other mode**: Claude asks the user first. A scheduled run that nobody is attending goes on without the page.

If another entry in the list names a page's host, Web Fetch opens the page without a question in every mode. If Claude Desktop finds that a site's name leads to an address on your private network, Web Fetch refuses the site under the entry for public web pages. To open such a site, also list its host by name. Web Fetch in the Claude tab refuses private IP addresses, one-word names such as `wiki`, and names that end in `.internal`, `.local`, `.lan`, or `.intranet`, even if you list them. To have Claude ask before every fetch, set `WebFetch` to `"ask"` in [`builtinToolPolicy`](/docs/third-party/claude-desktop/configuration#builtintoolpolicy).

Before you add an object to the list, check these points:

* **Package sites**: `$packageManagers` includes `github.com`, so a shell command can also send data there, with any account's credentials. To see every host that `$packageManagers` stands for, add the entry in the in-app configuration window and go to the **Egress** section.
* **Earlier versions**: an earlier version of Claude Desktop ignores objects and `$packageManagers`. If the list holds nothing else, the earlier version reads the list as empty, so shell commands and Web Fetch in the Claude tab reach no host, and Claude can open no site in the built-in browser. The Enterprise Admin Console sends an earlier version no objects. If the list in the console holds nothing else, the earlier version gets no list, so nothing limits which sites Claude opens in its built-in browser. Add these entries after your devices run Claude Desktop 20.3155.0 or later.
* **Claude Code in the terminal**: where it [follows your console settings](/docs/third-party/claude-desktop/admin-console-claude-code-reference#console-settings-that-claude-code-follows), it doesn't get objects. If every entry is an object, the list doesn't turn on the sandbox there, and shell commands can reach every host. To limit them, list hosts by name.
* **The built-in browser, previewed pages, and MCP Apps**: these follow only the entries that aren't objects. If every entry is an object, they treat the list as unset, so the list doesn't limit which sites Claude opens in the built-in browser or what previewed pages load. On a device whose only configuration is a local configuration file, such a list also doesn't limit what MCP Apps in Code sessions load, and doesn't [turn on the sandbox in Code sessions](#unset-allowlist-in-code-sessions). On other devices, MCP Apps in Code sessions then load from no website. To keep all of these closed, also add the entry `"none.invalid"`, and leave `builtinBrowserAllowedDomains` empty.
* **Claude apps gateway**: in the configuration of a [Claude apps gateway](https://code.claude.com/docs/en/claude-apps-gateway), don't use objects or `$packageManagers` under the key's earlier name, `coworkEgressAllowedHosts`, because the gateway then doesn't start. Under `allowedEgressHosts`, the gateway starts with a warning and passes the entries on, but versions before Claude Desktop 19.28495.0 ignore that name and treat the list as unset: shell commands in the sandbox and Web Fetch in the Claude tab then reach no host, and nothing limits which sites Claude opens in the built-in browser.

### What else the egress allowlist covers

The [egress allowlist](#set-the-egress-allowlist) governs other in-sandbox network activity (for example, `curl` or `pip install` from the agent's shell), not just the Web Fetch tool. A command-line tool that a [plugin](/docs/third-party/claude-desktop/extensions#controlling-user-extensions) adds to the sandbox of Claude's virtual machine can also reach the hosts its plugin declares, whatever the list holds. The list doesn't limit the sandbox virtual machine's [own update checks](/docs/third-party/claude-desktop/firewall#updates-inside-the-virtual-machine) either. Claude Desktop's own connections for inference, sign-in, model discovery, telemetry export, and MCP servers aren't checked against it and need no entry.

If a shell command or a Claude Code [HTTP hook](https://code.claude.com/docs/en/hooks#http-hook-fields) calls your gateway, inference provider, OTLP collector, or `api.anthropic.com`, add that host to `allowedEgressHosts`.

Outside Claude's virtual machine, the list doesn't limit [command hooks](https://code.claude.com/docs/en/hooks#command-hook-fields) or the language servers that plugins add, because Claude Code starts both outside its sandbox.

### Domain check in Code sessions

In [Code](/docs/third-party/claude-desktop/code) sessions, Claude Code's Web Fetch tool asks `api.anthropic.com` whether each domain is on Anthropic's blocklist before fetching, and refuses the fetch if that lookup cannot complete. If your devices cannot reach `api.anthropic.com`, or you do not want fetched hostnames sent there, set [`skipWebFetchPreflight`](/docs/third-party/claude-desktop/configuration#skipwebfetchpreflight) to `true`. The key requires Claude Desktop 1.37937.0 or later. Tasks do not perform this lookup.

### Route Web Fetch through your own MCP server

To have your own server fetch every page that Web Fetch reads for Claude, add `replacesBuiltinTools` to that server's remote or local entry in [`managedMcpServers`](/docs/third-party/claude-desktop/configuration#managedmcpservers), with the fetch tool's name as the server lists it. For example, `"replacesBuiltinTools": { "WebFetch": "fetch_page" }`. Your tool receives the page's `https` address in an argument named `url` and returns the page as text.

Claude and users still see Web Fetch in the Claude and Code tabs. Older versions of Claude Desktop either ignore the key or turn Web Fetch off.

* **What limits a fetch**: your server decides which hosts it reaches, including private addresses and redirect targets. `allowedEgressHosts` and the sandbox don't limit these fetches, even while the list is unset or empty.
* **What still applies**: a `WebFetch` entry in [`builtinToolPolicy`](/docs/third-party/claude-desktop/configuration#builtintoolpolicy), each [user's setting for Web Fetch](#user-settings-for-web-tools), and Claude Code permission rules and hooks for `WebFetch`. Claude Code runs no hook under your tool's name. In the server entry's `toolPolicy`, `"ask"` for your tool makes Web Fetch ask, and `"blocked"` turns Web Fetch off. If a deny or ask rule names a site, such as `WebFetch(domain:example.com)`, every fetch fails unless your tool returns the page's final address as `destination_url` in its structured content.
* **Also add `"WebFetch"` to `disabledBuiltinTools`**: sessions that use your tool keep Web Fetch despite this entry. The entry removes Web Fetch where Claude would otherwise fetch pages directly, which covers versions that ignore the key, Claude Code in the terminal when it [follows your console settings](/docs/third-party/claude-desktop/admin-console-claude-code-reference#console-settings-that-claude-code-follows), and users whose [permission policy](/docs/third-party/claude-desktop/admin-console#per-group-permission-policies) leaves the server out. A permission policy that sets its own `disabledBuiltinTools` must list `"WebFetch"` too.
* **When Web Fetch stops**: Web Fetch is off while more than one entry names `WebFetch` in `replacesBuiltinTools`, while the value can't be read, and for a user while the server's connector is switched off in that user's app. A fetch fails while the server isn't connected. In each case, Web Fetch doesn't request the page directly.
* **To turn Web Fetch off**: list `"WebFetch"` in `disabledBuiltinTools`, and remove the server's entry or set your tool to `"blocked"`. If you remove only `replacesBuiltinTools`, Claude can still call your tool like any other MCP tool.

### How the egress allowlist applies in Code sessions

In [Code](/docs/third-party/claude-desktop/code) sessions, `allowedEgressHosts` reaches Claude Code's own Web Fetch tool and shell sandbox as managed settings, unless [Claude Code managed settings that you deploy separately](/docs/third-party/claude-desktop/code#interaction-with-claude-code%E2%80%99s-own-managed-settings) take precedence:

* **Web Fetch**: each host you list becomes a Claude Code `WebFetch` allow rule, unless its entry is [for Web Fetch alone](#open-public-pages-or-package-sites). The key doesn't block a fetch to another host. In Auto mode, which new Code sessions start in by default, and in bypass permissions mode, Claude Code doesn't ask the user before that fetch. For the other modes, see [WebFetch tool behavior](https://code.claude.com/docs/en/tools-reference#webfetch-tool-behavior).
* **Web Fetch controls**: to require approval for every fetch that Claude makes, set `WebFetch` to `"ask"` in [`builtinToolPolicy`](/docs/third-party/claude-desktop/configuration#builtintoolpolicy), which also applies in the Claude tab. To remove the tool, see [Disabling web tools](#disabling-web-tools).
* **Shell commands**: commands that run in [Claude Code's sandbox](/docs/third-party/claude-desktop/code-sandbox) reach only the hosts you list, and no host while the list is empty. For a key that isn't set, see [Unset allowlist in Code sessions](#unset-allowlist-in-code-sessions). On Windows, and on Linux without Claude Code's sandbox dependencies, shell commands run unsandboxed and can reach any host your network allows. To keep Code off such devices, see [Disabling Code](/docs/third-party/claude-desktop/code#disabling-code). For SSH hosts, see [Refuse sessions on a host without a working sandbox](/docs/third-party/claude-desktop/ssh-policy#refuse-sessions-on-a-host-without-a-working-sandbox) and [Sandbox status on the remote host](/docs/third-party/claude-desktop/ssh-policy#sandbox-status-on-the-remote-host).
* **Hooks, local MCP servers, and mods**: [hooks that run a command](https://code.claude.com/docs/en/hooks#hook-handler-fields), local (stdio) MCP servers, and [Claude Code mods](/docs/third-party/claude-desktop/code-mods) run outside Claude Code's sandbox and can reach any host your network allows. To limit which of them run, see [What runs outside the sandbox](/docs/third-party/claude-desktop/code-sandbox#what-runs-outside-the-sandbox).
* **Preview pane**: where sessions run on the device, Claude Desktop applies the list itself, also while the [built-in browser](/docs/third-party/claude-desktop/browser) is off. When a page that a user previews in Code, such as one from a local development server, requests a script, font, image, frame, or data from a host other than `localhost` and the hosts you list, Claude Desktop blocks the request. In Claude Desktop 20.12914.0 or later, if the built-in browser is on with the `block` policy, these pages can also load from the sites in `builtinBrowserAllowedDomains`. Some connections that a page's scripts open aren't checked, so enforce the limit at your firewall or proxy. To let such pages load scripts, fonts, or data from another host, add it to the list, which also opens that host to the agent's shell. An unset list, or one that contains `*`, limits nothing there. Before Claude Desktop 6.6395.0, the list applied to previewed pages only while the built-in browser was on.
* **MCP Apps**: Claude Desktop applies the list itself to a widget that one of the session's own MCP servers returns. The widget loads only from the public websites that it names and that you list. For a key that isn't set, see [Unset allowlist in Code sessions](#unset-allowlist-in-code-sessions). See also [MCP Apps in Code sessions](/docs/third-party/claude-desktop/managed-mcp-servers#mcp-apps-in-code-sessions).
* **Pull request status**: Claude Desktop itself reads the status of a Code session's pull requests, GitLab merge requests, and Gerrit changes. It reads a Gerrit change on a `googlesource.com` host without a sign-in, and only if the list allows the change's review host, `<name>-review.googlesource.com`. For a key that isn't set, see [Unset allowlist in Code sessions](#unset-allowlist-in-code-sessions). The list doesn't limit the reads from GitHub and GitLab, which use the user's own `gh` and `glab` sign-ins. To stop the GitLab and Gerrit reads, set [`disableNonessentialServices`](/docs/third-party/claude-desktop/configuration#disablenonessentialservices) to `true`.

#### Unset allowlist in Code sessions

An unset `allowedEgressHosts` can act differently from an empty list (`[]`). Neither limits shell commands where [Claude Code's sandbox doesn't run](#how-the-egress-allowlist-applies-in-code-sessions), such as on Windows.

When you deliver configuration through the Enterprise Admin Console, a bootstrap server, or a [managed source](/docs/third-party/claude-desktop/configuration-format#where-claude-desktop-reads-configuration-on-a-device) such as an MDM profile, an unset key turns on Claude Code's sandbox. Where the sandbox runs, shell commands in it reach no host, and the **Local sandbox** and **Strict sandbox mode** toggles under **Settings > Code** are on and locked. To let shell commands reach a host, add it to `allowedEgressHosts` in your configuration.

> [!WARNING]
>
> On a device whose only configuration is the local configuration file, including a file that you copy to the device with a script, an unset key doesn't turn on the sandbox by itself. Unless [`blockReadsOutsideWorkingDirectories`](/docs/third-party/claude-desktop/configuration#blockreadsoutsideworkingdirectories) is `true`, Claude Desktop doesn't limit the hosts that shell commands in Code sessions reach. Enrolling the device in MDM doesn't change that. What counts is a [managed source](/docs/third-party/claude-desktop/configuration-format#where-claude-desktop-reads-configuration-on-a-device) for Claude Desktop itself.
>
> To turn the sandbox on with no host allowed, set `allowedEgressHosts` to `[]` in the file. Before Claude Desktop 19.28495.0, set `coworkEgressAllowedHosts` instead, because an earlier version ignores the newer name. The device's user can edit the file, so to keep the user from changing the setting, deliver the configuration from a managed source.

To change the list in the [in-app configuration window](/docs/third-party/claude-desktop/in-app-configuration), go to **Capabilities**, edit **Allowed egress hosts**, click **Apply Changes**, and then click **Save & Restart**. Removing the last host leaves an empty list, which allows no host except those that a plugin declares for [its command-line tool in the sandbox of Claude's virtual machine](#web-fetch). The window shows an empty list as **None, except plugins’ hosts** (**Allow none** before Claude Desktop 19.9903.0). To unset the key again, select **Not set** once the list is empty.

## Disabling web tools

To remove web tools entirely, add them to `disabledBuiltinTools`:

```json theme={null}
["WebSearch", "WebFetch"]
```

To remove Web Search alone without writing the list, turn off the **Web search** switch on the **Capabilities** page of the [Enterprise Admin Console](/docs/third-party/claude-desktop/admin-console) or, in Claude Desktop 20.10192.0 or later, of the [in-app configuration window](/docs/third-party/claude-desktop/in-app-configuration). Turning the switch off adds `WebSearch` to `disabledBuiltinTools`.

`"WebFetch"` doesn't remove Web Fetch while you [route Web Fetch through your own MCP server](#route-web-fetch-through-your-own-mcp-server).

To remove a web tool from one part of the app and keep it in the other, write the entry as an object with `surfaces`. `"claude"` stands for the Claude tab, and `"code"` stands for Code sessions. This list removes Web Search from the Claude tab and keeps it in Code:

```json theme={null}
[{ "tool": "WebSearch", "surfaces": ["claude"] }, "mcp__none__none"]
```

* **Which tools**: only `WebSearch`, `WebFetch`, and [entries for a single site](#remove-web-fetch-for-a-single-site) take `surfaces`. An object that names another tool removes that tool everywhere, and the app reports a configuration warning. So does an object whose `surfaces` holds neither `"claude"` nor `"code"`. While you [route Web Fetch through your own MCP server](#route-web-fetch-through-your-own-mcp-server), an object for `WebFetch` changes nothing, and Web Fetch stays on in every part of the app
* **Earlier versions**: an object requires Claude Desktop 19.9903.0 or later. An earlier version skips the object, so the tool stays on in every part of the app. Add objects after your devices run that release
* **Claude Code in a terminal**: if developers [sign in to your Enterprise Admin Console organization from Claude Code](/docs/third-party/claude-desktop/admin-console-claude-code), Claude Code 2.1.358 and earlier in a terminal skip every object. To remove the tool there too, list the tool's plain name, which removes the tool everywhere
* **Keep one plain name in the list**: if every entry is an object, an earlier version turns off every built-in tool. `mcp__none__none` matches no tool, so it changes nothing else
* **Without JSON**: in the [in-app configuration window](/docs/third-party/claude-desktop/in-app-configuration), the row for `WebSearch` or `WebFetch` under **Disabled built-in tools** has a menu with **Everywhere**, **Claude only**, and **Code only**. The window adds `mcp__none__none` where the list needs it

With the web tools removed and `allowedEgressHosts` empty, commands in the agent's sandboxed shell reach no host other than those a [plugin declares for its command-line tool](#web-fetch). In Code sessions where [Claude Code's sandbox doesn't run](#how-the-egress-allowlist-applies-in-code-sessions), shell commands can reach any host your network allows.

The agent can still read and write local files, run code against them, and call any MCP servers you've provisioned. See the [Locked down profile](/docs/third-party/claude-desktop/security-profiles#locked-down-profile).

### Remove Web Fetch for a single site

To stop Web Fetch from opening one site in Code sessions, add an entry such as `"WebFetch(domain:example.com)"` to `disabledBuiltinTools`. That entry doesn't cover subdomains such as `www.example.com`, so also add `"WebFetch(domain:*.example.com)"`. In Claude Desktop 20.24353.0 or later, the entry also applies to Web Fetch in the Claude tab. The entry doesn't apply to Web Search or to the shell commands of a task.

To add these entries in the [in-app configuration window](/docs/third-party/claude-desktop/in-app-configuration#set-up-a-device-without-mdm) or the [Enterprise Admin Console](/docs/third-party/claude-desktop/admin-console-migration#start-from-an-existing-configuration-file), import your full configuration as JSON with the entries included. In the console, the import replaces your configuration, so start from [the current configuration](/docs/third-party/claude-desktop/admin-console-api#read-the-configuration). The tool picker doesn't take a site, and choosing `WebFetch` in the picker removes Web Fetch for every site.

To keep an entry for Code sessions only, write it as `{ "tool": "WebFetch(domain:example.com)", "surfaces": ["code"] }`, and keep one plain name in the list. A [Claude apps gateway](https://code.claude.com/docs/en/claude-apps-gateway) doesn't start with such an object in its configuration, so don't use the object there.

## User settings for web tools

Each user can make Web Search or Web Fetch stricter for themselves than your configuration requires, and can't make either tool looser. The user goes to **Plugins > Your plugins > Show all** and sets **Web search** or **Web fetch** under **Built-in tools**, or opens the message box's **+** menu and selects **Plugins**, then **Connectors**. Each tool's setting covers the user's sessions in the Claude and Code tabs and takes one of these values:

* **Default**: your configuration and the session's permission mode decide whether Claude asks first
* **Always ask**: Claude asks the user before each call to the tool, including in Auto mode
* **Blocked**: Claude can't use the tool

In an open chat or task in the Claude tab, a changed setting applies from the user's next message. In an open Code session, a stricter setting applies right away, and a looser one waits while work still runs in the session, such as a command in the background. Before Claude Desktop 20.10192.0, a looser setting in a Code session waits until the session next starts. When a [scheduled task in the Claude tab](/docs/third-party/claude-desktop/scheduled-tasks) runs on its schedule in **Auto**, Claude Desktop declines a call to a tool that the user, and not your configuration, set to **Always ask**, and the run continues without that step.

Your configuration sets the minimum for each tool:

* **`WebSearch` or `WebFetch` set to `"ask"` in [`builtinToolPolicy`](/docs/third-party/claude-desktop/configuration#builtintoolpolicy)**: the user selects **Always ask** or **Blocked**, next to the line **Restricted by your admin**
* **`WebSearch` or `WebFetch` listed in [`disabledBuiltinTools`](/docs/third-party/claude-desktop/configuration#disabledbuiltintools)**: the tool has no row, so the user has nothing to set. The **Web fetch** row stays while you [route Web Fetch through your own MCP server](#route-web-fetch-through-your-own-mcp-server). Where you remove the tool from [one part of the app](#disabling-web-tools) only, the **Plugins** page keeps the row, and the **+** menu leaves the row out in the part where you removed the tool.

The **Web search** row appears where your provider or gateway runs Web Search and `disabledBuiltinTools` doesn't list it, and controls that tool. When you configure the [built-in web search](#built-in-web-search), that server has a row of its own under **Plugins > Your plugins > Show all** and under **Plugins** in the **+** menu, and users control search from that row.

A user's setting is a preference that the user can change back at any time. **Blocked** removes that tool, and shell commands and browser tools still reach what your configuration allows. To enforce a restriction for everyone, see [Disabling web tools](#disabling-web-tools).